Skip to main content

What Certifications has Anthropic obtained?

This article is about our commercial products such as Claude for Work and the Anthropic API. For our consumer products such as Claude Free, Pro, Max and when accounts from those plans use Claude Code, see here.

Anthropic is committed to the safety and security of our users' information and maintains the following compliance credentials:

  • HIPAA-ready configuration (BAA available)

  • ISO 27001:2022 (Information Security Management)

  • ISO/IEC 42001:2023 (AI Management Systems)

  • SOC 2 Type I & Type II

For more information and to request copies of our compliance documentation, please visit our Trust Portal.

Did this answer your question?