Skip to main content

Why am I receiving an 'Output blocked by content filtering policy' error?

Updated in the last hour

Some Claude users may encounter refusals or errors with the message ‘Output blocked by content filtering policy’. These refusals do not reflect Anthropic’s judgments about the propriety of any content. Instead, they generally arise from Anthropic’s efforts to prevent Claude from being used to replicate or regurgitate pre-existing materials. Anthropic takes these steps because Claude’s purpose is to generate new content and ideas, not to reproduce content that already exists. We also prohibit in our terms and policies use of our services in ways that infringe, misappropriate, or violate intellectual property or other legal rights.

We’re mindful that some users may encounter these refusals or errors when they aren’t intending for Claude to replicate or regurgitate anything. We know this can be frustrating, and welcome your feedback and insights as we iterate on our tooling to improve our users’ experiences with our services.

Conversely, if you are receiving these messages because you are trying to elicit copyrighted content, we may warn you or, in cases of repeat violations, suspend or terminate your account.

Did this answer your question?