Skip to main content

Install Claude Desktop

The Claude desktop apps bring Claude's capabilities directly to your computer, allowing for seamless integration with your workflow.

Availability

Claude Desktop is available on macOS, Windows, and Linux (beta). What you can do depends on your plan:

Feature

Free

Pro

Max

Ultra

Team

Enterprise

Chat

✅

✅

✅

✅

✅

✅

Claude Code

✅

✅

✅

✅

✅

Claude Cowork

✅

✅

✅

✅

✅

System Requirements

  • macOS: macOS 13 (Ventura) or higher

  • Windows: Windows 10 or higher

  • Linux: Ubuntu 22.04 LTS+ or Debian 12 (bookworm)+, on x64 or arm64

Installation steps for mac OS and Windows

  1. Select the appropriate version for your operating system:

    • For Mac users, find macOS and click "Download."

    • For Windows users, find Windows and click "Download."

Once the download is completed:

  1. Open the file to complete installation.

  2. Launch Claude from your Applications folder (Mac) or Start menu (Windows).

  3. Sign in with your account to get started.

Installation steps for Linux

Install using apt

On Linux, you can install Claude Desktop from Anthropic’s apt repository rather than as a downloaded .deb file so that updates arrive through your system's normal package updates rather than in-app.

1. On Ubuntu or Debian, open a terminal and run:
​

sudo curl -fsSLo /usr/share/keyrings/claude-desktop-archive-keyring.asc https://downloads.claude.ai/claude-desktop/key.asc
echo "deb [signed-by=/usr/share/keyrings/claude-desktop-archive-keyring.asc] https://downloads.claude.ai/claude-desktop/apt/stable stable main" | sudo tee /etc/apt/sources.list.d/claude-desktop.list
sudo apt update && sudo apt install claude-desktop


2. Launch Claude from your applications menu, or run claude-desktop from a terminal, and sign in.

Keeping Claude Desktop up to date on Linux

The app doesn't update itself. Updates arrive with your system's regular package updates (sudo apt update && sudo apt upgrade).

Install using file download

Note: Downloading the .deb will not opt you into regular package updates. We highly recommend that you install using apt, or set up the apt repo using the steps above.

If you can’t install Claude Desktop using apt, you can install it by downloading a .deb file instead:

  1. Find the .deb for your architecture (x64 or arm64) and click "Download."

  2. From the folder you downloaded the .deb file, run: sudo apt install ~/Downloads/claude-desktop_amd64.deb

  3. Launch Claude from your applications menu (or run claude-desktop), then sign in.

Verify the download on Linux (optional)

Verify the signing key fingerprint before trusting it:

  1. Run: gpg --show-keys /usr/share/keyrings/claude-desktop-archive-keyring.asc

  2. Confirm the output matches: 31DD DE24 DDFA B679 F42D 7BD2 BAA9 29FF 1A7E CACE

Current limitations when you use Claude Desktop on Linux

  • Computer use isn't available.

  • Dictation in chats works, but the Dictate a new chat message shortcut isn't available. On Free, Pro, Max, and Ultra plans, you can use quick write (beta) to dictate in almost any app on X11. Learn more about using quick write in Claude Desktop.

  • Quick Entry, the global hotkey, works on X11. On native Wayland, it relies on your desktop's GlobalShortcuts portal.


Choose a release channel

Release channels are available on all plans, in Claude for Mac and Claude for Windows. It isn’t available on Linux, Microsoft Store installs, or on computers where your IT team has set a Claude policy.

A release channel sets which version of Claude Desktop you get when the app updates:

  • Stable: The default. Gets new versions less often, after more testing, so it's more reliable. Fixes and new features can reach you a few days later than on Latest.

  • Latest: Gets a new version about once a day, so fixes and new features reach you sooner. It can be less reliable than Stable.

Change your release channel to Latest

To get new versions sooner, change your release channel to Latest:

  1. Navigate to Settings > Desktop app.

  2. Under Release channel, select "Latest."

The change applies to the computer you're using, the next time Claude Desktop checks for updates. To check right away, close Settings, then select Claude > Check for Updates on Mac or Help > Check for Updates on Windows. While you're on Latest, About Claude shows "latest" after the version number.

Change your release channel to Stable

To change your release channel to Stable:

  1. Navigate to Settings > Desktop app.

  2. Next to Release channel, select "Stable."

Important: Going back to Stable doesn't replace the version you have. Claude Desktop only moves to newer versions, so you keep your Latest version until a newer Stable version comes out. Until then, you don't receive Stable updates, including urgent fixes, which can contain security fixes. If a Latest update has already downloaded, it still installs when you restart. Don't reinstall Claude Desktop to get back sooner, because reinstalling can put data stored on your computer at risk, especially on Windows.

If you can't choose a release channel

  • Your computer is managed: If your IT team has set any Claude policy on your computer, Release channel doesn't appear. Claude Desktop follows Stable, even if you chose Latest before.

  • You installed Claude for Windows with an older installer: Release channel is grayed out. To change your release channel, reinstall Claude Desktop from the Claude downloads page. Reinstalling can put data stored on your computer at risk, so save anything you need first.

  • Your version is out of date: Update to Claude Desktop 4.29.0 or later.

  • You use Claude Desktop on a cloud provider: Release channel doesn't appear. Your IT team sets the channel. Learn more about the release channel setting.


Desktop extensions

Desktop extensions transform how you connect Claude to your desktop applications and data. Similar to browser extensions, these secure, installable packages let you:

  • Connect Claude to your desktop apps with one click: Install extensions that integrate with your local files, calendars, emails, and messaging apps.

  • Access a curated directory of extensions: Browse verified extensions directly within Claude Desktop, including options like filesystem access and iMessage.

  • Enjoy enterprise-ready security: Extensions use code signing, encrypted storage for sensitive data like API keys, and enterprise policy controls.

To explore desktop extensions, navigate to Settings > Desktop app and select "Manage" next to Extensions (or Settings > Extensions in the older Settings layout) within the Claude Desktop app after installation.

Note: If you’re a developer who wants to list a desktop extension (a local MCP server for Claude Desktop) in the directory, submit it through the desktop extension submission form. To submit a plugin or a remote connector instead, use the developer portal. See Submitting your plugin for what each route accepts.

Read more about desktop extensions in our Getting Started with Local MCP Servers on Claude Desktop article.


Claude Cowork

Claude Cowork is available for all paid plans (Pro, Max, Ultra, Team, Enterprise) using the Claude Desktop app on macOS, Windows, and Linux (beta).

Users on paid Claude plans can access Cowork in Claude Desktop. Cowork brings Claude Code's agentic capabilities to a visual interface, allowing you to hand off complex, multi-step tasks without using a terminal.

Note: If your message box doesn’t show "Chat" and "Cowork" options, you have the new Claude experience. What Cowork does is available from any conversation, and tasks run in the cloud. Tasks that use files or apps on your computer need Claude Desktop open. Learn more in Claude Cowork and chat are one Claude.

With Cowork, Claude can:

  • Access your local files directly without manual uploads.

  • Work on long-running tasks like research synthesis, file organization, and document generation.

  • Coordinate parallel workstreams for complex projects.

  • Deliver professional outputs like spreadsheets with working formulas and formatted presentations.

When Cowork runs code on your computer, it uses an isolated virtual machine. File reads and writes are limited to folders you connect, and network access follows your egress settings.

To learn more, see Get started with Cowork.

Setup requirements for Claude Cowork and Unified Claude on Linux

Cowork and Unified Claude on Linux has its own setup requirements. Before it can start, your machine needs:

  • About 25 GB of free disk space for the workspace image, and at least 8 GB of RAM. The workspace uses 4 GB while it's running.

  • Virtualization (optional). With unified Claude, tasks run in the cloud, so virtualization isn't mandatory. It's only needed for Claude to run commands on your computer. To understand what runs on the local virtual machine, see this Trust Center article: Claude Cowork desktop security architecture overview.

    • Hardware virtualization (KVM). Most computers support this, but it's sometimes turned off in firmware. If Cowork says virtualization isn't available, enable it in your BIOS or UEFI settings and restart.

    • Permission to use virtualization. Add yourself to the KVM group, then log out and back in: sudo usermod -aG kvm $USER

    • QEMU and supporting packages. Installing Claude with apt install pulls these in automatically.

      • If you installed the .deb file directly on x64, run sudo apt install qemu-system-x86 ovmf virtiofsd

      • On arm64, run qemu-system-arm qemu-efi-aarch64 virtiofsd instead

Did this answer your question?