Skip to main content

Use dictation on Claude Mobile

Dictation allows you to speak your prompts instead of typing them when using Claude for iOS or Android.

Dictation is available to all Claude users (Free, Pro, Max, Ultra, Team, and Enterprise plans). Support for languages other than English is in beta.

Dictation is different from voice mode. Dictation turns your speech into text so you can send a written prompt, and Claude replies in text. Voice mode is a full spoken conversation—you talk to Claude and Claude talks back, and it can use your connected tools. Learn more about voice mode.

Get started with dictation

  1. Open Claude for iOS or Android.

  2. Start a new chat with Claude.

  3. Tap the microphone icon on the right side of the chat input field.

    • If this is your first time using dictation, you'll need to select your preferred language. You can change this later in Settings.

  4. Dictate your prompt.

  5. Tap the arrow icon to send your prompt.

    • To cancel without sending, tap the "X" icon.

Your prompt will automatically appear as text in the chat window. Claude will respond to your prompt in text format.

Supported languages

Dictation is currently available in these languages:

Amharic, Arabic, Armenian, Assamese, Belarusian, Bengali, Bosnian, Bulgarian, Cantonese, Catalan, Chinese (Mandarin), Croatian, Czech, Danish, Dutch, English, Estonian, Finnish, French, Galician, German, Greek, Gujarati, Hebrew, Hindi, Hungarian, Indonesian, Italian, Japanese, Kannada, Kazakh, Korean, Latvian, Lithuanian, Macedonian, Malay, Malayalam, Marathi, Norwegian, Persian, Polish, Portuguese, Punjabi, Romanian, Russian, Serbian, Slovak, Slovenian, Spanish, Swahili, Swedish, Tagalog, Tamil, Telugu, Thai, Turkish, Ukrainian, Urdu, Uzbek, Vietnamese

After you dictate in some languages, we may ask you how it went.

Change your language settings

To change your dictation language on Claude for iOS or Android:

  1. Open the side menu and tap the gear (or your initials or photo) to open Settings.

  2. Tap "Voice and dictation," then "Language" under Dictation.

  3. Choose your preferred language.

Data privacy

By default, after converting your speech input to text, we delete your audio recording. Your prompt is saved as text in your chat history.

On Free, Pro, Max, and Ultra plans, you can choose to share your dictation recordings to help us improve dictation and voice mode. Learn more in Share your voice recordings with Anthropic.

Learn more about our privacy practices by visiting our Privacy Policy and Privacy Center.

Did this answer your question?