# Use dictation on Claude Mobile

Dictation is available to all Claude users (Free, Pro, Max, Ultra, Team, and Enterprise plans). Support for languages other than English is in beta.

Dictation allows you to speak your prompts instead of typing them when using Claude for iOS or Android.

**Note:** Dictation is different from voice mode. Dictation turns your speech into text so you can send a written prompt, and Claude replies in text. Voice mode is a full spoken conversation—you talk to Claude and Claude talks back, and it can use your connected tools. Learn more about **[voice mode](https://support.claude.com/en/articles/11101966-use-voice-mode)**.

## Get started with dictation

1. Open Claude for iOS or Android.

2. Start a new chat with Claude.

3. Tap the microphone icon on the right side of the chat input field.

  - If this is your first time using dictation, you'll need to select your preferred language. You can change this later in Settings.

4. Dictate your prompt.

5. Tap the arrow icon to send your prompt.

  - To cancel without sending, tap the "X" icon.

Your prompt will automatically appear as text in the chat window. Claude will respond to your prompt in text format.

## Supported languages

Dictation is currently available in these languages:

- English

- French

- German

- Hindi

- Italian

- Japanese

- Korean

- Portuguese

- Russian

- Spanish

- Turkish

- Ukrainian

## Change your language settings

To change your speech input language:

1. Tap your initials in the upper right corner.

2. Select “Speech Input Language.”

3. Choose your preferred language from the dropdown.

## Data privacy

By default, after converting your speech input to text, we delete your audio recording. Your prompt is saved as text in your chat history.

On Free, Pro, Max, and Ultra plans, you can choose to share your dictation recordings to help us improve dictation and voice mode. Learn more in **[Share your voice recordings with Anthropic](https://support.claude.com/en/articles/17644704)**.

Learn more about our privacy practices by visiting our **[Privacy Policy](https://www.anthropic.com/legal/privacy)** and **[Privacy Center](https://privacy.anthropic.com/en/)**.