Skip to main content

Use Google Workspace connectors

Connect your Gmail, Google Calendar, and Google Drive to Claude so you can search and send emails, manage your calendar, work with documents, and save files, all without leaving the conversation.

Google Workspace connectors (Gmail, Google Calendar, and Google Drive) are available for all users on Claude and Claude Desktop.

Claude can edit Google Docs, Sheets, and Slides live in a pane beside the chat, on Claude on the web and Claude Desktop. You and Claude can edit the same file at the same time. See Current limitations for what isn't supported.

For Team and Enterprise plans, an Owner or Primary Owner must enable these connectors at the organization level before individual users can authenticate. For setup instructions, read Use connectors to extend Claude's capabilities.

What you can do

Gmail

  • Search and read emails using natural language queries

  • Draft emails with proper formatting and context

  • Send, reply to, and forward emails from Gmail. By default, outside Auto mode, Claude asks for your approval before each of these actions. On Team and Enterprise plans, owners decide whether members can allow these actions to run without asking each time.

  • Access email metadata, including attachment metadata (not attachment content)

  • Manage email organization with labels and threads

  • List saved drafts in your Gmail account

Google Calendar

  • View events and calendars, including shared calendars you have access to

  • Create, update, and delete events with full customization

  • Find mutual availability across attendees

  • Manage attendee lists and respond to invitations (accept, decline, or tentative)

  • Set up recurring meetings

Google Drive

  • Search and retrieve Google Docs from your Drive.

  • Share, move, and trash files in Google Drive. By default, outside Auto mode, Claude asks for your approval before each of these actions. On Team and Enterprise plans, owners decide whether members can allow these actions to run without asking each time.

  • Look up file metadata and preview directly without searching first.

  • Read Sheets, Slides, PDFs, images, and MS Office files.

  • Upload any file type, with optional auto-convert to Google formats.

  • Create folders.

  • Add Google Docs directly to chats and projects by pasting URLs or selecting from recent documents.

  • View file permissions and list recent changes to your Drive.

  • Save Claude-generated files directly to your Drive (requires code execution and file creation to be enabled).

Note: When Claude reads a Google Drive file, it extracts text content only. Images embedded in documents are not processed.

Google Docs, Sheets, and Slides

  • Edit files live in a pane beside the chat. You and Claude can work in the same file at the same time.

  • Create new Google Docs, Sheets, and Slides files.

  • Read and work with comments and suggestions in Google Docs.

These are separate connectors from Google Drive. Google Drive still handles searching, uploading, and sharing files.


How to use the connectors

Ask Claude a question that requires access to your Gmail, Calendar, or Drive. Claude automatically detects which tools it needs and uses them to respond. By default, outside Auto mode, each action Claude takes on your behalf requires your explicit approval. In Auto mode, these actions can run without asking you, unless an automated check flags them as risky or your organization requires approval. The check can miss risky actions. To approve them yourself, use Manual. On Team and Enterprise plans, owners decide whether members can allow certain actions to run without asking each time.

Claude's response includes citations indicating which emails, calendar events, or documents were used as sources, with links to the originals when available. You can ask follow-up questions to dig deeper into any source.

Add Google Drive files to chats

  1. Click the plus sign in the chat interface.

  2. Select "Add from Google Drive."

  3. Search through your recently accessed documents or paste the document's URL.

  4. When you send your message, Claude accesses and processes the document to inform its response.

You can add multiple files to a single chat to give Claude comprehensive context. The files must fit within the conversation's context window.

Add Google Drive files to projects

The Google Drive connector is only available when adding to Files in private projects. This option will be disabled for shared projects.

  1. Open your project and find the Files section.

  2. Click the "+" button to add files.

  3. Select "Drive."

  4. Search through your recently accessed documents or paste the document's URL.

  5. Your document is added to your project knowledge for Claude to access when chatting in that project.

Google Docs added to chats and projects sync directly from Google Drive, so you're always working with the latest version.

Edit Google Docs, Sheets, and Slides live

  1. Turn on the Docs, Sheets, and Slides connectors. Click the plus sign in the chat, hover over "Connectors," and toggle them on. If the connector isn't turned on when you ask Claude to edit a Google file, Claude prompts you to connect it, then continues with your request.

  2. Paste a Google Docs, Sheets, or Slides link into the chat, or ask Claude to create one by name (for example, "make a Google Slides deck from these notes"). Asking for a generic "doc" or "deck" without naming Google creates a local file instead.

  3. The file opens in a pane next to the conversation, and you can keep working in it while Claude edits.

    1. The pane works on Claude on the web in Chrome, and on Claude Desktop when the built-in browser is turned on. If the pane isn't available, select “Open in Google” on the file card to open the file in your regular browser.

  4. Use the pane header to copy the file's Google link or open it directly in Google.

Claude can only open and change files your Google account has access to. Your existing Google sharing permissions apply.

Each file Claude creates or edits shows as a card in the chat. Select the card to open the file in the pane, or select “Open in Google” to open it in Google. In the pane, you can copy the file's Google link or use the share dialog.

Sign in to Google in the pane: The pane needs a Google session to show your file. On Claude on the web, it uses the Google account already signed in to your browser. On Claude Desktop, Claude asks you to sign in to Google in the pane. If the account in the pane is different from the one you connected to Claude, Claude tells you and offers to switch.

Manage individual connectors

Live editing uses separate Google Docs, Google Sheets, and Google Slides connectors alongside Gmail, Google Calendar, and Google Drive. You can enable or disable specific connectors from below the chat interface:

  1. Click the plus sign in the chat interface.

  2. Hover over "Connectors."

  3. Toggle individual connectors on or off.


Privacy and data handling

  • You must authenticate directly with your Google account before using these connectors.

  • On Team and Enterprise plans, an Owner or Primary Owner must enable connectors at the account level before individual users can authenticate.

  • Claude can only access the Gmail, Calendar, and Drive data for the Google account you've connected.

  • Claude only accesses your data when you explicitly ask a question or request an action requiring this information, and retrieves the minimum information needed.

  • Claude mirrors your existing permissions—you cannot access information you don't already have access to in Google Workspace.

  • Data retrieved while using connectors is stored on Anthropic servers, protected by Anthropic's security infrastructure (see our Trust Center for details). This data is retained with its associated chat, so you can delete any retrieved data by deleting the chat.

  • We do not train our models on your Gmail, Drive, or Calendar connector data, ensuring your private information remains private.

    • Note: If you are using our consumer products (e.g. Claude Free, Pro, Max, Ultra, and when using Claude Code with those accounts) and you have chosen to allow us to use your chats and coding sessions for model training, then any content you copy/paste from your Gmail, Drive, Calendar, or Claude's responses which include specific information from these connectors may be used to improve our models. For more information, refer to Is my data used for model training?

  • Data is encrypted at rest and in transit.

  • Claude Meetings (beta) also uses your Google Calendar connection, and works differently from the above. See Use Claude Meetings.

A note on Gmail permissions

During authentication, Google's OAuth screen mentions email sending permissions. Claude can send, reply to, and forward emails, but outside Auto mode only does so with your explicit approval by default. On Team and Enterprise plans, owners decide whether members can allow these actions to run without asking each time.


Current limitations

  • Claude can't add charts to Google Slides, and Slides edits may not appear live in the pane.

  • Live editing in the pane works on Claude on the web in Chrome and on Claude Desktop with the built-in browser turned on. In other cases, use “Open in Google” on the file card.

  • Attachment content is not directly accessible through Gmail (metadata only).

  • Some advanced Gmail filters may not be supported.

  • Complex queries may require multiple API calls.

  • Rate limits apply per Google's API quotas.

  • Performance may vary for large mailboxes.


Troubleshooting

Reconnecting your Google account

If you see the error "Please try again. You may need to reconnect with your Google Drive account," follow these steps:

  1. Find your Google connector and click on it to view the details.

  2. Click the "Disconnect" button.

  3. Click "Disconnect" in the confirmation message.

  4. The next time you use a Google Workspace feature in your chat, you'll be redirected to Google to re-authenticate.

If you're still having trouble, disconnect from your Google account settings at myaccount.google.com/connections. Search for the Claude connection, click into the settings, and choose "Delete all connections."

Google Workspace admin configuration

If your organization uses Google Workspace and the connectors aren't working (you may see the message "Access blocked: your institution's admin needs to review Claude for Google Drive"), your Google Workspace admin may need to allow Claude as a trusted application:

  1. Navigate to Security > Access and data control > API controls > Manage third-party app access.

  2. Click "Add app," then select "OAuth App Name."

  3. Search for "Claude" and set it as "Trusted."

  4. Wait approximately 15 minutes for Google's policy to propagate, then try connecting again.

Live editing for Docs, Sheets, and Slides uses the same Claude for Google Drive app. Admins approve it once, and no separate approval is needed for each file type.


Frequently asked questions

What happens if I update a Google Doc after adding it to a chat?

The document continues to sync with the most up-to-date version in Google Drive.

Can I add multiple files to a single chat?

Yes. You can add multiple Google Drive files to provide Claude with comprehensive context. The documents must fit within the conversation's context window.

What happens if I lose access to a document?

You won't be able to view its contents in conversations where it was previously added. The document preview is removed, but the conversation history is maintained.

Does Claude have access to images, comments, or suggestions in Google Docs?

Claude can see comments and suggestions in Google Docs, but it can't see images.

How do I get Claude to create a Google file instead of a local file?

Ask for a Google doc, Google sheet, or Google Slides deck by name, or paste a link to an existing Google file. If you ask for a document without mentioning Google, Claude creates a file you can download instead.

Can I edit the file while Claude is editing it?

Yes. You and Claude can work in the same file at the same time. Claude re-reads the current content before each change, but in a busy file, check the result.

Why does Claude ask me to sign in to Google in the pane?

The connector lets Claude change your file, and the pane needs its own Google session to show it. Sign in with the same Google account you connected to Claude.

Can Claude send emails on my behalf?

Yes. Claude can send, reply to, and forward emails from Gmail, and, outside Auto mode, asks for your approval by default before each of these actions. In Auto mode, these actions can run without asking you, unless an automated check flags them as risky or your organization requires approval. The check can miss risky actions. To approve them yourself, use Manual. On Team and Enterprise plans, owners decide whether members can allow these actions to run without asking each time.

Can I opt out of using these connectors?

On Team and Enterprise plans, Owners and Primary Owners can disable Google Workspace connectors for their organization in Organization settings > Connectors. Individual users can also disable specific tools from the chat interface.

Browse all available connectors in the Connectors Directory.

Did this answer your question?