# Use the GitHub integration

Connect your GitHub repositories directly to Claude to provide comprehensive context for your software development tasks. You can easily add repositories by selecting them from a list, helping Claude better understand and assist with your codebase.

For more information on enabling GitHub within your account, see **[Use connectors to extend Claude's capabilities](https://support.claude.com/en/articles/11176164-use-connectors-to-extend-claude-s-capabilities)**.

## How to add GitHub repositories

**Note:**  If you're currently unauthenticated with GitHub, you'll be redirected to GitHub to authenticate before you can use this integration.

### Chats

1. Click the "+" button on the lower left corner of the chat interface.

2. Select "Add from GitHub" from the drop-down.

3. Use the file browser to select specific files and folders.

4. When you send your message, Claude will access and process the content to inform its response.

### Projects

1. Click the "+" button in the upper right corner of your project knowledge section.

2. Select "GitHub" from the drop-down.

3. Search through your accessible repositories, or paste a repository URL.

4. Use the file browser to select specific files and folders.

5. Your selected content will be added to the project knowledge for Claude to access and process.

6. You can use the "Sync" icon to ensure you're working with the most up-to-date version of your codebase.

7. You can use the "Configure files" icon to modify which files and folders Claude analyzes.

## Connect to private repositories

- **If Claude cannot access a repository after you enter a valid URL, it most likely means you're attempting to connect Claude to a private repository**: Follow the link to our GitHub App, where you can grant access to repos if you're a GitHub administrator, or send a request to your GitHub organization's administrators.

- **Grant access yourself if you can**: You can choose between letting Claude access all repos or specific ones.

- **Request access if you don't have the necessary permissions**: The administrators of your GitHub organization will receive an email notification about your request. Once they approve the request, you'll be able to sync and access the repository in Claude.

---

## Best practices

1. **Start small**: Begin by selecting a small subset of your codebase to analyze. This will help you get familiar with how Claude interprets and discusses your code.

2. **Iterate and refine**: If Claude's initial response doesn't fully address your question, don't hesitate to ask follow-up questions or request clarification.

3. **Combine with human expertise**: Use Claude's insights as a starting point for further investigation and discussion with your team. Please review Claude's work.

4. **Thoughtful file selection**: When using "Configure files," be strategic about your selections. Include key files and directories that are central to your current task or project, but avoid selecting unnecessary files to keep within token limits and maintain focus.

5. **Regular updates**: Remember to refresh your project's GitHub sync periodically to ensure Claude is working with the most up-to-date version of your codebase and especially before starting a new analysis or when you know there have been significant changes to your repo.

---

## Troubleshooting

### Repositories from an organization don't appear after connecting

If your GitHub connection shows as connected but private repositories from a specific organization don't appear, that organization may require single sign-on (SSO). When SSO is required, each user must separately authorize the Claude app for that organization. Until you do, GitHub filters that organization's private repositories from your view, even though your connection is otherwise working.

When Claude detects this state, the repository picker shows a banner prompting you to authorize SSO. To authorize the Claude app for your organization:

1. Go to **[github.com/settings/applications](https://github.com/settings/applications)** and open the **Claude** entry.

2. Under **Organization access**, click "Grant" next to the relevant GitHub organization.

3. If the button reads "Request" instead of "Grant," you don't have permission to authorize the app yourself. A GitHub organization admin must approve your request from the organization's OAuth application policy settings.

**Important:** Disconnecting and reconnecting GitHub in your Claude settings won't fix this. A fresh connection doesn't automatically authorize organizations that require SSO, so you'll need to complete the authorization steps above.

If your organization uses GitHub Enterprise Cloud with Enterprise Managed Users (EMU), connect GitHub while you're signed in with your managed account and have an active SSO session. An organization owner can check the Claude app under Settings > Third-party Access > GitHub Apps in your GitHub organization, and confirm that it has access to the repositories you need and has no pending permission requests.

### Can't link GitHub to an organization with zero data retention

If your organization has zero data retention (ZDR) enabled for Claude Code, you can't link the Claude GitHub App to your Claude organization. This is a restriction of ZDR, not a GitHub permissions problem: linking requires Anthropic to store your organization's GitHub connection, which ZDR doesn't allow.

When you try to link GitHub in **[Organization settings > Git providers](https://claude.ai/admin-settings/source-control)**, you may see an error saying you need to be an owner of the GitHub organization, even if you already are one.

**Important:** Changing roles or app permissions on GitHub, or disconnecting and reconnecting GitHub, won't fix this. Contribution metrics in Claude Code analytics aren't available to ZDR organizations for the same reason.

If your organization needs GitHub linking, contact your Anthropic account team to discuss your ZDR configuration. Learn more about **[zero data retention for Claude Code](https://code.claude.com/docs/en/zero-data-retention#zero-data-retention)**.

---

## Frequently asked questions

### What information is retrieved from GitHub?

Only files (names and contents) in a repo on a specific branch are synced. We do not retrieve commit history, PRs, or other metadata.

### What happens if my repository is updated after adding it to a project?

You can click "Sync now" to fetch the latest changes from your repository. This will update all previously selected files and folders.

### Can I add multiple repositories to a single project or chat?

Yes, you can add multiple repositories to provide Claude with comprehensive context for your development tasks. The repositories must fit within Claude's context window.

### What happens if I lose access to a repository?

If you lose access to a repository, you won't be able to view its contents in projects where it was previously added. The repository preview will be removed, though the conversation history will be maintained.

Browse all available connectors in the **[Connectors Directory](https://claude.ai/directory)**.