Skip to main content

Use Claude's personalization features

Claude offers several ways to personalize your experience. Each serves a different purpose in helping Claude better understand and meet your needs.

Instructions for Claude

Instructions are account-wide settings that help Claude understand your general instructions that Claude should consider in responses.

To set your instructions:

  1. Click your initials in the lower left corner.

  2. Select "Settings," then "Your Claude" (or "Account" in the older Settings layout).

  3. Under "Instructions" (or "Instructions for Claude" in the older Settings layout), describe your instructions, such as:

    • Your preferred approaches or methods

    • Common terms or concepts you use

    • Typical scenarios you encounter

    • General communication instructions

Any instructions you add here will be applied to all of your conversations with Claude.

If you used Global instructions in Claude Cowork, they're part of Instructions for Claude once you have the new Claude experience. Check this setting to make sure your instructions are what you want.


Project instructions

Project instructions help Claude understand the specific context and requirements for a particular project. These instructions only apply to chats within that project.

Projects are available to all users, including those with free Claude accounts. Free users can create a maximum of five projects.

Use project instructions when you want to:

  • Provide project-specific context

  • Set guidelines for a particular workflow

  • Establish requirements for a specific set of tasks

  • Define roles or perspectives Claude should adopt within the project

Project instructions are particularly useful when you're working on focused tasks or need Claude to maintain consistent context across multiple conversations within the same project.

For detailed information on using projects, see our article on creating and managing projects.


Skills

Skills add specific behaviors or capabilities to your conversations with Claude. They can customize how Claude communicates, apply specialized expertise, or define repeatable behaviors you activate on demand.

Use skills when you want to:

  • Adjust the tone and format of Claude's responses

  • Apply communication patterns based on your own writing or preferences

  • Add specialized capabilities for particular tasks or topics

For more information, see What are skills?


Choose the right feature

  • Use profile instructions for account-wide settings that affect all your interactions with Claude.

  • Use project instructions when you need specific guidance or context for a particular project.

  • Use skills when you want to customize how Claude formats and delivers its responses.

You can use these features independently or in combination to create the most effective experience for your needs.

Did this answer your question?