Skip to main content

How to change your Pro plan from monthly to annual billing

Save on your Pro plan subscription by switching from monthly to annual billing. When you upgrade, any remaining time on your current monthly subscription will be credited to your new annual plan invoice.

To switch from monthly to annual billing

  1. Navigate to Settings > Billing.

  2. Click "Adjust plan" next to your Pro subscription details.

  3. From the upgrade page, select "Get Pro annual plan"

  4. Review the annual price on the next screen.

  5. Click "Confirm subscription."

What happens next?

  • Your subscription billing period switches from monthly to annual immediately.

  • Any unused time from your monthly subscription will be automatically credited to your first annual invoice. You’ll see this credit as a separate line item on your invoice.

  • Your next billing date will be set to one year from the date you switch.

  • You can cancel your subscription at any time from your billing settings. See How do I cancel my paid Claude subscription? for more information.

Did this answer your question?