# Claude Console roles and permissions

The Claude Console uses a role-based access system with six distinct roles: User, Claude Code User, Limited Developer, Developer, Billing, and Admin. Each role has specific permissions and capabilities designed to help teams manage their API access securely.

## Role types and permissions

### User

- Can only use the playground

- Can view MCP tunnels

- Cannot view API keys, usage logs, or billing details

### Claude Code User

- Can use the playground and **[Claude Code](https://code.claude.com/docs/en/overview)**

- Can access Claude Code workspace in your org

- Can view MCP tunnels

### Limited Developer

- Can use the playground and Claude Code

- Can manage API keys and webhook endpoints

- Can view usage and cost data

- Can manage vaults and credentials

- Can view MCP tunnels
​

### Developer

- Can use the playground and Claude Code

- Can manage API keys and webhook endpoints

- Can view usage and cost data

- Can manage vaults and credentials

- Can view sessions traces

- Can download files

- Can view MCP tunnels

### Billing

- Can use the playground

- Can manage billing details

- Can view usage and cost data

- Can view MCP tunnels

- Cannot access Claude Code workspace in your org

### Admin

- Can perform all actions available to User, Developer, and Billing roles

- Can manage users and their role assignments

- Can send events to active (non-archived) sessions

- Can create MCP tunnels

## Workspace-Level Permissions

- Organization Admins automatically receive Workspace Admin permissions in all Workspaces.

- Organization Billing role holders can view cost, usage, and limit values across all Workspaces.

- Organization-level roles serve as a baseline, while Workspace roles can grant additional permissions.

  - For example, a User at the organization level can be granted Admin permissions within specific Workspaces

## Important Notes

- Removing an Admin or Billing role does not automatically update the billing email in our payment processor.

- To modify the primary billing email address or add additional billing contact emails, please **[contact our Support Team](https://support.claude.com/en/articles/9015913-how-to-get-support)**.