# Use Claude app intents, shortcuts, and widgets on iOS

The features described in this guide are available on iOS 18 and above.

Claude for iOS supports multiple powerful features: the Claude widget, the "Analyze Photo with Claude" control, the "Ask Claude" App Intent, and the ability to use this intent within iOS Shortcuts. This guide will explain these features and show you how to make the most of them.

## Ask Claude intent

The "Ask Claude" intent is a standalone feature that lets you interact with Claude directly from:

- Spotlight search

- Siri

- The Share menu

- Any app that supports iOS intents

You can use this intent on its own to quickly ask Claude questions or give it tasks without opening the Claude app. For example, you can:

- Select text and use the Share menu to send it directly to Claude

- Ask Siri to "Ask Claude” and it will prompt you for a message

- Type "Ask Claude" in Spotlight search to quickly send a query

## Use Ask Claude with shortcuts

While the "Ask Claude" intent is powerful on its own, you can also use it as a building block within the Shortcuts app to create more complex workflows. Shortcuts allow you to:

- Chain multiple "Ask Claude" actions together

- Combine Claude's capabilities with other apps and actions

- Create automated workflows

- Process Claude's responses in various ways

## Create your first Claude shortcut

There are many customizable workflows you can set up within the Shortcuts app. Let's look at an example of a brief but useful shortcut that helps you summarize text:

1. Open the Shortcuts app on your iOS device

2. Tap the "+" button to create a new shortcut

3. Add the "Share" action and select your preferred input type

4. Add the "Ask Claude" action

5. In the "Ask Claude" action, create a prompt like: "Please summarize the following text: [Shortcut Input]"

6. Name your shortcut (e.g., "Summarize with Claude")

7. Optional: Add the shortcut to your Share Sheet for easy access

Now you can select text anywhere in iOS, tap the Share button, and choose your "Summarize with Claude" shortcut to get an instant summary.

When using "Ask Claude" intent and in shortcuts, the default model you see when opening the Claude app will be used.

More information on setting up shortcuts on your iOS device can be found [here](https://support.apple.com/guide/shortcuts/welcome/ios).

**Note:** When using the "Ask Claude" intent, messages to Claude will count towards your overall usage limit.

## Add the Claude Widget

The Claude widget provides quick access to chat and voice features directly from your Home Screen or Today View. The widget includes buttons for:

- Starting a new chat

- Instantly opening the app in dictation mode

- Taking a photo to share with Claude

### Add the Claude widget to your Home Screen

1. From the Home Screen, touch and hold a widget or an empty area until the apps jiggle

2. Tap Edit in the upper-left corner

3. Tap Add Widget

4. Search for and select Claude

5. Tap Add Widget

6. Tap Done

### Add the Claude widget to your Today View

Swipe right from the Home Screen or Lock Screen, then follow the same steps as adding to the Home Screen.

### Use the widget

- Tap the chat button to start a new conversation with Claude.

- Tap the microphone button to instantly open the app in dictation mode, allowing you to start speaking to Claude right away.

- Tap the camera button to take a photo and share it with Claude for analysis.

**Note:** Like the "Ask Claude" intent, interactions started through the widget will count toward your usage limit.

## The Analyze Photo with Claude control

The "Analyze Photo with Claude" control lets you quickly send images to Claude for analysis directly from Control Center or your Lock Screen.

### Add to Control Center

1. Open Control Center (swipe down from the top-right corner on iPhones with Face ID, or swipe up from the bottom on iPhones with a Home button)

2. Tap the Add button (plus sign) at the top left of Control Center to begin editing

3. Tap "Add a Control" at the bottom of the screen to open the controls gallery

4. Find and tap "Analyze Photo with Claude" to add it to Control Center

5. You can rearrange its position by dragging it to your preferred location

6. When finished, close Control Center by swiping up from the bottom center of the screen

Once added, you can quickly access it from Control Center by swiping down from the top-right corner of the screen.

More information on using and setting up controls via Control Center can be found [here](https://support.apple.com/guide/iphone/use-and-customize-control-center-iph59095ec58/ios).

### Add to your lock screen

1. On your Lock Screen, touch and hold until the customization screen appears

2. Tap "Customize"

3. Select the lock screen you want to modify

4. Remove one of the controls at the bottom of the screen using the Remove button (minus sign), then tap the Add button (plus sign) to open the controls gallery

5. From the available controls menu, scroll or search for "Analyze Photo with Claude"

6. Tap to select it

7. Tap "Done" to save your changes

You can now quickly access the "Analyze Photo with Claude" control without needing to unlock your device or open the Claude app first.