Skip to main content

Important considerations before enabling single sign-on (SSO) and JIT/SCIM provisioning

Before setting up SSO for your Claude or Claude Console organization, review this guide to understand key concepts, plan your approach, and complete any prerequisite steps.

Understanding parent organizations

Our single sign-on feature uses the concept of a "parent organization." This is an entity that stores SSO settings that can be shared across multiple Claude or Console organizations. Your plan type determines whether or not you have a parent organization by default:

Plan type

Parent organization

Enterprise plan

Created automatically when the organization is set up

Team plan

Created automatically the first time you start domain setup, even if you never enable SSO

Claude Console

Not created automatically; requires action (see below)

Key things to know

  • Domain verification is required before you can configure SSO. Domains are verified at the parent organization level. Once a domain is verified, other parent organizations can't claim it.

  • Multiple organizations can be linked to the same parent organization to share domain verification and SSO configuration. This is useful if you have both Claude (Team/Enterprise plans) and Console organizations.

  • Each parent organization can only be linked to one Identity Provider, unless it's enrolled in Centralized Management and has a Claude Enterprise organization or an eligible Claude Platform organization. Otherwise, every organization linked to a single parent organization must be managed through the same IdP.

  • Enabling group mappings allows you to control which users are provisioned to which organizations under your parent, and with which roles. See Configure groups and assign users in your IdP for details.

  • Parent organizations manage identity and access only—specifically, domain verification, SSO configuration, and user provisioning. Billing, invoicing, and usage tracking are handled at the individual organization level and aren't affected by parent organization relationships.

What this means for you

You'll need to check the parent organization dynamic depending on your plan:

  • If you have a Team or Enterprise plan: You can proceed directly to the Setting up single sign-on (SSO) guide. Your parent organization is already in place (or, for Team plans, will be created the first time you start domain setup).

  • If you have a Claude Console organization and an existing Team or Enterprise plan: Your Console organization may already be linked to your Team or Enterprise parent organization. Check if you can access platform.claude.com/settings/identity. If so, this indicates that the org is linked to the parent organization and SSO is already configured. If not, an Owner on your Team or Enterprise plan can initiate a merge to link your Console organization (see Merge organizations below) to their parent organization and the existing SSO configuration.

  • If you have a Claude Console organization without a Team or Enterprise plan: Contact our Sales team to request a parent organization for your Console account. Once we create your parent organization, you'll see the Identity settings page in Claude Console and can proceed with SSO setup.


Merge organizations

Team or Enterprise organizations can invite other organizations to join an existing parent organization and share SSO configuration.

Important: The Merge Organizations option is only available on Claude (claude.ai). Console organizations can't initiate a merge; they must be invited by a Team or Enterprise organization.

Requirements for merging

  • The Team or Enterprise organization initiating the proposal must have verified domains in their parent organization.

  • All members in the organization being invited must have email addresses matching those verified domains.

  • An Admin (Console) or Owner (Claude) for the invited organization needs to approve the merge.

  • The organization being invited can't already belong to another parent organization.

If an organization you want to invite doesn’t appear in the invite list, check the following:

  • The list shows a limited number of results at a time. Search for a distinctive part of the organization’s name. Search matches organization names, not organization IDs.

  • Every member needs a verified-domain email address. If any member has an email address outside your parent organization’s verified domains, the organization doesn’t appear.

  • The organization may already belong to another parent organization with separate verified domains and SSO. Contact support to have it detached. Detaching clears that organization’s existing domain verification and SSO/SCIM configuration, so confirm its admins are aware before you request it.

To initiate a merge proposal

  1. Click "Invite" under Merge Organizations.

  2. Search for and select the organization you want to invite, then click “Next."

  3. Review the member count and click "Invite."

  4. The merge proposal will be sent to the invited organization's Admins/Owners, with the email subject "Parent Organization Update: New Member Organization Proposed," and must be approved within 14 days.

Note: If the person initiating the merge is also an Admin/Owner in the invited organization, only one approval is required.

To approve a merge proposal

Approving a merge takes two steps, one on each side, and completes only after both are done:

  1. Invited organization: An organization Owner or Primary Owner needs to go to claude.ai/settings/join-proposal to accept.

  2. Parent organization: An Owner or Admin of an organization already under the parent approves from Organization settings > Organization and access > Pending Organizations, or from the link in the "Parent Organization Update: New Member Organization Proposed" email.

Once a Console organization is merged, it gains access to the Identity and access page, in the Organization settings, to configure SSO and provisioning settings.


Authentication

You'll find settings you can use to configure SSO in the Authentication section. This is where you configure the primary SSO connection and policies that apply across multiple joined Claude or Console organizations.


Restrict new organization creation

Once your organization's domains are verified, owners will see a Restrict organization creation toggle under Security on the Organization and access page. Toggle this on to prevent users from creating new Claude or Console organizations, including personal accounts, using any of your verified domains.


Provisioning options

Once SSO is configured, you can choose how users are provisioned to your organization.

Provisioning method

Team plan

Enterprise plan

Console org

Invite only

✓

✓

✓

JIT

✓

✓

✓

SCIM

✗

✓

✓*

*Note: Only Enterprise plan organizations and eligible Console organizations can enable SCIM provisioning; if a Console organization is merged with a Team plan's parent organization, it won't have access to SCIM provisioning.

For detailed information on how each provisioning method works, see Set up JIT or SCIM provisioning.


What happens to existing users when SSO is enabled

After enabling SSO for your organization, there are two distinct scenarios to consider for users who have individual accounts associated with your verified company domain:

Users with existing Free/Pro/Team/Max/Ultra accounts who ARE added to your SSO application

These users keep access to their existing Free/Pro/Team/Max/Ultra accounts. They can toggle between the Team or Enterprise plan account and their previous accounts by clicking the profile icon with their initials in the bottom left corner. They can also close the personal account and bring what can move. Learn more in Move your personal Claude account to a Team or Enterprise organization.

On Enterprise plans, to close every personal account on your domain. Learn more in Claim and migrate accounts on your domain.

Users with existing Free/Pro/Team/Max/Ultra accounts who are NOT added to your SSO application

  • If "Require SSO for Claude" is NOT enabled: These users can still access their existing accounts using the "Continue with email" option.

  • If "Require SSO for Claude" IS enabled: These users will be unable to access their existing Free/Pro/Team/Max/Ultra accounts. Please note that these accounts are not deleted, but will be inaccessible as users are unable to log in via SSO.


How to view existing Claude / Console accounts associated with your verified domain

To view or download information about your verified domains and their usage across Claude organizations:

  1. Navigate to the Organization and access section in Claude (claude.ai/admin-settings/organization) or the Identity and access section in Console (platform.claude.com/settings/identity).

  2. Click “Domain memberships” in the Domains section.

  3. Review the information or download details in CSV or JSON format.


Recommended steps before implementing SSO

Communicate clearly with your team

  • Notify all employees about the upcoming migration to SSO.

  • Provide a clear timeline for when the change will occur.

  • Advise employees who won't be added to the SSO application to save or export their conversation history if SSO will be enforced.

Plan for a smooth transition

  • Schedule the SSO implementation during a time that minimizes disruption.

  • Ensure your IT team is prepared to support employees with the transition.

  • Have a clear process in place for granting access to authorized users.

  • If possible, implement both SSO and provisioning features at the same time.

Taking time to test, communicate, and plan before enabling domain verification and SSO will help ensure a successful transition and positive experience for your organization.


Next steps

Once you've reviewed these considerations and completed any necessary prerequisite steps (such as merging organizations), proceed to Set up single sign-on (SSO) for detailed implementation instructions.

Did this answer your question?