# How do I log out of all active sessions?

If you need to sign out of your Claude account across all devices, you can do this through **[Settings > Account](https://claude.ai/settings/account)** on the web version of Claude. This is particularly useful if you've forgotten to log out on a shared device or suspect unauthorized access to your account.

**Note:** This option is not currently available in the Claude mobile apps for iOS or Android.

## How long are sessions on the Claude web app?

When you log in via **[claude.ai](https://claude.ai)**, this creates a session with a duration of 28 days. This determines how long you remain logged in to your Claude account if you are inactive on the web app. If you take any action on **[claude.ai](https://claude.ai)**, such as reloading the page, your session will be automatically refreshed every hour to 28 days from that point in time.

## How to log out of all active sessions

1. Visit **[claude.ai](https://claude.ai/)** in a web browser.

2. Sign in to your account.

3. Click on your initials in the lower left corner.

4. Select "Settings" from the menu.

5. Navigate to the "Account" section.

6. Click the "Log Out" button.

7. Confirm your choice when prompted.

This action will immediately sign you out of your account across all devices where you were previously logged in, including:

- Web browsers

- Mobile devices

- Desktop applications

- Claude Code, including tokens created with `setup-token` for continuous integration (CI)

- Claude in your tools, such as Claude in Chrome and Claude in Slack

To regain access to your account on any device, you'll need to authenticate again using either Google login or a login link sent to your email address.

**Note:** Logging out of all active sessions doesn’t affect your API keys.

## How to log out from Claude Code only

Logging out of all active sessions also logs you out of Claude Code. To log out of Claude Code and stay signed in everywhere else, remove its authorization token instead.

If you used your Claude account to authenticate into Claude Code, you can see and log out of those sign-ins in **Settings > Account**, where they're listed with your other sessions. If they aren't listed there, manage your authorization tokens in **Settings > Claude Code**. To remove a token and log out of Claude Code, click the trash can icon.

## Unable to access your account?

If you're unable to sign into your account to log out of all sessions, contact our Support team by clicking on the message icon in the bottom right of any Help Center page. For additional information, refer to **[How to get support](https://support.claude.com/en/articles/9015913)**.