Skip to main content

How can I delete my Claude Console account?

This article explains how a Claude Console Admin can delete their organization via Console settings. Note that deletion impacts all members of a Console organization.

Only Console Admins can request deletion. For a full overview of your role's capabilities, see Claude Console roles and permissions.

Before deletion

  • Confirm which specific Console organization needs to be deleted.

  • Deletion affects all users within the organization, so ensure they are notified prior to deletion.

  • Back up any necessary data as this action cannot be reversed after seven days.

How to delete your Console organization

  1. Log in to your Console Admin account.

  2. Go to the Organization page (platform.claude.com/settings/organization).

  3. Click the red “Delete organization” button.

  4. A Delete [your org name] modal will appear; click “Acknowledge & continue” to move forward.

  5. To confirm the deletion, type “delete [your org name]” as indicated in the modal to make the button clickable, then click “Delete this organization.”

  6. You will see an “Organization deleted” confirmation in the upper right corner of your screen.


Frequently asked questions

I accidentally deleted my Console organization – what should I do?

If you followed the steps above to delete your Console organization but want to revert this action, our Support team can restore your account data within seven days of deletion. Please contact Support for further assistance.

I have an outstanding balance; how can I delete my Console organization?

If you have an outstanding balance, you will see a message during the deletion flow that prompts you to pay the balance first by routing you to the Billing page (platform.claude.com/settings/billing).

You must pay this outstanding balance before you’re able to move forward with the deletion process.

I’m seeing a message about contacting the Support team when I try to delete my Console organization.

There are some scenarios where you will need to contact our team to delete your account. If this is the case, it will be noted when you try to delete your organization:

If you are seeing this message, this indicates that your Console organization cannot be deleted via the self-service pathway.

Did this answer your question?