Skip to main content

How can I get higher rate limits on the Claude API?

Usage tiers are assigned automatically. There's no deposit or purchase that moves you up, and you don't need to take any action.

If you need higher limits, you can request them in the Claude Console once you're using at least 50% of your current limits. You can view your tier and current limits in the Claude Console.

For custom limits or committed capacity, contact our sales team.

Refer to our Claude Platform Docs to read more about rate limits and usage tiers.

Did this answer your question?