Skip to main content

I'm getting an API connection error. How can I fix it?

This error usually indicates an issue on your end, potentially related to your firewall, network, or VPN. Try these steps:

  • Check if there are any firewall rules or network restrictions blocking the connection to the Claude API endpoint.

  • Configure your firewall or network settings to allow the connection.

  • Ensure you're not using a VPN when running the request.

If you need to contact our Support team for further assistance, you can do so by clicking on the message icon in the bottom right of our Help Center, or by clicking your initials in the lower left corner of your Claude Console account, then "Get help."

Did this answer your question?