Skip to main content

Official Anthropic marketing email addresses

To help you identify legitimate marketing communications from Anthropic, all our marketing emails are sent from addresses ending in anthropic.com or claude.com. Below are the official email addresses we use for marketing communications:

Please note that these addresses are outbound only with unmonitored inboxes.

Concerned about an email you received? Visit our How to Get Support guide to understand your options for further assistance.

Did this answer your question?