Skip to main content

Configure custom data retention controls for Enterprise plans

Updated today

This feature is available to Enterprise plan customers. To set custom retention periods for your organization, you must have either a Primary Owner or Owner role.

This article is about our commercial products such as Claude for Work and the Anthropic API. For our consumer products such as Claude Free, Pro, Max and when accounts from those plans use Claude Code, see here.

Custom data retention controls allow organizations to manage how long Claude stores conversation and project data. This article explains how to set up and manage data retention periods for your organization.

How data retention works

Data retention is based on the last observed activity:

  • For chats: Retention period starts from the time of the last message in the conversation.

  • For projects: Retention period starts from the time the project was last updated (this includes chat creation or project knowledge base modifications).

    • Note that your custom data retention periods set for projects will supersede your custom retention periods for any chats.

The minimum retention period is 30 days, and each month is counted as 30 days. For example, a three-month retention period equals 90 days.

What gets deleted

When data reaches the end of its retention period:

  • For chats: All chats (including chats within projects) and any artifacts within those chats will be deleted.

  • For projects: All projects will be deleted, including any chats and artifacts within those projects.

Important considerations

  • Deletion occurs at midnight UTC on the scheduled day.

  • By default, data is retained indefinitely unless a custom retention period is set.

  • When you modify retention settings, any data that falls outside the new retention period will be deleted immediately upon saving.

  • Data past its retention period will be permanently deleted and cannot be recovered.

Setting up data retention

To set custom retention periods:

  1. Log in to your Owner Enterprise plan account.

  2. Set your desired retention period (minimum 30 days).

  3. Save your changes.

Example retention calculation

If a conversation’s last message is at 3PM UTC on March 1 with a 30-day retention period, the deletion will occur at midnight UTC on March 31.

Monitoring retention-related activities

All retention-related actions and changes are automatically tracked in audit logs. You can access these logs to monitor changes to retention settings and data deletion events.

Did this answer your question?