Skip to main content

Manage user feedback settings on Team and Enterprise plans

Updated over a month ago

As a Primary Owner or Owner of a Team or Enterprise plan, you can manage the ability for members of your organization to submit feedback to Anthropic via thumbs up / thumbs down.

  1. Use the toggle to change the Rate chats setting for your organization:

More information on how Anthropic collects, uses, and stores feedback data can be found in our Privacy Center: How long do you store my organization’s data?

Did this answer your question?