Skip to main content

Manage user feedback settings on Claude Console

As an Admin of your Claude Console account, you can manage the ability for members of your organization to submit feedback to Anthropic via thumbs up / thumbs down.

To manage feedback for your Console organization:

  1. Go to the Data retention page (platform.claude.com/settings/privacy) and find Usage data and feedback.

  2. Toggle the feedback switch on or off.

More information on how Anthropic collects, uses, and stores feedback data can be found in our Privacy Center: How long do you store my organization’s data?

Did this answer your question?