# Use the Claude widget on Android

The Claude Android widget is available on Android 8.0 Oreo and above.

The Claude Android widget provides quick and convenient access to core features directly from your home screen, allowing you to start new chats, capture images, and use voice dictation with a single tap.

## Add the Claude widget

The Claude widget puts Claude's key features right on your home screen. To add it:

1. Touch and hold an empty area on your home screen

2. Tap "Widgets"

3. Find and tap "Claude"

4. Drag the widget to your desired location

5. Release to place it

6. Optional: Drag the edges of the widget to resize it

## Widget features

The widget offers three quick-access buttons:

- A primary chat button (with Claude's spark icon) to start a new conversation

- A camera button for capturing and sharing images with Claude

- A microphone button for voice dictation

## Use the widget

### Start a chat

Tap the main chat button (with the spark icon) to instantly start a new conversation with Claude.

### Take photos

Tap the camera button to start a new chat and immediately open your camera. You can capture an image and share it with Claude for analysis.

### Voice dictation

Tap the microphone button to start a new chat and begin voice dictation. The first time you use this feature, you'll see a brief explanation about how automatic recording works. You may also need to grant voice permissions if you haven't already done so.

**Note:** All interactions started through the widget will count toward your usage limit.