# Share and unshare chats

Learn how to create shareable links to your chats with Claude. While chats are always private by default, you can easily create snapshots of your conversations to share via direct link. This guide walks you through the process of sharing and unsharing chats.

## Share chats

To share a chat:

1. Click the "Share" button in the upper right corner of your chat.

2. Click the "Share" button in the pop out to create a shareable link.

Once a chat has been shared, anyone with the link can view the chat snapshot. The chat snapshot includes all messages that were sent prior to sharing the chat, including any artifacts. All messages sent after sharing a chat will remain private by default. However, if you unshare the chat and share it again, the snapshot will be updated to include any new messages.

**Note:** Users on Team and Enterprise plans can't share chats publicly. By default, they can share only with other members of the same organization. An admin can also allow them to invite specific people outside it. Learn more in **[Share a chat with specific people](https://support.claude.com/en/articles/16762496-share-a-chat-with-specific-people#h_c3551baed0)** and **[Project visibility and sharing](https://support.claude.com/en/articles/9519189-project-visibility-and-sharing)**.

### Share chats with files or MCP integrations

When sharing chats that include uploaded files or MCP (Model Context Protocol) integrations, it's important to understand what information is included in the shared snapshot.

**Attached files:** If you share a chat that contains an attached file, the file itself is not included in the shared snapshot and remains private. Only the conversation and Claude's responses will be visible to anyone with the link.

**MCP tool calls:** When sharing chats that use MCP integrations, the raw data retrieved from MCP tool calls remains hidden in the shared snapshot. Only the final chat output and conversation will be visible to viewers. The underlying tool call data stays private.

This keeps your attached files and raw tool data out of the snapshot.

If Claude used your linked accounts in Personal Finance, the snapshot shows your messages and Claude’s responses, including any figures from your accounts. It can also show a chart or artifact that Claude made, figures included. Learn more in **[Use Personal Finance in Claude](https://support.claude.com/en/articles/18185620-use-personal-finance-with-claude)**.

## Unshare chats

To unshare a chat:

1. Navigate to the "Share" menu.

2. Click the visibility dropdown.

3. Change the chat from "Public" to "Private" to disable the direct link.

## Manage shared chats

Users on Free, Pro, Max, or Ultra plans can review a log of shared chats by navigating to **[Settings > Privacy](https://claude.ai/settings/data-privacy-controls)**. Find the **Privacy settings** section and click “Manage” next to **Shared chats:**

![](https://downloads.intercomcdn.com/i/o/lupk8zyo/1921669913/7cc7be48cfc7a18f9f469d6cd83c/CleanShot+2026-01-08+at+10_20_43%402x.png?expires=1795672800&amp;signature=1a475c63e4c6213801b48e957e3c3bc06d45ec2cbe273f6251377ce3fb735a56&amp;req=dSklF894lIheWvMW3nq%2Bgf%2BHUFYahtEirlXjKjOzfKa8E3bE7KqxowKXrpGl%0AVrxemGxxSMXb%2BWNzTEePu9Mbd%2BM%3D%0A)

This will open a **Shared chats** modal listing the title, date shared, and link to each chat, allowing you to easily review and access all your previously-shared content. From here, you also have the option to click “Unshare” next to each listed chat to revoke access to the last snapshot you shared:

![](https://downloads.intercomcdn.com/i/o/lupk8zyo/1624243810/e6fe1d262597446c7fe21dff9f10/AD_4nXdW-GhByF8uKV7fCq9lTbkVB91FglSL6TSyXAOUk_MLcTV9YsEMBMkm9rgm1oXqv0k3sJh1JhlzZP6tHVkKbDJJ71pDRRtM3aVNG64MDuKDIzgmknh-XDZdNa7biTsTdwGoPr5GRg?expires=1795672800&amp;signature=5f1d1bd9467b715b100e28b59af881d56633736e76d6ad25b5b511b34333813c&amp;req=dSYlEst6noleWfMW3nq%2BgRse9HKmkuFaxB%2FgQ8VJ8zfVXOaiMrKVg5y0TW8o%0AneIYrjy6qTN7q3wkTkQqowM%2FOus%3D%0A)

If you don’t have any shared chat snapshots, the **Shared chats** modal will show “No shared content found”:

![](https://downloads.intercomcdn.com/i/o/lupk8zyo/1624243808/b025db8e598f0c88fb16d83d48d5/AD_4nXeUwCKnmFzzrjMHhfr5By4zk5pJlkEn3wbJ8-aNfu13Yl99IjBywpqPx9G07QRzpH1EwRY7uG7Q9m9fib98Gql1cIV7XwUCTzEgBNu79Ey8tCOS5CEVmwveIcEOxJ4fonBhe3g9MA?expires=1795672800&amp;signature=5b5746519d37740e4b1681273d45e2d5d6345d905dbfd9164ea0355f8c846615&amp;req=dSYlEst6nolfUfMW3nq%2BgX8ECo7rx5WYIrTrJPHbnxrFS6GEca4iDqnACfIg%0A8B3RpTRvDAZy0r%2FgorMJMz8YXHA%3D%0A)