# Enable and use web search

You can have Claude search the internet to provide you with up-to-date information and insights when using the following models:

- Fable 5.2

- Haiku 5.5

- Sonnet 5.5

- Opus 5.5

- Fable 5.1

- Opus 5

- Sonnet 5

- Fable 5

- Opus 4.8

- Opus 4.7

- Sonnet 4.6

- Opus 4.6

- Haiku 4.5

Web search expands Claude's knowledge with real-time data, helping you make better-informed decisions with current information.

**To access this feature on a Team or Enterprise plan account:**

An Owner or Primary Owner must first enable web search for the entire workspace in **[Organization settings > Capabilities](https://claude.ai/admin-settings/capabilities)**.

Once this is enabled at the workspace level, any member of the organization can switch it on while starting a chat by clicking the “+” button in the lower left corner of the chat window and selecting “Web search." Users can toggle this off for chats that don’t require web search capabilities.

**Note:** If you have the new Claude experience, there's no web search toggle. Claude searches the web when it helps.

## Enable web search in a chat

1. Click on the “+” button in the lower left corner of the chat window.

2. Find "Web search” in the dropdown and click on it.

3. A checkmark will appear next to “Web search” when it’s enabled.

You can disable the feature at any time by clicking “Web search” again.

## How web search works

When you ask about topics that benefit from current information, Claude invokes a search tool to inform and ground its generated responses with content from the live web. Every response includes citations, so you can easily verify sources yourself.

### During a search

When Claude searches the web:

1. You'll see an indicator that Claude is searching the web.

2. Claude processes multiple sources to find relevant content.

3. Claude provides a conversational response that includes:

  - Direct citations to sources

  - Source links for further reading

  - Relevant quotes when appropriate

### Web fetch and direct links

When “Web search” is toggled on, Claude can also retrieve content directly from web pages when provided with specific URLs. This feature, called web fetch, allows Claude to access and analyze the full content of articles, blog posts, and other web pages you want to discuss.

**Important note for free Claude accounts:** When you provide Claude with a direct link to a long article or document and ask it to analyze or summarize the contents, the entire article is retrieved into Claude's context window. This can consume a significant portion of your usage limit, especially for lengthy content. For example, asking Claude to summarize a 10,000-word article will use substantially more of your context window than a regular web search query.

## Image results

When web search is enabled, Claude can also search for and display images directly in your conversation. You don't need to enable a separate setting—image results are part of web search.

For example, you might ask Claude to:

- Show you what a recipe looks like before you start cooking

- Find photos of a product you're considering

- Help identify a plant, insect, or object by searching for visual matches

- Compare what similar items look like side by side

Claude selects images from web search results, powered by Bing, and displays them alongside its text response. Each image includes a source link so you can visit the original page for more details.

Image search is powered by Bing (**[Microsoft Privacy Statement](https://www.microsoft.com/en-us/privacy/privacystatement)**).

Claude can also display interactive content in search results. For more detailed information, see here: **[Visual and interactive content](https://support.claude.com/en/articles/13641943-visual-responses-and-interactive-widgets)**.

## Manage usage on free Claude accounts

As a free user, you have usage limits that reset every five hours. Since web search and fetch both contribute to these limits, here are some tips to make the most of your capacity:

- **Be mindful of direct links:** Before asking Claude to analyze a long article via its URL, consider whether you need the full analysis or just key points.

- **Toggle web search off when not needed:** If you're having a conversation that doesn't require current information, disable web search to conserve your usage.

- **Use web search strategically:** Focus on queries where up-to-date information is essential.

To disable web search and conserve your capacity:

1. Click on the “+” button in the lower left corner of the chat window.

2. Find "Web search” in the dropdown and click on it.

3. The checkmark next to “Web search” will disappear when it’s disabled.

You can re-enable it anytime you need current information.

## Tips for effective use

1. **Ask about recent information**: If you ask questions like "Are there any upcoming meteor showers?" or "What are the latest developments in quantum computing?", Claude will search the web for current data.

2. **Specify in your prompt:**

  - If you want to ensure that Claude uses web search, include "Search the web" or "Use web search" in your prompt to Claude.

  - You can also instruct Claude not to use web search in the prompt.

3. **Request multiple sources**: Claude can gather and synthesize information from various sources to give you a comprehensive view.

4. **Verify important information**: While Claude strives for accuracy:

  - Cross-reference cited sources to understand the full picture.

  - Use authoritative sources for critical decisions.

## Limitations

- Search availability may vary based on connectivity.

- Occasionally, website links may not function.

- Claude may use your location (inferred from your IP address) when responding to a request for localized results.

- Search times may vary based on query complexity.

- Usage of web search and web fetch counts toward your usage limits.

## Support

- For web search questions or support, please visit our **[Online Safety Contacts](https://support.claude.com/en/articles/11174660-online-safety-contacts)** page.

- For content removal requests, please visit our **[Report, block, and remove content from Claude](https://support.claude.com/en/articles/10684638)** page.