Skip to main content

Report, block, and remove content from Claude

Anthropic supports a variety of ways to allow people to control their content and personal information. As a site owner, you can control what shows up in Claude outputs that use web search. As a user or member of the public, you can report problematic content that another user shares publicly or that you receive in a Claude output. For each type of concern, follow the reporting instructions below.

Please note, we reserve the right to suspend users who frequently provide manifestly illegal content and suspend the processing of notices for users who frequently submit notices which are manifestly unfounded. We will provide a warning before suspension.

How to report safety issues

We welcome reports concerning safety issues so that we can enhance the safety and harmlessness of our models. We would also like to hear from you if you identify our safety mechanisms causing any user experience issues. Please report such issues to [email protected] with enough detail for us to replicate the issue.

Help us improve AI safety by reporting universal jailbreaks

This form allows you to submit universal jailbreaks for ASL-3 uses of concern (meaning elicit information related to biological threats) that you've identified. Universal jailbreaks are techniques that allow users to consistently bypass safety measures across multiple harmful queries. Thank you very much for helping us to keep Anthropic safe.

How to block or remove content

Block or remove websites from Claude web search

Remove content from your site

Applicable: all content types

Removing content from your site is the best way to ensure that it won't appear in Claude outputs when Claude searches the web.

Password-protect your files

Applicable: all content types

If you have confidential or private content on your site, you need to password protect it to ensure only authorized users can access it. This will also prevent that content from appearing in Claude outputs that rely on web search, or if it already appears, it will eventually remove that content from our search results.

noindex tag

Applicable: all content types

The noindex robots meta tag is a rule that tells our partners not to index your content so that they don’t send it to us in response to your web search query. Your content can still be linked to and visited through other web pages, or directly visited by users with a link, but the content will not appear in Claude outputs that use web search.

Disallow crawling with robots.txt

Applicable: images and video

Our search partners only index images and videos that their bots are allowed to crawl. To prevent them from accessing your media files, use robots.txt rules to block the files.

Disallow Anthropic’s Bots

Applicable: all content types

Follow the instructions here.

Block access to a URL already appearing in Claude outputs

Applicable: all content types

Submit a request to [email protected], including information necessary to prove you own the URL, which can be: an ICANN registration, WHOIS lookup result, domain registration payment receipt, SSL certificate, or use of a domain-specific email address.

Block or remove content from shared Claude content

Report content in-product

Applicable: all content within a shared Claude conversation

Use the “report” button on the shared content.

Report content through our standalone reporting form

Applicable: all content within a shared Claude conversation

Please report it through this form.

Block or remove content from Claude outputs or shared Claude content

Report content

Applicable: all content types

If you believe content violates Anthropic’s usage policies or local laws and should be removed or restricted, you can report it through this form.

For copyright and trademark disputes, please follow the instructions here.

Did this answer your question?