Claude is available in multiple languages on web and desktop applications.
Supported Languages
English
French
German
Hindi
Indonesian
Italian
Japanese
Korean
Portuguese (Brazilian)
Spanish (Latin America)
Spanish (Spain)
Changing your language setting
On Web and Desktop
Click your profile icon in the lower left corner.
Go to the "Language" section.
Choose your preferred language.
The interface will update automatically.
Note: Even if you've changed your language settings, you can still chat with Claude in any language. Claude will converse with you in the language you use.
Voice mode languages
Voice mode has its own language setting, separate from your display language. To change the language Claude speaks and listens to in voice mode, go to Settings > General, then find Voice > Language and choose a language. Learn more in Use voice mode.