The Model Context Protocol (MCP) is an open protocol that enables seamless integration between LLM applications and external data sources and tools. With the introduction of desktop extensions, installing and managing local MCP servers has become significantly easier.
Desktop Extensions
Desktop extensions provide a streamlined way to install and manage local MCP servers through single-click installable packages. Instead of manually configuring JSON files and managing dependencies, you can now install local MCP servers on your computer as easily as browser extensions.
Note: If you’re a developer who wants to list a desktop extension (a local MCP server for Claude Desktop) in the directory, submit it through the desktop extension submission form. To submit a plugin or a remote connector instead, use the developer portal. See Submitting your plugin for what each route accepts.
Installing desktop extensions from the directory
Navigate to Settings > Extensions on Claude Desktop.
Click “Browse extensions” to view our directory and click on any Anthropic-reviewed tools you want to use. Click "Install" on your desired extension.
Configure any required settings (like API keys) through the user-friendly interface.
The extension will automatically be available in your conversations.
Installing custom desktop extensions
Navigate to Settings > Extensions on Claude Desktop.
Click “Advanced settings” and find the Extension Developer section.
Click “Install Extension…”
Select the .mcpb file and follow the prompts to install.
Admin Controls for Desktop Extensions
Owners and Primary Owners of Team and Enterprise plans can manage team access to desktop extensions using two controls:
Enable or disable public desktop extensions depending on your organization’s security standards.
Upload custom desktop extensions and make them available to your team for one-click install.
These controls allow organizations to fully customize their registries by adding only the extensions the team needs to access, and removing any others.
Enabling/disabling specific extensions on Team and Enterprise plans
Owners and Primary Owners of Team and Enterprise organizations can manage which desktop extensions are enabled for your organization and accessible to other members via Claude Desktop. See Enabling and using the desktop extension allowlist
for specific instructions.
Create and upload custom extensions for your organization
Custom desktop extensions uploads allow Team and Enterprise plans to leverage organization-specific workflows that aren’t available in the public directory. After creating a custom desktop extension, Owners and Primary Owners can navigate to Settings > Extensions within Claude Desktop and click “Advanced settings” to access the Extension Developer section:
Click “Install Extension…” and select the .mcpb file. Follow the prompts to install and configure your custom desktop extension. For more in-depth information, please refer to our desktop extension developer documentation.
Enterprise Policy Controls
Note: Enterprise policy controls at the user-machine level will override any in-app controls (blocklist and allowlist). If you want to use an in-app control, ensure isDesktopExtensionEnabled and isDesktopExtensionDirectoryEnabled are not set to "false" so the allowlist can populate the available registry.
For controlling desktop extensions through system policies, please refer to our desktop enterprise configuration documentation.
Troubleshooting desktop extension installation issues
Extension won't install
Ensure you're running the latest version of Claude Desktop.
Check that the extension file isn't corrupted by re-downloading it.
Verify you have sufficient disk space for the installation.
Extension appears installed but tools aren't available
Restart Claude Desktop to refresh the extension registry.
Check the extension's configuration settings for missing required fields.
Verify any API keys or authentication credentials are entered correctly.
Extension configuration issues
Navigate to Settings > Extensions and click on the extension to review its settings.
Ensure all required configuration fields are completed.
Check that file paths (if applicable) point to existing directories you have access to.
Permission or security errors
On macOS, check System Preferences > Security & Privacy if you receive security warnings.
On Windows and Linux, ensure Claude Desktop has necessary permissions to access required directories.
For enterprise environments, verify that desktop extensions are enabled through your organization's policies.
Developer FAQ
How do I check if my MCP servers are properly connected in Claude Desktop?
Click the "+" button on bottom the chat box within Claude Desktop, then select "Connectors." This will show you connected MCP servers and their tools. Alternatively, you can visit Developer settings (under Desktop app) to see connection status and look at the logs for any MCP servers.
How do I convert my existing MCP server to a desktop extension?
Add a manifest.json file to your MCP server directory with the required metadata.
Package it using the
mcpb packcommand.See the MCPB documentation for detailed instructions.
What programming languages are supported for desktop extensions?
Desktop extensions support Node.js, Python, and binary MCP servers. Claude Desktop includes a built-in Node.js environment, so Node.js installation isn't required.
How do I handle sensitive configuration like API keys?
Mark configuration fields as "sensitive": true in your manifest.json. Claude Desktop will automatically encrypt these values using the operating system's secure storage (Keychain on macOS, Credential Manager on Windows, and your distro’s keychain manager on Linux).
Can I distribute my custom desktop extension privately?
Yes, you can share .mcpb files directly with specific users or teams. For broader distribution, you can submit extensions to the official directory.
How do I debug issues with my desktop extension?
Enable debug logging in Claude Desktop settings, check the extension logs in the Extensions settings panel, and refer to the MCP debugging guide for protocol-specific troubleshooting.
What happens when my extension needs updates?
Extensions from the official directory update automatically by default. For privately distributed extensions, users will need to install updated .mcpb files manually.
Interested in learning more about MCP?
For more in-depth information on building your own MCP clients and servers, we recommend reviewing the following resources:
MCP Quickstart Guide - A step-by-step tutorial perfect for getting started with basic MCP integration.
Model Context Protocol Github - Contains the complete technical documentation, code examples, and implementation guides.
Guide to debugging MCP integrations - Troubleshooting tips and solutions for common implementation challenges.
If you need further guidance, visit our guide on How to Get Support for additional support options.
