Skip to main content

What is the Max plan?

This article is about paid Max plans for individual consumers. If you're part of an organization looking to use Claude with your team, refer to Team and Enterprise plans.

The Max plan is designed for users who collaborate with Claude frequently and need more usage to work on a variety of tasks. In addition to providing higher usage limits than the Pro plan, Max plan subscribers will also receive priority access to our newest features and models.

Key benefits

  • More usage capacity: Get five times the Pro plan's usage every five hours and every week.

  • Fewer interruptions: Stay in flow when it matters most with higher usage limits that allow for deeper, more extensive work with Claude.

  • Priority access: Be among the first to experience new models, features, and products.

  • Access to Claude Code: Use Claude Code for your terminal-based coding workflows with one unified subscription.

  • Longer, multi-step tasks: Hand Claude work like reports, spreadsheets, and presentations, and it keeps going in the background. Learn more in Claude Cowork and chat are one Claude.

  • Monthly API credits: Claude Max, Ultra, and Team plans include monthly credits for the Claude API. Learn more about monthly API credits for Max, Ultra, and Team plans.

Need more usage? Learn more about the Ultra plan.


How much does the Max plan cost?

Pricing

The Max plan is available for $100 per month.

Note: This price is for web subscriptions only. Mobile pricing may vary depending on your app platform.

Price and plans are subject to change at Anthropic's discretion.

Billing information

  • The Max plan is currently available as a monthly subscription only.

  • When upgrading from Max to Ultra, your account will be charged on a prorated basis for the remainder of your billing cycle. If you've claimed monthly API credits, you receive prorated credits right away, then the higher amount each billing cycle after that.

  • When moving from an annual Pro plan to a Max plan, if the remaining balance on your annual Pro plan is greater than your Max plan price, you will receive a credit to your account for the remaining balance. This credit will be applied to future subscription costs.

    • To receive your credit, the billing address used to purchase your Max plan must be the same as your previous subscription’s billing address.

    • If your billing address has changed, you will need to cancel your Pro subscription and wait for the subscription end date before signing up for a new Max subscription with a new billing address.

    • If you subscribed through Google Play, you're charged the full price of your new plan when you upgrade. The unused value of your previous plan is converted into extra days on your new plan, so your renewal date will land a few days later than a full month.

How can I get a free or discounted Max plan?

We don't offer standard discounted pricing for individual plans (Pro, Max, and Ultra), but anyone in a supported location can access the free version of Claude by navigating to claude.ai and signing up using an email address.

We occasionally run limited-time promotions, but we don't have any standing discounts available upon request. These promotional offers are typically announced through our official channels when available. If you're interested in potential future promotions, we recommend following our official social media accounts or signing up for our newsletter to be notified of any special offers. Our Support team cannot issue one-off discounts or coupons.

Eligible nonprofit organizations can get discounted pricing on Team and Enterprise plans. Learn more about Claude for Nonprofits.

Note: Eligible nonprofit organizations can get discounted pricing on Team and Enterprise plans. Learn more about Claude for Nonprofits.


Does the Max plan have any usage limits?

Yes. The Max plan includes five times the Pro plan's usage every five hours and every week. If you need more usage, learn more about the Ultra plan.

Max plans have a five-hour limit, a weekly usage limit that applies across all models, and a separate weekly limit for Fable. The weekly limit resets at a fixed time each week that is assigned to your account. Your reset day and time stay the same regardless of when you start using Claude or when your subscription begins, and you receive your full weekly allowance each cycle. You can see your next reset time in Settings > Usage.

Additional usage limits may apply to manage capacity and ensure fair access to all users. For example, we may limit your usage in other ways, such as weekly and monthly caps or model and feature usage, at our discretion. We don't guarantee uninterrupted service.

For more information about usage and length limits, refer to Understanding usage and length limits. For guidance on using your Max or Ultra capacity efficiently, we also have Usage limit best practices.

Note: If you have a limit reset, you can use it to reset your five-hour session limit or weekly usage limits back to full. Learn more about limit resets.

Did this answer your question?