Skip to main content

How do I sign up for the Max plan?

This article applies to individual consumers signing up for paid Max plans. If you're part of an organization looking to use Claude with your team, refer to Team and Enterprise plans.

Instructions for new users

  1. Visit claude.ai.

  2. Create a new account.

  3. During the onboarding process, select the Max plan option.

  4. Choose your preferred usage tier (5x or 20x).

  5. Enter your payment information.

  6. Confirm your subscription.

Instructions for existing free users

  1. Log in to your Claude account.

  2. Select "Upgrade to Max."

  3. Choose your preferred usage tier (5x or 20x).

  4. Enter your payment information.

  5. Confirm your subscription.

Instructions for existing Pro users

  1. Log in to your Claude account.

  2. Select "Upgrade to Max."

  3. Choose your preferred usage tier (5x or 20x).

  4. Confirm your upgrade.

Your Pro plan is upgraded to Max immediately. Your billing cycle restarts on the day you upgrade: you're charged for a full billing cycle of Max, minus a prorated credit for the unused time left on your Pro plan. Your usage also starts fresh on the Max limits right away, so if you've reached your Pro limit, you can keep using Claude without waiting for your session to reset.

If you're moving from an annual Pro plan to a Max plan and the remaining balance on your annual Pro plan is greater than your Max plan price, you will receive a credit to your account for the remaining balance. This credit will be applied to future subscription costs.

Note: If you subscribed through Google Play, upgrades work differently. You're charged the full price of your new plan when you upgrade, and the unused value of your previous plan is converted into extra days on your new plan. Your renewal date will land a few days later than a full month—you keep the value of your remaining time, but you won't see a discounted charge.

How does subscription renewal work for Max plans?

After subscribing for a Max plan, your subscription will be set to automatically renew at the end of each billing period by default. This ensures uninterrupted access to Max features. However, you have the flexibility to cancel your paid plan at any time if you choose not to continue.

Did this answer your question?