# Use research on Claude

Research is available for users with paid Claude plans (Pro, Max, Team, or Enterprise) using Claude on the web, Claude Desktop, or Claude Mobile.

Research transforms how Claude finds and analyzes information. Claude operates agentically, conducting multiple searches that build on each other while determining exactly what to investigate next. It explores different angles of your question automatically and works through open questions systematically.

With research, Claude delivers thorough answers in minutes, complete with easy-to-check citations so you can trust Claude's findings.

**Important:**  You must have **[web search](https://support.claude.com/en/articles/10684626)** turned on for research to function.

## How to enable or disable research

Click the “+” button on the bottom left of your chat interface, then "Research." A blue indicator will appear on the bottom of the chat window. Click the indicator again to disable research.

## Use research

Once research is turned on, you can ask Claude a question. Claude will kick off the research process across your internal context (such as **[Gmail, Google Calendar, and Google Docs when connected](https://support.claude.com/en/articles/10166901-use-google-workspace-connectors)**) and the web.

To see an example of using Claude's Research feature to plan a team offsite, watch the video here: **[Using Research](https://claude.com/resources/tutorials/using-research)**.

## Frequently asked questions

### I enabled research, but Claude doesn’t seem to be researching. What should I do?

In this case, you can steer and prompt Claude to use Research by saying “Claude, please use the research tool to…”

### I have research on, which should be pulling against my internal documentation via the Google integrations I have turned on, but isn’t. What should I do?

In this case, you should steer and prompt Claude to “Pull relevant context from [relevant internal knowledge source].”

To see an overview of Claude's research capabilities with the Google Workspace integration, watch the video here: **[Using research and Google Workspace](https://claude.com/resources/tutorials/using-research-and-google-workspace)**.

### Does research count against usage limits differently than normal conversations?

Research is subject to the same limits as standard Claude conversations. However, research sessions can use up your limits faster due to Claude retrieving multiple sources and providing comprehensive responses.