# When should I use web search, extended thinking, and research?

Claude offers several powerful capabilities to help you find information and solve problems. Understanding when to use each option—web search, extended thinking, and research—can help you get the best results for your specific needs. This guide explains the ideal use cases for each feature and how they can work together to enhance your experience.

For more information on availability, enabling, and using each feature, explore the resources below:

- **[Web search](https://support.claude.com/en/articles/10684626)**

- **[Extended thinking](https://support.claude.com/en/articles/8664678-change-the-model-effort-and-thinking-settings#h_fe39272335)**

- **[Research](https://support.claude.com/en/articles/11088861)**

## Web search

Web search is best for straightforward, factual queries that can be answered with one or two tool calls, such as checking the weather, getting info about a specific company, retrieving recent news headlines, or getting up-to-date details like "who won the Lakers game last night?"

It's also helpful if you want to steer Claude more—you want to tell it generally what to search, but also want it to handle the process of actually running the web searches and analyzing the results.

## Extended thinking

Extended thinking shines when tackling complex reasoning tasks that don't require recent info from the web—like solving mathematical problems, debugging code, or analyzing philosophical concepts—allowing Claude to explore multiple angles before reaching a conclusion. For example, "optimize this algorithm for better performance," or "analyze the bioethics of organ donation from multiple perspectives."

Extended thinking on its own is best if you don't want to search the web or use integrations, but just want Claude to think harder about your query to figure out the answer.

## Research

Research is optimal for comprehensive information gathering requiring five or more tool calls over 1-3 minutes, creating in-depth reports by synthesizing information from multiple sources across the web and your integrations. It can do things like compare business competitors, update outdated internal documents with info from the web, help you prioritize or action items from your calendar and email, and more.

## Use research and extended thinking together

Combining extended thinking with research allows Claude to both plan its approach thoughtfully and execute comprehensive information gathering, as when researching emerging technologies for a business proposal or analyzing multiple scientific papers for a research project. The research feature can synthesize information across multiple sources with proper citations and produces a longer final report.