Skip to main content

Use voice mode

Voice mode allows you to have complete spoken conversations with Claude. Instead of typing a prompt and reading a written response, you can speak to Claude and listen to its responses, making it easier to use when your hands are busy but your mind isn't.

Voice mode is available to all plans (Free, Pro, Max, Ultra, Team, and Enterprise) on Claude Mobile (iOS and Android), Claude Desktop, and the web, but is built to work best from your phone. You can also talk with Claude from your Apple Watch. Learn more about Claude for Apple Watch.

What is voice mode?

Voice mode transforms how you interact with Claude by:

  • Allowing you to speak to Claude and hear Claude's voice responses.

  • Seamlessly switch between text and voice within the same conversation.

  • Using web search and the tools you've connected, like Gmail, Google Calendar, Google Docs, and Slack, during a voice conversation.

  • Talking with Claude in many more languages.

  • Giving Claude tasks, like making a presentation, and talking while it works (Pro, Max, Ultra, and Team plans).

Enable voice mode

On the web and Claude Desktop

  1. Log in to your Claude account and start a new chat.

  2. Tap the sound wave symbol in the lower right corner of the chat window to activate voice mode.

  3. Start talking and see your prompt automatically populate in the chat input.

  4. Once you finish telling Claude your prompt, it will respond to continue the conversation.

  5. Claude will remain in voice mode until you click the “Stop” button in the lower right corner of the chat window.

On mobile (iOS and Android)

  1. Open the Claude app on your device.

  2. Tap the voice mode icon (sound wave symbol next to the microphone icon) in the text input field.

  3. Choose a voice to personalize your experience.

  4. Start speaking to begin your conversation.


Use voice mode

Note: Voice conversations count toward your regular usage limits based on your subscription plan.

Voice mode offers two ways to talk with Claude, depending on your environment.

Hands-free mode

In hands-free mode, Claude listens continuously and responds to natural pauses in your speech. This is the default mode—just start talking, and Claude will respond when you finish a thought.

Hands-free mode works best in quiet environments. Claude is designed to handle natural pauses without cutting you off, so you can speak at your own pace without rushing.

If Claude does interrupt you, simply start speaking again—Claude will stop and listen.

Push-to-talk mode

If you're in a noisy environment or Claude is having trouble distinguishing your voice from background sounds, switch to push-to-talk mode. In this mode, you hold a button while speaking and release it when you're done.

Push-to-talk gives you more control over when Claude listens, which makes it more reliable in challenging environments like busy streets, crowded rooms, or when other people are talking nearby.

Choose a voice

Claude offers several voice options you can choose from when you first start voice mode. Each language has its own voices.

To change the voice later:

  • On the web and desktop: Go to Settings > Capabilities and scroll down to Voice settings. If Voice isn't there, go to Settings > General instead. Select your preferred voice from the options. You’ll hear a preview when you click each option; click it again to stop the preview.

  • On mobile: While in voice mode, tap the gear in the top right corner (on iPhone, it's at the bottom left in some chats). Then choose your preferred voice and speed.

Choose a language

Voice mode supports these languages on all plans, on Claude Mobile, Claude Desktop, and the web. Languages other than English are in beta.

Amharic, Arabic, Belarusian, Bosnian, Bulgarian, Cantonese, Catalan, Chinese (Mandarin), Croatian, Czech, Danish, Dutch, Egyptian Arabic, English, Estonian, Finnish, French, German, Greek, Hebrew, Hindi, Hungarian, Indonesian, Italian, Japanese, Kannada, Korean, Latvian, Macedonian, Malay, Marathi, Norwegian, Persian, Polish, Portuguese, Romanian, Russian, Serbian, Slovak, Slovenian, Spanish, Swahili, Swedish, Tagalog, Tamil, Telugu, Thai, Turkish, Ukrainian, Urdu

To set your voice language:

  • On mobile: Go to Settings > Voice and dictation, then tap "Language" under Voice mode.

  • On the web and desktop: Go to Settings > Capabilities, then find Voice > Spoken language. If Voice isn't there, go to Settings > General, then Voice > Language.

Until you choose a language, voice mode may start in your device's language. Changing your app's display language doesn't change a voice language you've chosen. You can also ask Claude to switch languages during a voice conversation.

After a voice conversation in some languages, we may ask you how it went.

To talk in person with someone who speaks another language, you can use live translation on your phone. Learn more about live translation.

Choose a model

Voice mode can use the same Claude models you use in text chat, so it can keep up with harder questions, not just quick ones. The models available to you in voice mode follow your plan. When you turn on voice mode, it starts with the model you last used in text chat (for example, Sonnet, Opus, Haiku) and will automatically switch to the latest generation of that model.

Tap or click on the model selector when you're in voice mode to switch models during a conversation. You’ll choose a model without picking a specific generation. Voice mode can use a different effort level from the one you picked in text chat. If effort appears in the model selector while you're in voice mode, you can change it there.

Note: Claude Fable is not currently available in voice mode.

Switch between text and voice

You can switch between text and voice within the same conversation. Your previous context carries over, so you don't lose anything when you switch. This is useful when you start a conversation by typing but want to continue hands-free, or when you need to type something specific (like a URL or code) mid-conversation.

Use your connected tools

In voice mode, Claude can use the tools you've connected, like Gmail, Google Calendar, Google Docs, and Slack. You can ask Claude to catch you up on your email, check your calendar before a meeting, or summarize a thread without leaving the conversation. Connected tools work the same way in voice mode as they do in text chat and follow the rules of your plan. On the Free plan you can connect one tool, and paid plans can connect more.

Note: Not every result can be shown on screen in voice mode, and using several tools at once can add a short delay.

Give Claude tasks in voice mode

In voice mode, you can ask Claude to make or update things like documents, presentations, and spreadsheets, and keep talking while it works.

Giving Claude tasks in voice mode is available on Pro, Max, Ultra, and Team plans. It works on Claude Mobile, Claude Desktop, the web, and CarPlay. It isn't available on Free or Enterprise plans, or in Claude for Apple Watch.

To give Claude a task:

  1. Start voice mode in a chat.

  2. Say what you need. For example, "I'm meeting a customer tomorrow. Find my notes from our last few calls and make me some slides."

  3. Keep talking while Claude works. Claude tells you about the results during the conversation.

  4. Open the finished work in the same chat.

Note: Tasks count toward your usage limits, so you may reach them sooner than in a regular voice conversation.

Use cases

Voice mode is particularly useful for:

  • Daily planning. Have Claude brief you on what's coming up while you get ready for the day.

  • Learning. Explore new topics through conversation while commuting, exercising, or doing chores.

  • Creative thinking. Think out loud with Claude to develop ideas when typing would slow you down.

  • Preparation. Practice for interviews or important conversations through natural dialogue.

  • Capturing ideas. Talk through thoughts the moment they come to you, wherever you are.

Tips for a good experience

  • Start in a quiet space. Hands-free mode works best when Claude can detect only one voice, so if you're in a noisy or crowded environment, switch to push-to-talk.

  • Speak naturally. You don't need to speak slowly or pause artificially. Claude is designed to follow natural speech patterns.

  • Break up complex questions. For multi-part questions, it can help to ask them one at a time rather than all at once.

  • Interrupt if needed. If Claude is going in the wrong direction, just start talking. Claude will stop and listen.

Safety measures in voice mode

Voice mode has been developed with safety as a top priority. Several safeguards have been implemented to mitigate potential risks:

  • Limited voice options: Choose from a preset, limited selection of voices. This prevents voice cloning or impersonation. The system is designed specifically to avoid mimicking specific individuals or personalizing voice outputs.

  • Generative by design: Claude is designed to generate original responses rather than reproduce text exactly or mimic specific speech patterns, which prevents impersonation.

  • Full policy compliance: Our usage policy remains fully enforced in voice mode, with all standard model misuse detection and enforcement systems actively monitoring interactions.

Your voice recordings

By default, we don't keep the audio from your voice conversations. Your speech is converted to text, the recording is deleted, and the transcript is saved in your chat history.

On Free, Pro, Max, and Ultra plans, you can choose to share your voice recordings to help us improve voice mode and dictation. Learn more in Share your voice recordings with Anthropic.


Troubleshooting

Claude isn't recognizing my voice correctly

  • Make sure you're in a reasonably quiet environment, or switch to push-to-talk mode.

  • Check that your device's microphone permissions are enabled for Claude.

  • Speak clearly and at a normal pace.

Voice responses sound choppy or cut out

  • Check your internet connection. Voice mode works best on a stable connection.

  • Close other apps that might be using significant system resources.

  • Make sure your device has enough battery — voice processing uses more power than text.

Claude stops responding in voice mode

  • Check whether you've reached your usage limits.

  • Try leaving voice mode and re-entering.

  • Make sure your internet connection is stable.

Claude keeps interrupting me

  • Try pausing less between thoughts, or switch to push-to-talk mode for more control over when Claude listens.

  • Move to a quieter environment if possible — background noise can sometimes cause false interruptions.

Update the Claude app to use voice mode

Voice mode needs a recent version of Claude for iOS or Claude for Android. Update the app, then try again:

You may see a different error in CarPlay or on a very old version of the app. If your organization manages your app, ask your IT team to update it.


Frequently asked questions

Will my voice conversations be saved?

Yes, as text. The transcript is saved in your chat history just like a typed chat. The audio itself isn't kept unless you choose to share it. On Apple Watch, your iPhone sharing choice applies. With "Ask each time," the watch doesn't ask, so nothing is shared, and any recording is typically deleted within two days. Learn more in Share your voice recordings with Anthropic.

What's the difference between dictation and voice mode?

Dictation converts your speech to text so you can type prompts by speaking. Voice mode is a full two-way conversation — you speak to Claude, and Claude speaks back.

Can I use voice mode in languages other than English?

Yes. See Choose a language in this article for the full list and how to set yours.

Can I use voice mode with Claude Cowork or Claude Code?

In the new Claude experience, voice mode works in any conversation, including ones where Claude is working on a task. In Claude Cowork, dictation is available but voice mode isn't.

In Claude Code, you can talk to Claude in a voice call. Voice calls are in beta on Pro, Max, Ultra, and Team plans, on the web, in Claude Desktop, and on Claude Mobile (iOS and Android).

To start a voice call:

  1. Open a Claude Code session in Claude Desktop or at claude.ai/code. On Claude Mobile, open a cloud session.

  2. Click "Talk to Claude" in the prompt box. On Claude Mobile, tap the voice mode icon (sound wave symbol).

  3. Start talking. Claude answers out loud and passes your requests to the session. Permission prompts and plan approvals still appear on screen for you to answer.

  4. To hang up, click "End call." On Claude Mobile, tap the X.

If you don't see the voice mode icon in a cloud session on Claude Mobile, update the app.

Learn more about voice calls in Claude Code.

Can I turn off voice mode for my organization?

Yes. On Team and Enterprise plans, an Owner or Primary Owner can turn off voice mode in Organization settings > Capabilities. This also turns off voice calls in Claude Code. It doesn't turn off dictation or read aloud.

Did this answer your question?