# Use voice mode

Voice mode allows you to have complete spoken conversations with Claude. Instead of typing a prompt and reading a written response, you can speak to Claude and listen to its responses, making it easier to use when your hands are busy but your mind isn't.

Voice mode is a beta feature available to all plans (Free, Pro, Max, Team, and Enterprise) on Claude Mobile (iOS and Android), Claude Desktop, and the web, but is built to work best from your phone.

## What is voice mode?

Voice mode transforms how you interact with Claude by:

- Allowing you to speak to Claude and hear Claude's voice responses.

- Seamlessly switch between text and voice within the same conversation.

- Using web search and the tools you've connected, like Gmail, Google Calendar, Google Docs, and Slack, during a voice conversation.

- Talking with Claude in many more languages

## Enable voice mode

### On the web and Claude Desktop

1. Log in to your Claude account and start a new chat.

2. Tap the sound wave symbol in the lower right corner of the chat window to activate voice mode:

![](https://downloads.intercomcdn.com/i/o/lupk8zyo/2042358620/1bf2311353615c1c494da1312a17/124b93a8-0a9b-4c84-9d1f-ede6ca3498dd?expires=1789461000&amp;signature=20f10cc9394309204c74e558486ced0560bd9529991c6704c0f8f3c5a583c15e&amp;req=diAjFMp7lYddWfMW1HO4zZyGrsd2vVYQF6uXnTLMvvC88YzzTuU2Bk5PsBEB%0AJnIt%0A)

3. Start talking and see your prompt automatically populate in the chat input.

4. Once you finish telling Claude your prompt, it will respond to continue the conversation.

5. Claude will remain in voice mode until you click the “Stop” button in the lower right corner of the chat window:

![](https://downloads.intercomcdn.com/i/o/lupk8zyo/2042352060/162f9e61f7fbeb689201dfc1cac1/6a7fafb2-31df-43be-a43f-0059d735e3c4?expires=1789461000&amp;signature=ddc1ffc1b10ffe48ceea01aeccacee1d1f9b3e1e4527964073122d3a3064cab2&amp;req=diAjFMp7n4FZWfMW1HO4zU6VRfTOTr1pxNdRzYWrfF5SpaxMiEcuMdLtihyM%0Avcx46rxX1gmg%2B3BF9Iw%3D%0A)

### On mobile (iOS and Android)

1. Open the Claude app on your device.

2. Tap the voice mode icon (sound wave symbol next to the microphone icon) in the text input field:

![](https://downloads.intercomcdn.com/i/o/lupk8zyo/2042359690/68879db64559ecf87991f73ce058/671ff972-9e08-4686-bc04-955dab4b2de3?expires=1789461000&amp;signature=3702ae02ce05963b68f9f5c6821aea5d8d822f53f0328838b7e2261dabc82b98&amp;req=diAjFMp7lIdWWfMW1HO4zQTUIf1%2BltlOD%2FRXAPlQ7LYXQUQcshnSY%2F%2FP6x61%0A%2B5hG%0A)

3. Choose a voice to personalize your experience.

4. Start speaking to begin your conversation.

---

## Use voice mode

**Note:** Voice conversations count toward your regular usage limits based on your subscription plan.

Voice mode offers two ways to talk with Claude, depending on your environment.

### Hands-free mode

In hands-free mode, Claude listens continuously and responds to natural pauses in your speech. This is the default mode—just start talking, and Claude will respond when you finish a thought.

Hands-free mode works best in quiet environments. Claude is designed to handle natural pauses without cutting you off, so you can speak at your own pace without rushing.

If Claude does interrupt you, simply start speaking again—Claude will stop and listen.

### Push-to-talk mode

If you're in a noisy environment or Claude is having trouble distinguishing your voice from background sounds, switch to push-to-talk mode. In this mode, you hold a button while speaking and release it when you're done.

Push-to-talk gives you more control over when Claude listens, which makes it more reliable in challenging environments like busy streets, crowded rooms, or when other people are talking nearby.

## Choose a voice

Claude offers several voice options you can choose from when you first start voice mode.

To change the voice later:

- **On the web and desktop:** Go to **[Settings > General](https://claude.ai/new#settings/general)** and scroll down to **Voice settings**. Select your preferred voice from the options. You’ll hear a preview when you click each option; click it again to stop the preview.

- **On mobile:** Click the settings button in the bottom left corner while chatting with Claude in voice mode, then tap your preferred voice and pace:

![](https://downloads.intercomcdn.com/i/o/lupk8zyo/2042352063/25eca25bcfd573ecab30dd53158c/074454a6-fa5a-4c49-8b19-02d434b4ca50?expires=1789461000&amp;signature=9532ef92934304b19a21893fc944cecd882007243d56502094f0866f2e92a2f0&amp;req=diAjFMp7n4FZWvMW1HO4zZ3%2FGGORZlEKy8OQfYsvK3xuXX%2F53x89sYt%2Bo4dJ%0ADTQ3%2Fx%2FHuismu3iza2c%3D%0A)

## Choose a model

Voice mode can use the same Claude models you use in text chat, so it can keep up with harder questions, not just quick ones. The models available to you in voice mode follow your plan. When you turn on voice mode, it starts with the model you last used in text chat (for example, Sonnet, Opus, Haiku) and will automatically switch to the latest generation of that model.

Tap or click on the model selector when you're in voice mode to switch models during a conversation. You’ll choose a model without picking a specific generation.

**Note:** Claude Fable is not currently available in voice mode.

## Switch between text and voice

You can switch between text and voice within the same conversation. Your previous context carries over, so you don't lose anything when you switch. This is useful when you start a conversation by typing but want to continue hands-free, or when you need to type something specific (like a URL or code) mid-conversation.

## Use your connected tools

In voice mode, Claude can use the tools you've connected, like Gmail, Google Calendar, Google Docs, and Slack. You can ask Claude to catch you up on your email, check your calendar before a meeting, or summarize a thread without leaving the conversation. Connected tools work the same way in voice mode as they do in text chat and follow the rules of your plan. On the Free plan you can connect one tool, and paid plans can connect more.

**Note:** Not every result can be shown on screen in voice mode, and using several tools at once can add a short delay.

## Use cases

Voice mode is particularly useful for:

- **Daily planning.** Have Claude brief you on what's coming up while you get ready for the day.

- **Learning.** Explore new topics through conversation while commuting, exercising, or doing chores.

- **Creative thinking.** Think out loud with Claude to develop ideas when typing would slow you down.

- **Preparation.** Practice for interviews or important conversations through natural dialogue.

- **Capturing ideas.** Talk through thoughts the moment they come to you, wherever you are.

## Tips for a good experience

- **Start in a quiet space.** Hands-free mode works best when Claude can detect only one voice, so if you're in a noisy or crowded environment, switch to push-to-talk.

- **Speak naturally.** You don't need to speak slowly or pause artificially. Claude is designed to follow natural speech patterns.

- **Break up complex questions.** For multi-part questions, it can help to ask them one at a time rather than all at once.

- **Interrupt if needed.** If Claude is going in the wrong direction, just start talking. Claude will stop and listen.

## Safety measures in voice mode

Voice mode has been developed with safety as a top priority. Several safeguards have been implemented to mitigate potential risks:

- **Limited voice options:** Choose from a preset, limited selection of voices. This prevents voice cloning or impersonation. The system is designed specifically to avoid mimicking specific individuals or personalizing voice outputs.

- **Generative by design**: Claude is designed to generate original responses rather than reproduce text exactly or mimic specific speech patterns, which prevents impersonation.

- **Full policy compliance:** Our usage policy remains fully enforced in voice mode, with all standard model misuse detection and enforcement systems actively monitoring interactions.

---

## Troubleshooting

### Claude isn't recognizing my voice correctly

- Make sure you're in a reasonably quiet environment, or switch to push-to-talk mode.

- Check that your device's microphone permissions are enabled for Claude.

- Speak clearly and at a normal pace.

### Voice responses sound choppy or cut out

- Check your internet connection. Voice mode works best on a stable connection.

- Close other apps that might be using significant system resources.

- Make sure your device has enough battery — voice processing uses more power than text.

### Claude stops responding in voice mode

- Check whether you've reached your usage limits.

- Try leaving voice mode and re-entering.

- Make sure your internet connection is stable.

### Claude keeps interrupting me

- Try pausing less between thoughts, or switch to push-to-talk mode for more control over when Claude listens.

- Move to a quieter environment if possible — background noise can sometimes cause false interruptions.

---

## Frequently asked questions

### Will my voice conversations be saved?

Yes. Textual transcripts of your audio conversations are saved in your chat history just like text conversations.

### What's the difference between dictation and voice mode?

Dictation converts your speech to text so you can type prompts by speaking. Voice mode is a full two-way conversation — you speak to Claude, and Claude speaks back.

### Can I use voice mode in languages other than English?

Yes. Voice mode supports many more languages, on all plans and on Claude Mobile, Claude Desktop, and web. Support for languages other than English is in beta.

To set your voice language, go to **[Settings > General](https://claude.ai/new#settings/general)**, then find **Voice > Language** and choose a language. Changing your app's display language doesn't change your voice language, so set it here. You can also ask Claude to switch languages during a voice conversation.

### Can I use voice mode with Claude Cowork or Claude Code?

No. While dictation is available in Claude Cowork and Code, voice mode is not. This also means Claude voice mode will not be able to reference the projects and skills you have set up in Cowork.

### Can Enterprise Admins disable voice mode for their organizations?

If you are an Enterprise owner and would like to disable voice mode for your organization, please **[reach out to Support](https://support.claude.com/en/articles/9015913-how-to-get-support)**.