Voice mode allows you to have complete spoken conversations with Claude. Instead of typing a prompt and reading a written response, you can speak to Claude and listen to its responses, making it easier to use when your hands are busy but your mind isn't.
Voice mode is available to all plans (Free, Pro, Max, Ultra, Team, and Enterprise) on Claude Mobile (iOS and Android), Claude Desktop, and the web, but is built to work best from your phone. You can also talk with Claude from your Apple Watch. Learn more about Claude for Apple Watch.
What is voice mode?
Voice mode transforms how you interact with Claude by:
Allowing you to speak to Claude and hear Claude's voice responses.
Seamlessly switch between text and voice within the same conversation.
Using web search and the tools you've connected, like Gmail, Google Calendar, Google Docs, and Slack, during a voice conversation.
Talking with Claude in many more languages.
Giving Claude tasks, like making a presentation, and talking while it works (Pro, Max, Ultra, and Team plans).
Enable voice mode
On the web and Claude Desktop
Log in to your Claude account and start a new chat.
Tap the sound wave symbol in the lower right corner of the chat window to activate voice mode.
Start talking and see your prompt automatically populate in the chat input.
Once you finish telling Claude your prompt, it will respond to continue the conversation.
Claude will remain in voice mode until you click the “Stop” button in the lower right corner of the chat window.
On mobile (iOS and Android)
Open the Claude app on your device.
Tap the voice mode icon (sound wave symbol next to the microphone icon) in the text input field.
Choose a voice to personalize your experience.
Start speaking to begin your conversation.
Use voice mode
Note: Voice conversations count toward your regular usage limits based on your subscription plan.
Voice mode offers two ways to talk with Claude, depending on your environment.
Hands-free mode
In hands-free mode, Claude listens continuously and responds to natural pauses in your speech. This is the default mode—just start talking, and Claude will respond when you finish a thought.
Hands-free mode works best in quiet environments. Claude is designed to handle natural pauses without cutting you off, so you can speak at your own pace without rushing.
If Claude does interrupt you, simply start speaking again—Claude will stop and listen.
Push-to-talk mode
If you're in a noisy environment or Claude is having trouble distinguishing your voice from background sounds, switch to push-to-talk mode. In this mode, you hold a button while speaking and release it when you're done.
Push-to-talk gives you more control over when Claude listens, which makes it more reliable in challenging environments like busy streets, crowded rooms, or when other people are talking nearby.
Choose a voice
Claude offers several voice options you can choose from when you first start voice mode. Each language has its own voices.
To change the voice later:
On the web and desktop: Go to Settings > Capabilities and scroll down to Voice settings. If Voice isn't there, go to Settings > General instead. Select your preferred voice from the options. You’ll hear a preview when you click each option; click it again to stop the preview.
On mobile: While in voice mode, tap the gear in the top right corner (on iPhone, it's at the bottom left in some chats). Then choose your preferred voice and speed.
Choose a language
Voice mode supports these languages on all plans, on Claude Mobile, Claude Desktop, and the web. Languages other than English are in beta.
Amharic, Arabic, Belarusian, Bosnian, Bulgarian, Cantonese, Catalan, Chinese (Mandarin), Croatian, Czech, Danish, Dutch, Egyptian Arabic, English, Estonian, Finnish, French, German, Greek, Hebrew, Hindi, Hungarian, Indonesian, Italian, Japanese, Kannada, Korean, Latvian, Macedonian, Malay, Marathi, Norwegian, Persian, Polish, Portuguese, Romanian, Russian, Serbian, Slovak, Slovenian, Spanish, Swahili, Swedish, Tagalog, Tamil, Telugu, Thai, Turkish, Ukrainian, Urdu
To set your voice language:
On mobile: Go to Settings > Voice and dictation, then tap "Language" under Voice mode.
On the web and desktop: Go to Settings > Capabilities, then find Voice > Spoken language. If Voice isn't there, go to Settings > General, then Voice > Language.
Until you choose a language, voice mode may start in your device's language. Changing your app's display language doesn't change a voice language you've chosen. You can also ask Claude to switch languages during a voice conversation.
After a voice conversation in some languages, we may ask you how it went.
To talk in person with someone who speaks another language, you can use live translation on your phone. Learn more about live translation.
Choose a model
Voice mode can use the same Claude models you use in text chat, so it can keep up with harder questions, not just quick ones. The models available to you in voice mode follow your plan. When you turn on voice mode, it starts with the model you last used in text chat (for example, Sonnet, Opus, Haiku) and will automatically switch to the latest generation of that model.
Tap or click on the model selector when you're in voice mode to switch models during a conversation. You’ll choose a model without picking a specific generation. Voice mode can use a different effort level from the one you picked in text chat. If effort appears in the model selector while you're in voice mode, you can change it there.
Note: Claude Fable is not currently available in voice mode.
Switch between text and voice
You can switch between text and voice within the same conversation. Your previous context carries over, so you don't lose anything when you switch. This is useful when you start a conversation by typing but want to continue hands-free, or when you need to type something specific (like a URL or code) mid-conversation.
Use your connected tools
In voice mode, Claude can use the tools you've connected, like Gmail, Google Calendar, Google Docs, and Slack. You can ask Claude to catch you up on your email, check your calendar before a meeting, or summarize a thread without leaving the conversation. Connected tools work the same way in voice mode as they do in text chat and follow the rules of your plan. On the Free plan you can connect one tool, and paid plans can connect more.
Note: Not every result can be shown on screen in voice mode, and using several tools at once can add a short delay.
Give Claude tasks in voice mode
In voice mode, you can ask Claude to make or update things like documents, presentations, and spreadsheets, and keep talking while it works.
Giving Claude tasks in voice mode is available on Pro, Max, Ultra, and Team plans. It works on Claude Mobile, Claude Desktop, the web, and CarPlay. It isn't available on Free or Enterprise plans, or in Claude for Apple Watch.
To give Claude a task:
Start voice mode in a chat.
Say what you need. For example, "I'm meeting a customer tomorrow. Find my notes from our last few calls and make me some slides."
Keep talking while Claude works. Claude tells you about the results during the conversation.
Open the finished work in the same chat.
Note: Tasks count toward your usage limits, so you may reach them sooner than in a regular voice conversation.
Use cases
Voice mode is particularly useful for:
Daily planning. Have Claude brief you on what's coming up while you get ready for the day.
Learning. Explore new topics through conversation while commuting, exercising, or doing chores.
Creative thinking. Think out loud with Claude to develop ideas when typing would slow you down.
Preparation. Practice for interviews or important conversations through natural dialogue.
Capturing ideas. Talk through thoughts the moment they come to you, wherever you are.
Tips for a good experience
Start in a quiet space. Hands-free mode works best when Claude can detect only one voice, so if you're in a noisy or crowded environment, switch to push-to-talk.
Speak naturally. You don't need to speak slowly or pause artificially. Claude is designed to follow natural speech patterns.
Break up complex questions. For multi-part questions, it can help to ask them one at a time rather than all at once.
Interrupt if needed. If Claude is going in the wrong direction, just start talking. Claude will stop and listen.
Safety measures in voice mode
Voice mode has been developed with safety as a top priority. Several safeguards have been implemented to mitigate potential risks:
Limited voice options: Choose from a preset, limited selection of voices. This prevents voice cloning or impersonation. The system is designed specifically to avoid mimicking specific individuals or personalizing voice outputs.
Generative by design: Claude is designed to generate original responses rather than reproduce text exactly or mimic specific speech patterns, which prevents impersonation.
Full policy compliance: Our usage policy remains fully enforced in voice mode, with all standard model misuse detection and enforcement systems actively monitoring interactions.
Your voice recordings
By default, we don't keep the audio from your voice conversations. Your speech is converted to text, the recording is deleted, and the transcript is saved in your chat history.
On Free, Pro, Max, and Ultra plans, you can choose to share your voice recordings to help us improve voice mode and dictation. Learn more in Share your voice recordings with Anthropic.
Troubleshooting
Claude isn't recognizing my voice correctly
Make sure you're in a reasonably quiet environment, or switch to push-to-talk mode.
Check that your device's microphone permissions are enabled for Claude.
Speak clearly and at a normal pace.
Voice responses sound choppy or cut out
Check your internet connection. Voice mode works best on a stable connection.
Close other apps that might be using significant system resources.
Make sure your device has enough battery — voice processing uses more power than text.
Claude stops responding in voice mode
Check whether you've reached your usage limits.
Try leaving voice mode and re-entering.
Make sure your internet connection is stable.
Claude keeps interrupting me
Try pausing less between thoughts, or switch to push-to-talk mode for more control over when Claude listens.
Move to a quieter environment if possible — background noise can sometimes cause false interruptions.
Update the Claude app to use voice mode
Voice mode needs a recent version of Claude for iOS or Claude for Android. Update the app, then try again:
Update Claude for iOS (requires iOS 18 or later)
Update Claude for Android (requires Android 8.0 or later)
You may see a different error in CarPlay or on a very old version of the app. If your organization manages your app, ask your IT team to update it.
Frequently asked questions
Will my voice conversations be saved?
Yes, as text. The transcript is saved in your chat history just like a typed chat. The audio itself isn't kept unless you choose to share it. On Apple Watch, your iPhone sharing choice applies. With "Ask each time," the watch doesn't ask, so nothing is shared, and any recording is typically deleted within two days. Learn more in Share your voice recordings with Anthropic.
What's the difference between dictation and voice mode?
Dictation converts your speech to text so you can type prompts by speaking. Voice mode is a full two-way conversation — you speak to Claude, and Claude speaks back.
Can I use voice mode in languages other than English?
Yes. See Choose a language in this article for the full list and how to set yours.
Can I use voice mode with Claude Cowork or Claude Code?
In the new Claude experience, voice mode works in any conversation, including ones where Claude is working on a task. In Claude Cowork, dictation is available but voice mode isn't.
In Claude Code, you can talk to Claude in a voice call. Voice calls are in beta on Pro, Max, Ultra, and Team plans, on the web, in Claude Desktop, and on Claude Mobile (iOS and Android).
To start a voice call:
Open a Claude Code session in Claude Desktop or at claude.ai/code. On Claude Mobile, open a cloud session.
Click "Talk to Claude" in the prompt box. On Claude Mobile, tap the voice mode icon (sound wave symbol).
Start talking. Claude answers out loud and passes your requests to the session. Permission prompts and plan approvals still appear on screen for you to answer.
To hang up, click "End call." On Claude Mobile, tap the X.
If you don't see the voice mode icon in a cloud session on Claude Mobile, update the app.
Learn more about voice calls in Claude Code.
Can I turn off voice mode for my organization?
Yes. On Team and Enterprise plans, an Owner or Primary Owner can turn off voice mode in Organization settings > Capabilities. This also turns off voice calls in Claude Code. It doesn't turn off dictation or read aloud.
