Skip to main content

Why is a coupon or promotion not available for my account?

Coupons and promotions are generally only available to users trying out a paid plan for the first time.

A "This promotion is not available for your account" error message means that you are ineligible for the promotion due to being either an active paid subscriber or having been a paid subscriber in the past.

Additionally, App Store subscribers (iOS or Android) are unable to take advantage of promotions at this time. If you are interested in transitioning from an App Store subscription to a direct subscription, you'll need to cancel and resubscribe once your current subscription term ends.

Did this answer your question?