# Get started with Claude for Education at your university \(for Owners/Admins\)

This guide helps Admins, Owners, and Primary Owners set up and manage Claude for Education at universities. Account users can find more information in our **[FAQs for student](https://support.claude.com/en/articles/11139144-faqs-on-using-claude-for-education-at-your-university)**[, **faculty**, **and other users**](https://support.claude.com/en/articles/11139144-faqs-on-using-claude-for-education-at-your-university).

**K-12 educator?** Claude for Teachers is built for you. **[Get started](https://claude.com/solutions/teachers)**.

---

## Get started

Before setting up your Claude for Education account, review these essential resources:

- **[Important considerations before enabling single sign-on (SSO) and JIT/SCIM provisioning](https://support.claude.com/en/articles/10276682)**

- **[Set up single sign-on (SSO)](https://support.claude.com/en/articles/13132885-set-up-single-sign-on-sso)**

- **[Set up JIT or SCIM provisioning](https://support.claude.com/en/articles/13133195)**

Note the following information from **[Important considerations before enabling single sign-on (SSO) and JIT/SCIM provisioning](https://support.claude.com/en/articles/10276682)**:

When enforcing SSO on your Education account, there are two distinct categories to consider for existing users who are using their university email:

1. Users with existing Free/Pro/Team accounts who ARE added to your SSO application

  - These users will maintain access to their existing Free/Pro/Team accounts

  - They will have the ability to toggle between the Education account and their previous accounts by clicking the profile icon with their initials in the bottom left corner
​

2. Users with existing Free/Pro/Team accounts who are NOT added to your SSO application

  - If "Enforce SSO for Claude.ai" is NOT enabled: These users can still access their existing accounts using the "Continue with email" option

  - If "Enforce SSO for Claude.ai" IS enabled: These users will be unable to access their existing Free/Pro/Team accounts

    - Please note, these accounts are not deleted, but can no longer be accessed as the user is unable to login via SSO.

## Enable and use Education features

After getting started with your plan, choose which Education features you’d like use and configure them in your account:

- **[Project visibility and sharing](https://support.claude.com/en/articles/9519189-project-visibility-and-sharing)**

- **[Use connectors to extend Claude's capabilities](https://support.claude.com/en/articles/11176164)**

- **[Enable and use web search](https://support.claude.com/en/articles/10684626)**

Familiarize yourself with audit logs, data retention controls, and other administrative features:

- **[How to access audit logs](https://support.claude.com/en/articles/9970975-how-to-access-audit-logs)**

- **[Purchase and manage seats on Enterprise plans](https://support.claude.com/en/articles/13393991)**

- **[Configure custom data retention controls](https://support.claude.com/en/articles/10440198)**

- **[Manage user feedback settings](https://support.claude.com/en/articles/10504844)**

- **[How can I disable public projects?](https://support.claude.com/en/articles/9927533-how-can-i-disable-public-projects)**

## Set up support paths

Anthropic Support assists Primary Owners and Owners directly. See **[How to get support](https://support.claude.com/en/articles/9015913-how-to-get-support)** for more information on your support options.

Individual users should follow one of two paths to receive support:

1. Self-serve with our **[Help Center](https://support.claude.com/en/)**.

2. Escalate questions through university support channels.

We recommend setting up a documented support channel for any user escalations prior to going live at your university.

In addition, share the **[FAQs on using Claude for Education at your university](https://support.claude.com/en/articles/11139144-faqs-on-using-claude-for-education-at-your-university)** to help users get started successfully.

## Privacy and data retention

Visit our **[Privacy Center](https://privacy.claude.com/en/collections/10663361-commercial-customers)** for comprehensive information about your account's data retention and handling. The Privacy Center includes:

- FAQs on Anthropic's policies

- Terms of service details

- Privacy controls information