Skip to main content

Claude 4 Invite Sweepstakes Official Rules

Updated over 3 weeks ago

By entering the Claude 4 Invite Sweepstakes, you accept and agree to these Official Rules and the decisions of Anthropic, PBC (“Anthropic”) which shall be final in all matters.

  1. NO PURCHASE NECESSARY TO ENTER OR WIN.

  2. HOW TO ENTER. Beginning on May 22nd, 2025 at 9am ET through June 4th, 2025 at 9am ET, log into your Claude.ai account and navigate to https://claude.ai/invite to find your unique referral link. For each unique person who signs up for a first-time Claude.ai account using your unique referral link and sends at least one message to Claude, you will be entered into the sweepstakes pool. No more than 100 entries per user. Use of any robotic, automatic, programmed, or similar entry method or entering more than the number of times permitted will void all entries and result in disqualification. You may not enter more times than indicated by using multiple email addresses, identities, or devices in an attempt to circumvent the rules.

  3. ELIGIBILITY. To participate, you must (i) have a registered Claude.ai account, (ii) reside in the United States (excluding Florida, New York, and Rhode Island), Argentina, Austria, Barbados, Bermuda, France, Germany, Ireland, Japan, Latvia, New Zealand, Serbia, South Africa, South Korea, Switzerland, or the United Kingdom, and (iii) be at least 18 years of age. Employees of Anthropic, PBC and its affiliates and their immediate family members are not eligible. Void where prohibited.

  4. DRAWING. Anthropic will conduct a random drawing from among all eligible entries received to select 5 winners every day for 10 days starting on or about May 27th, 2025. Potential winners will be notified by email and must respond with the requested information within 72 hours of the date notice is sent. Failure to respond within the applicable time period will result in forfeiture of prize and Anthropic shall have the option to award the prize to an alternate winner. The return of any prize notification or prize as undeliverable may result in disqualification and an alternate winner may be selected.

  5. PRIZES. Four month subscription to Claude Max 5x Plan (approximate value: $400). Total prize value: approximately $40,000. Current subscribers will receive a pro-rata refund for remaining subscription time. Non-paying users will receive the subscription at no cost. Limit one prize per person. No substitution or transfer of prize permitted by winner.

  6. PRIVACY. Anthropic will use your email address and referral link information to administer the contest as set forth in our Privacy Policy.

  7. LIMITATION OF LIABILITY. By entering this sweepstakes, you waive all right to, and hold Anthropic harmless from, any claim, liability, loss, damage (including punitive, incidental, and consequential damages), or expense (including attorneys’ fees) arising out of or in connection with participation in this sweepstakes or the acceptance, use, or misuse of any prize. SOME JURISDICTIONS DO NOT ALLOW THE LIMITATIONS OR EXCLUSION OF LIABILITY FOR INCIDENTAL OR CONSEQUENTIAL DAMAGES, SO THE ABOVE MAY NOT APPLY TO YOU.

  8. CHOICE OF LAW. These Official Rules will be governed by, and construed and interpreted in accordance with, the laws of the State of California without giving effect to conflict of law principles. You and Anthropic agree that any disputes arising out of or relating to these Official Rules will be resolved exclusively in the state or federal courts located in San Francisco, California, and you and Anthropic submit to the personal and exclusive jurisdiction of those courts. By accessing our Services, you waive any claims that may arise under the laws of other jurisdictions.

Did this answer your question?