Skip to main content

Use Claude Code with your Pro, Max, or Ultra plan

This article applies to individual consumers using Pro, Max, or Ultra plan subscriptions to access Claude Code. If you’re a member of a Team or Enterprise plan organization, see Use Claude Code with your Team or Enterprise plan.

What is Claude Code?

Claude Code is a coding tool that gives you access to Claude models directly in your terminal or supported IDE, allowing you to delegate complex coding tasks while maintaining transparency and control. With Pro, Max, and Ultra plans, you now have access to both Claude on the web, desktop, and mobile apps and Claude Code in your terminal with one unified subscription.

Why use Claude and Claude Code?

Use two powerful AI products in one simple subscription.

  • Use Claude for writing, research, analysis, and more—at work and at home.

  • Use Claude Code for your terminal-based coding workflows.


How to connect Claude Code to your Pro, Max, or Ultra plan

  1. Ensure you have an active Pro, Max, or Ultra plan subscription

  2. Install Claude Code

  3. Authenticate with your Claude credentials

    • When prompted during setup or first use, log in with the same credentials you use for Claude.

    • This will connect your Pro, Max, or Ultra plan subscription to Claude Code.

    • If you're already logged in to Claude Code via Claude Console PAYG, run /login from within Claude Code to switch to your subscription plan.

Having trouble using your Pro, Max, or Ultra plan to access Claude Code?

If you're not seeing the option to authenticate with your preferred account, follow these steps to update Claude Code:

  1. Log out of your active session completely using the /logout command.

  2. Run claude update.

  3. Restart your terminal completely for the change to take effect.

  4. Run claude and select the correct account to use Claude Code.

Important: If you have an ANTHROPIC_API_KEY environment variable set on your system, Claude Code will use this API key for authentication instead of your Claude subscription (Pro, Max, Ultra, Team, or Enterprise plans), resulting in API usage charges rather than using your subscription's included usage. See this article for more information: Managing API key environment variables in Claude Code.

Use Claude Code in your IDE

Your Pro, Max, or Ultra plan also covers Claude Code in supported IDEs, including VS Code, Cursor and other VS Code forks, and JetBrains IDEs like IntelliJ and PyCharm. Log in with the same Claude credentials you use in the terminal. IDE usage counts toward the same usage limits shared across Claude and Claude Code.

To install and set up the extension for your IDE, see Platforms and integrations in our Claude Code Docs.


What happens when you hit usage limits

Pro and Max plans have a five-hour session limit and a weekly limit. Ultra plans have a weekly limit, and verified Ultra accounts don't have a five-hour session limit. Learn more.

Max and Ultra plans also have a separate weekly limit for Fable. These limits are shared across Claude and Claude Code, meaning all activity in both tools counts against the same limits. To help you monitor your usage, you’ll see warning messages as you approach any limit.

If you reach your five-hour session limit while Claude Code is partway through a response, it may keep working briefly so it can finish the step in progress instead of stopping mid-step. While this happens, you’ll see “Usage limit reached · wrapping up” in Claude Code. This wrap-up allowance is small and capped, and the usage counts toward your weekly limit. It applies only to a response that’s already in progress, not to a new message you send after reaching your limit.

On the Pro plan, it applies up to once per weekly usage period. On the Max plan, it can apply each time you reach a five-hour session limit, within your weekly limit. Verified Ultra accounts don't have a five-hour limit, so the wrap-up allowance doesn't apply. If your Ultra account has a temporary limit, the wrap-up allowance works the same way as on the Max plan until the limit is removed.

It’s rolling out gradually, so it may not be available on your account yet. Learn more about the Claude Code wrap-up allowance.

When you reach your usage limits, you can select from a few options based on your needs:

Pro plan users

  • Consider upgrading to the Max plan if you consistently hit limits and need more capacity for larger repositories.

  • Enable usage credits to keep using Claude with your Pro plan after you reach your five-hour session limit or your weekly limit.

  • Switch to a Claude Console account and purchase API usage credits for intensive coding sprints.

  • Wait until your usage limits reset.

Max plan users

  • Consider upgrading to the Ultra plan if you consistently hit limits.

  • Enable usage credits to keep using Claude with your Max plan after you reach your five-hour session limit, your general weekly limit, or your separate weekly limit for Fable.

  • Switch to a Claude Console account and purchase API usage credits for intensive coding sprints.

  • Monthly API credits included with the Max plan can’t be used in Claude Code or the Claude apps, including for usage credits. Learn more about monthly API credits for Max, Ultra, and Team plans.

  • Wait until your usage limits reset.

Ultra plan users

  • Enable usage credits to keep using Claude with your Ultra plan after you reach your general weekly limit, or your separate weekly limit for Fable.

  • Switch to a Claude Console account and purchase API usage credits for intensive coding sprints.

  • Monthly API credits included with the Ultra plan can’t be used in Claude Code or the Claude apps, including for usage credits. Learn more about monthly API credits for Max, Ultra, and Team plans.

  • Wait until your usage limits reset.

For more details on efficient usage, refer to our Usage limit best practices.


Claude Code billing

Understanding two distinct systems

It's important to recognize these are separate systems:

  • Claude Code: Presents options for continuing usage through API credits.

  • Claude Console / Claude API: Contains optional auto-reload settings for API credit management where your terminal is located.

Choosing to use API credits

If you want to use API credits through Claude Code:

  • Usage will be billed at standard API rates (distinct from Pro/Max/Ultra plan pricing).

  • If auto-reload is enabled in your Console account, additional credits will be automatically added when your balance runs low.

Staying within your plan

To maintain usage strictly within your Pro, Max, or Ultra plan allocation:

  • Decline the API credit option when presented.

  • Allow your usage period to reset before continuing to use Claude Code.

  • Monitor your remaining allocation using the /status command.

Opting out of API credits for Claude Code

If you prefer to prevent the API credit option from appearing entirely:

  • Run claude auth logout in your terminal.

  • Run claude auth login and authenticate using only your Pro, Max, or Ultra plan credentials.

  • Avoid adding any Claude Console credentials during the login process.

After this, Claude Code uses your plan instead of API credits, and you won't be prompted to use API credits when you reach your limits. If you have usage credits turned on, Claude Code can still use them. To use only your plan allocation, turn off usage credits in Settings > Usage.

Managing auto-reload settings

Auto-reload functionality is managed within your Claude Console account, not through Claude Code:

  • Review your Console Billing settings to check auto-reload status.

  • Adjust these settings in the Console if you prefer to avoid automatic credit purchases.

  • Remember, auto-reload only applies when you've chosen to use API credits.

Summary

  • Claude Code maintains strict user control over billing decisions.

  • Auto-reload is an independent Claude Console feature.

  • To maintain your Pro, Max, or Ultra plan budget, simply decline API credit options when offered.

Did this answer your question?