Skip to main content

Use Claude Code with your Pro, Max, or Ultra plan

This article applies to individual consumers using Pro, Max, or Ultra plan subscriptions to access Claude Code. If you’re a member of a Team or Enterprise plan organization, see Use Claude Code with your Team or Enterprise plan.

What is Claude Code?

Claude Code is a coding tool that gives you access to Claude models directly in your terminal or supported IDE, allowing you to delegate complex coding tasks while maintaining transparency and control. With Pro, Max, and Ultra plans, you now have access to both Claude on the web, desktop, and mobile apps and Claude Code in your terminal with one unified subscription.

Why use Claude and Claude Code?

Use two powerful AI products in one simple subscription.

  • Use Claude for writing, research, analysis, and more—at work and at home.

  • Use Claude Code for your terminal-based coding workflows.


How to connect Claude Code to your Pro, Max, or Ultra plan

  1. Ensure you have an active Pro, Max, or Ultra plan subscription

  2. Install Claude Code

  3. Authenticate with your Claude credentials

    • When prompted during setup or first use, log in with the same credentials you use for Claude.

    • This will connect your Pro, Max, or Ultra plan subscription to Claude Code.

    • If you're already logged in to Claude Code via Claude Console PAYG, run /login from within Claude Code to switch to your subscription plan.

Having trouble using your Pro, Max, or Ultra plan to access Claude Code?

If you're not seeing the option to authenticate with your preferred account, follow these steps to update Claude Code:

  1. Log out of your active session completely using the /logout command.

  2. Run claude update.

  3. Restart your terminal completely for the change to take effect.

  4. Run claude and select the correct account to use Claude Code.

Important: If you have an ANTHROPIC_API_KEY environment variable set on your system, Claude Code will use this API key for authentication instead of your Claude subscription (Pro, Max, Ultra, Team, or Enterprise plans), resulting in API usage charges rather than using your subscription's included usage. See this article for more information: Managing API key environment variables in Claude Code.

Use Claude Code in your IDE

Your Pro, Max, or Ultra plan also covers Claude Code in supported IDEs, including VS Code, Cursor and other VS Code forks, and JetBrains IDEs like IntelliJ and PyCharm. Log in with the same Claude credentials you use in the terminal. IDE usage counts toward the same usage limits shared across Claude and Claude Code.

To install and set up the extension for your IDE, see Platforms and integrations in our Claude Code Docs.


What happens when you hit usage limits

Pro and Max plans have a five-hour session limit and a weekly limit. Ultra plans have a weekly limit, and verified Ultra accounts don't have a five-hour session limit. Learn more.

Max and Ultra plans also have a separate weekly limit for Fable. These limits are shared across Claude and Claude Code, meaning all activity in both tools counts against the same limits. To help you monitor your usage, you’ll see warning messages as you approach any limit.

If you reach your five-hour session limit while Claude Code is partway through a response, it may keep working briefly so it can finish the step in progress instead of stopping mid-step. While this happens, you’ll see “Usage limit reached · wrapping up” in Claude Code. This wrap-up allowance is small and capped, and the usage counts toward your weekly limit. It applies only to a response that’s already in progress, not to a new message you send after reaching your limit.

On the Pro plan, it applies up to once per weekly usage period. On the Max plan, it can apply each time you reach a five-hour session limit, within your weekly limit. Verified Ultra accounts don't have a five-hour limit, so the wrap-up allowance doesn't apply. If your Ultra account has a temporary limit, the wrap-up allowance works the same way as on the Max plan until the limit is removed.

It’s rolling out gradually, so it may not be available on your account yet. Learn more about the Claude Code wrap-up allowance.

When you reach your usage limits, you can select from a few options based on your needs:

Pro plan users

  • Consider upgrading to the Max plan if you consistently hit limits and need more capacity for larger repositories.

  • Enable usage credits to keep using Claude with your Pro plan after you reach your five-hour session limit or your weekly limit.

  • Switch to a Claude Console account and purchase API usage credits for intensive coding sprints.

  • Wait until your usage limits reset.

Max plan users

  • Consider upgrading to the Ultra plan if you consistently hit limits.

  • Enable usage credits to keep using Claude with your Max plan after you reach your five-hour session limit, your general weekly limit, or your separate weekly limit for Fable.

  • Switch to a Claude Console account and purchase API usage credits for intensive coding sprints.

  • Monthly API credits included with the Max plan can’t be used in Claude Code or the Claude apps, including for usage credits. Learn more about monthly API credits for Max, Ultra, and Team plans.

  • Wait until your usage limits reset.

Ultra plan users

  • Enable usage credits to keep using Claude with your Ultra plan after you reach your general weekly limit, or your separate weekly limit for Fable.

  • Switch to a Claude Console account and purchase API usage credits for intensive coding sprints.

  • Monthly API credits included with the Ultra plan can’t be used in Claude Code or the Claude apps, including for usage credits. Learn more about monthly API credits for Max, Ultra, and Team plans.

  • Wait until your usage limits reset.

For more details on efficient usage, refer to our Usage limit best practices.


Claude Code billing

Understanding two distinct systems

It's important to recognize these are separate systems:

  • Claude Code: Presents options for continuing usage through API credits.

  • Claude Console / Claude API: Contains optional auto-reload settings for API credit management where your terminal is located.

Choosing to use API credits

If you want to use API credits through Claude Code:

  • Usage will be billed at standard API rates (distinct from Pro/Max/Ultra plan pricing).

  • If auto-reload is enabled in your Console account, additional credits will be automatically added when your balance runs low.

Staying within your plan

To maintain usage strictly within your Pro, Max, or Ultra plan allocation:

  • Decline the API credit option when presented.

  • Allow your usage period to reset before continuing to use Claude Code.

  • Monitor your remaining allocation using the /status command.

Opting out of API credits for Claude Code

If you prefer to prevent the API credit option from appearing entirely:

  • Run claude logout in your terminal.

  • Run claude login and authenticate using only your Pro, Max, or Ultra plan credentials.

  • Avoid adding any Claude Console credentials during the login process.

This ensures Claude Code will only use your plan allocation and you won't be prompted to use API credits when you reach your limits.

Managing auto-reload settings

Auto-reload functionality is managed within your Claude Console account, not through Claude Code:

  • Review your Console Billing settings to check auto-reload status.

  • Adjust these settings in the Console if you prefer to avoid automatic credit purchases.

  • Remember, auto-reload only applies when you've chosen to use API credits.

Summary

  • Claude Code maintains strict user control over billing decisions.

  • Auto-reload is an independent Claude Console feature.

  • To maintain your Pro, Max, or Ultra plan budget, simply decline API credit options when offered.

Did this answer your question?