Skip to main content

About the Development Partner Program

The Development Partner Program is an optional, transparent way for organizations to help shape the future of Claude while maintaining control over their data.

By default, Anthropic doesn’t train our models on the data you generate when using our commercial products (e.g. Claude for Work, Claude API, etc.). Learn more about our commitments to privacy and how we handle your data in our Privacy Center.

We recognize that many organizations want to contribute to the advancement of AI technology. The Development Partner Program allows you to voluntarily choose whether you allow us to use your Claude Code sessions to improve our services, including model training. This voluntary sharing helps us enhance Claude's coding capabilities across all users, improve our models based on actual developer workflows, and advance the field of AI-assisted coding.

What is the Development Partner Program?

Through the Development Partner Program, eligible organizations can contribute to improving Claude by voluntarily sharing their Claude Code sessions with us.

Key Information

  • Under the Development Partner Program, only your Claude Code input and output tokens from the first-party Claude API are provided to us. Data sharing does not apply to Claude apps or API calls unrelated to Claude Code, when using our commercial products.

  • Your data will be stored securely for up to two years, and data used for model training will not be associated with other customer information.

  • This setting applies to all members in your organization.

  • All members in your organization will be informed that you have enrolled into the program.

  • You can leave the program at any time, but previously provided data will be stored for up to 2 years.

Accounts on our zero data retention agreement are not eligible for the program.

Opting In/Out of the Development Partner Program

For Accounts on Prepaid Billing

If you are an admin and are authorized by your organization to enter into agreements, follow these instructions.

To opt in to the Development Partner Program:

  1. From your Claude Console account, navigate to Settings > Privacy controls.

  2. Locate the Development Partner Program section

  3. Click “Join.”

After clicking join, you will be asked to agree to our Service Specific Terms for the Development Partner Program. You can disable participation anytime, but previously shared data will be retained for up to 2 years.

To opt out of the Development Partner Program:

  1. From your Claude Console account, navigate to Settings > Privacy controls.

  2. Locate the Development Partner Program section.

  3. Click “Leave.”

Note: Accounts on our zero data retention agreement are not eligible for the program and will not see the option to join the Development Partner Program in their settings.

For Organizations on Invoice Billing

Please contact your Anthropic account executive to see if you are eligible for the Development Partner Program. These organizations will not see the option to join the Development Partner Program in their settings.

Did this answer your question?