Skip to main content

About the Development Partner Program

The Development Partner Program is an optional, transparent way for organizations to help shape the future of Claude while maintaining control over their data.

By default, Anthropic doesn’t train our models on the data you generate when using our commercial products (e.g. Claude Enterprise, Claude API, etc.). Learn more about our commitments to privacy and how we handle your data in our Privacy Center.

We recognize that many organizations want to contribute to the advancement of AI technology. The Development Partner Program allows you to voluntarily choose whether you allow us to use your Claude Code sessions to improve our services, including model training. This voluntary sharing helps us enhance Claude's coding capabilities across all users, improve our models based on actual developer workflows, and advance the field of AI-assisted coding.

What is the Development Partner Program?

Through the Development Partner Program, eligible organizations can contribute to improving Claude by voluntarily sharing their Claude Code sessions with us.

Key information

  • Under the Development Partner Program, only your Claude Code input and output tokens from the first-party Claude API are provided to us. Data sharing does not apply to Claude apps or API calls unrelated to Claude Code, when using our commercial products.

  • Your data will be stored securely for up to two years, and data used for model training will not be associated with other customer information.

  • This setting applies to all members in your organization.

  • All members in your organization will be informed that you have enrolled into the program.

  • You can leave the program at any time, but previously provided data will be stored for up to two years.

Accounts on our zero data retention agreement are not eligible for the program.

Opt in/out of the Development Partner Program

For accounts on prepaid billing

The Claude Console doesn't currently offer an option to join the Development Partner Program. If your organization has already joined, you can leave by following the steps below.

If you are an admin and are authorized by your organization to enter into agreements, follow these instructions.

To opt out of the Development Partner Program:

  1. From your Claude Console account, go to the Data privacy page. If a Data controls page opens instead, scroll down.

  2. Find Join our Development Partner Program to help improve Claude.

  3. Click "Leave."

  4. Click "Leave Development Partner Program" to confirm.

You can disable participation anytime, but previously shared data will be retained for up to two years. After you leave, you can't rejoin from the Claude Console.

Note: Accounts on our zero data retention agreement are not eligible for the program.

For organizations on invoice billing

Please contact your Anthropic account executive to see if you are eligible for the Development Partner Program.

Did this answer your question?