Skip to main content

Point of Contact for Authorities and Regulators

Designated Point of Contact for Authorities and Regulators

Government authorities and regulators can contact Anthropic directly by emailing [email protected]. This is reserved for government authorities and regulators seeking a point of contact, for official requests for information or documentation, and for governmental submissions to remove content.

 For other types of inquiries, please use the mechanisms described below. 

Illegal Content Reporting

 For user requests for content removal, please use the mechanisms described here. 

Did this answer your question?