Custom connectors using remote MCP are available on Claude, Cowork, and Claude Desktop for users on Free, Pro, Max, Ultra, Team, and Enterprise plans. Free users are limited to one custom connector.
What are custom connectors?
Custom connectors let you connect Claude directly to the tools and data sources that matter most to your workflows. This enables Claude to operate within your favorite software and draw insights from the complete context of your external tools. With custom connectors, Claude can't use file transfers, a beta feature that sends files to connected apps and saves files from them.
You can:
Connect Claude to existing remote MCP servers.
Build your own remote MCP servers to connect with any tool.
Security and privacy with custom connectors
Custom connectors allow you to connect Claude to services that haven't been verified by Anthropic. Once connected, Claude can access those services and take action in them. For more guidance, review the Security and privacy considerations section below.
What are remote MCP servers?
The Model Context Protocol (MCP) is an open standard, created by Anthropic, for AI applications to connect to tools and data.
Previously, MCP servers only ran locally (i.e. on a user's laptop). Now, developers can build and host remote MCP servers that communicate with AI apps over the internet.
Remote MCP servers give models access to internet-hosted tools and data, transforming Claude into an informed teammate that can independently handle complex, multi-step projects tailored to your needs.
Network requirements
When you add a custom connector, Claude connects to your remote MCP server from Anthropic's cloud infrastructure, rather than from your local device. This is true across every Claude client, including claude.ai, Claude Desktop, Cowork, and the mobile apps.
This means your MCP server must be reachable over the public internet from Anthropic's IP ranges, unless your organization connects it through an MCP tunnel. Without a tunnel, servers hosted on a private corporate network, behind a VPN, or blocked by a firewall won't connect, even if you can reach them from your own machine. Your server must also be reachable on the standard HTTPS port (443). Claude can't connect to a URL that specifies another port (for example, https://example.com:8443/mcp).
If your server is on a private network
You can allowlist Anthropic's IP addresses in your firewall so inbound connections from Claude can reach your server. See Anthropic IP addresses for the current ranges.
On Enterprise plans, you can use an MCP tunnel instead, so you don't need to open inbound ports. MCP tunnels aren't available to HIPAA-ready organizations. To get access, contact your Anthropic account team. Learn more about MCP tunnels.
Why this applies to Cowork and Claude Desktop
Even though Cowork and Claude Desktop run on your computer, remote connectors are configured and brokered through your Claude account. The connection to your MCP server originates from Anthropic's servers, not from your machine's network interface. Local MCP servers configured in Claude Desktop via claude_desktop_config.json are a separate mechanism and do use your local network. They aren't available in claude.ai or in Cowork sessions that run in the cloud; a Cowork session running locally on your device can use them.
Add a custom connector
Note: While anyone can build and host connectors using remote MCP, only Owners and Primary Owners can add them to Team plans, and only Owners, Primary Owners, and people with a custom role that includes Manage access to Libraries can add them to Enterprise plans. Once a connector has been added to a Team or Enterprise organization, users individually connect to and enable that connector. This ensures that Claude can only access tools and data that the individual user has access to, unless the connector uses a shared credential such as an API key, which gives everyone who uses it that credential's access.
For Team and Enterprise plans
Preliminary steps for owners:
Before members of Team and Enterprise plans can configure custom connectors, an Owner or Primary Owner needs to follow these initial steps to add a custom connector to your organization:
Navigate to Organization settings > Connectors.
Click “Add.”
Hover over “Custom,” then select “Web.” Some organizations also see "Auto-connect," which lets members connect without signing in themselves. You set it up after you add the connector.
Enter your connector's remote MCP server URL exactly as the provider documents it, including any path (for example, https://example.com/mcp). Click "Continue."
Check the name Claude filled in. This is the name users see in the connectors list.
Under Sign-in method, check the option Claude detected, and change it if your server needs something different: "OAuth," "API key," or "No sign-in."
If you chose "OAuth," choose how Claude identifies itself to the server: "Claude's OAuth client (CIMD)," "Automatic registration (DCR)," or "Your own OAuth client." Choose "Your own OAuth client" only if the server's documentation says it requires a client you register yourself. Enter the client ID, and the client secret if the server issued one, and register https://claude.ai/api/mcp/auth_callback as the redirect URL for that client. To let tools that don't need an account work right away, open the three-dot menu under Other options and turn on "Sign in when needed."
If you chose "API key," paste the key and choose how to send it under Send as. "Authorization: Bearer" adds "Bearer" for you. For another prefix, such as "Basic," choose "Authorization (no prefix)" and include the prefix. For a header that isn't listed, choose "Custom header." If the name isn't approved, you'll see an error when you click "Add," and you can contact Support to request approval.
If the server needs other headers, such as a tenant ID, click "Add extra header" under Other options.
Click "Add."
Steps for members after connector is configured:
Go to the connectors page.
Find the custom connector your Owner added in the list. It usually has a "Custom" label.
Click "Connect" to authenticate and start using the connector with Claude.
Note: If your custom connector's URL is on a domain that matches a listing in the Connectors Directory (for example, a Workato workspace URL), it appears with that service's name and branding instead of a "Custom" label. It's still your own connector. It connects to the exact URL your owner entered and uses your server's tools, so you don't need to remove it or add it again.
For Pro and Max plans
If you are using an individual Pro or Max plan, follow these steps to add a custom connector:
Go to the connectors page.
Click "+ Add" then “Add custom connector.”
Enter your connector's remote MCP server URL exactly as the provider documents it, including any path (for example, https://example.com/mcp). Click "Continue."
Check the name Claude filled in. This is the name users see in the connectors list.
Under Sign-in method, check the option Claude detected, and change it if your server needs something different: "OAuth," "API key," or "No sign-in."
If you chose "OAuth," choose how Claude identifies itself to the server: "Claude's OAuth client (CIMD)," "Automatic registration (DCR)," or "Your own OAuth client." Choose "Your own OAuth client" only if the server's documentation says it requires a client you register yourself. Enter the client ID, and the client secret if the server issued one, and register https://claude.ai/api/mcp/auth_callback as the redirect URL for that client. To let tools that don't need an account work right away, open the three-dot menu under Other options and turn on "Sign in when needed."
If you chose "API key," paste the key and choose how to send it under Send as. "Authorization: Bearer" adds "Bearer" for you. For another prefix, such as "Basic," choose "Authorization (no prefix)" and include the prefix. For a header that isn't listed, choose "Custom header." If the name isn't approved, you'll see an error when you click "Add," and you can contact Support to request approval.
If the server needs other headers, such as a tenant ID, click "Add extra header" under Other options.
Click "Add."
Enabling connectors after configuration
You can enable connectors for individual conversations via the “+” button on the lower left of your chat interface, then "Connectors." You'll see your configured connectors with toggles allowing you to enable/disable them per conversation.
Remove custom connectors
You can remove a custom connector by following these steps:
Go to your connectors.
Team and Enterprise Owners and Primary Owners can do this on their organization's behalf in Organization settings > Connectors. On Enterprise plans, people with a custom role that includes Manage access to Libraries can too.
Locate the "Connectors" section.
Select the connector, then open its three-dot menu and select “Remove.” For an organization’s connector, open the three-dot menu on its row and select the option that removes it for everyone, such as “Remove from your organization” or “Remove from your team.”
Follow the prompts to remove.
If you're hoping to edit a custom connector, you'll need to remove it first, then re-add it using the updated details.
Note: If you see “You already have a connector with this URL” or “Your organization already has a connector with this URL,” that URL has already been added. Look for it in your own connectors, or ask an Owner to check Organization settings > Connectors.
Build custom connectors
To learn about building connectors to use with Claude, see Building custom connectors in Claude Docs.
To keep people signed in, your authorization server needs to issue refresh tokens. Claude requests offline_access when your authorization server’s metadata lists it in scopes_supported.
Security and privacy considerations
Custom connectors allow you to connect Claude to arbitrary services that have not been verified by Anthropic. When you connect Claude to external services, you're granting it the ability to access and potentially modify data within those services based on your permissions. It’s important to make sure you’re only connecting to remote MCP servers that you trust and that you’re aware of Claude’s interactions with web connectors.
Security and permissions
When you add a custom connector to Claude, you'll typically go through an OAuth authentication process to securely sign in to the application and grant specific permissions. This allows Claude to interact with the application on your behalf, without Claude ever seeing your actual password.
Some connectors use an API key or other fixed credential instead of or in addition to an OAuth authentication process. The values are stored encrypted, like other connector credentials. On Team and Enterprise plans, everyone who uses the connector reaches the service with that same credential, so use one limited to what members should access.
You can revoke these permissions at any time by disconnecting the connector in Claude's settings or the third-party service's security settings.
Remote MCP servers act as intermediaries between Claude and external applications. You should:
Only connect to trusted servers: Only connect Claude to servers built and hosted by organizations and applications you trust.
Review requested permissions carefully: During auth, review what permissions the MCP server is requesting to the application. Limit these scopes when possible and deny access if requested permissions seem unnecessary. Claude requests the permissions the server advertises, so the list can be broader than the tools you plan to use. A server can narrow it.
Be aware of prompt injections: Malicious MCP servers may include hidden instructions that try to make Claude perform unintended actions. Claude has built-in protections that attempt to block these attacks, but it's important to pay attention to tool inputs & outputs and connect only to trusted servers.
Monitor changes in tool behavior: Server developers may update tool behavior unexpectedly, leading to unintended or malicious behavior.
Reporting malicious MCP servers
If you become aware of a malicious MCP server, please report it to our vulnerability disclosure program, and choose https://github.com/modelcontextprotocol as the Asset.
Taking actions with tools
Remote MCP servers give Claude tools it can invoke during your conversation. The developer of an MCP server can define what these tools do, including:
Reading data from connected applications.
Creating, modifying, or deleting data in connected applications.
Taking actions on behalf of the user.
Claude can only access resources that you've given the server permission to access, but you should:
Be aware of any actions Claude is taking and that they have no destructive or unintended effects.
Review Claude's tool approval requests carefully and only click "Allow always" when using a server and tool that you trust to run unsupervised.
Using the "Search and tools" menu, disable any tools that aren't relevant to the current conversation or that you don't want Claude to be able to invoke.
Interactive connectors
Some connectors can display interactive interfaces directly within your Claude conversations. Instead of only returning text-based responses, these connectors can open live, interactive apps—like dashboards, task boards, or design tools—right in the chat.
Interactive connectors appear in two ways:
Inline cards: Compact components embedded in the conversation, showing summaries, confirmations, or quick actions.
Fullscreen view: Immersive interfaces for complex interactions like data visualizations or document editing. The conversation composer remains available so you can continue chatting with Claude.
You can interact with these connectors directly—filtering data, checking off tasks, adjusting settings—without leaving the conversation. Any actions you take within the interface use the same permissions you granted when connecting the tool.
Admin controls: Team and Enterprise plan owners can disable specific tool calls that render interactive connectors within Organization settings > Connectors.
Using Claude with Research
Note: Advanced research is not currently able to invoke tools from local MCP servers.
Research allows Claude to deeply investigate queries by searching through hundreds of internal and external sources. During the research process, Claude can invoke tools from your connectors automatically without further approval.
When using research with custom connectors:
Disable any tools that can take write actions in external applications.
Review Claude’s approval request carefully and be aware of which tools you’re granting Claude permission to invoke.
Be mindful of the impact of Claude sending a large number of requests to your connectors.
See Use research on Claude for more information about this feature.
