Skip to main content

Use connectors to extend Claude's capabilities

This guide explains how to enable and use connectors with Claude to enhance its capabilities.

Web connectors are available for all users on Claude, Cowork, Claude Desktop, and Claude Mobile (iOS and Android). Desktop extensions are available to all users on Claude Desktop.

Note: Plaid is part of Personal Finance and has its own requirements and limits. Learn more about how to use Personal Finance in Claude.

What are connectors?

Connectors let Claude access your apps and services, retrieve your data, and take actions within connected services. Claude inherits each person's permissions from the connected service. If someone can't access a specific file, channel, or record in the source system, the connector can't reach it from Claude either. Custom connectors that use a shared credential reach whatever that credential can access.

For example, you can connect Claude to Linear to create issues, to Slack to send messages, or to Google Drive to search your files. Connectors work across Claude, Claude Desktop, Claude Code, and the API (via the MCP Connector). Setup details for individual pre-built connectors are in Claude Docs: Connectors.

You can find available connectors in the Connectors Directory, where each connector has a page detailing its use cases, read/write capabilities, and availability. You can also add custom connectors or connect to any service that supports MCP.

How Claude suggests connected apps

Once you've connected an app, Claude can bring it into a conversation on its own when it fits what you're asking for—you don't have to name it every time. For details on how that works, including what happens when more than one app could help, see How Claude suggests connected apps.

Browse available connectors

You can browse the Connectors Directory on Claude, Claude Desktop, and Claude for iOS/Android.

You can browse the directory from two areas:

From a chat

  1. Click the "+" button in the lower left corner of your chat, or type "/" to open the menu.

  2. Hover over “Connectors.”

  3. Select “Manage connectors.”

  4. Click the “+” button next to Connectors.

  5. This opens a Connectors modal where you can see available connectors by category or scroll through the complete list.

From settings

  1. Click the “+” button next to Connectors.

  2. Browse available connectors by category or scroll through the complete list.


Connect a service to Claude

You can connect Claude to a new service on Claude, Claude Desktop, and Claude for iOS and Android. Installing connectors on mobile is currently in beta—Claude Desktop and web remain the primary path for custom connectors.

To connect a service from the directory:

  1. Click on the connector you want to add.

  2. Review the connector's description and capabilities.

  3. Click “Connect” or “Install” to begin the setup process.

  4. Follow the authentication prompts to grant Claude access to your account.

  5. Configure any specific settings or permissions as needed.

If you see No account needed, you can create an account with the service as you connect it. Learn more about using your Claude account to sign in to other apps.

Important: When connecting to a service, you're granting Claude permission to access and potentially modify data within that service based on your account permissions. Only connect services you trust and need for your workflows.


Connect a service on Team and Enterprise plans

Before members of Team and Enterprise plans can use a connector that isn't already enabled, an Owner or Primary Owner needs to enable it for the organization. Many new organizations start with some connectors already enabled, including Slack, Gmail, Google Calendar, and Google Drive. HIPAA-ready and K-12 education organizations don't start with these connectors. In November 2026, Anthropic added connectors to some existing Team organizations. To see which connectors your organization has, or to remove one, navigate to Organization settings > Connectors. Enabling a connector makes it available to your team, but it doesn't automatically grant anyone access. Each person still needs to authenticate individually before they can use it.

Note: With auto-connect, you authorize a connector once for your entire organization, and your team inherits access automatically on first login. Auto-connect is available for Team and Enterprise plans on Claude. Learn about authorizing MCP connectors for your entire organization.

  1. Click “Browse connectors” at the bottom of the page.

  2. Select the connector from the list and click “Add to your team.”

  3. Individual users can then authenticate with the connector to start using it with Claude.

Once enabled at the org level, individual users follow the same steps described above to connect and authenticate.

Note: On Enterprise plans, Owners and Primary Owners can prevent services on their verified domains from being connected to Claude accounts outside the organization. Learn more about restricting verified-domain connectors to your enterprise.

Let users request connectors

Users who can’t add connectors themselves can ask an owner to add one. They select "Request" on the connector’s page in the Connectors Directory.

On Team plans, connector requests are on by default. On Enterprise plans, they’re off by default, and nothing changes until an Owner turns them on:

  1. Turn on Let members request connectors.

Only Owners and Primary Owners can change this setting. Other admins can see it but can’t change it.

Requests appear on the Requests tab of Notifications in Organization settings. If there's a bell at the top of the page, select it, then Requests. If your organization has a Home page, they appear on its Requests tab instead. For each request, an Owner or Primary Owner can:

  • Approve it, which adds the connector for your organization

  • Decline it

  • Decline it and block the connector, so no one else can request it until an owner adds it

A member usually can’t request a connector your organization has already added. They see a message saying it’s been added and that they can connect it themselves. If such a request does reach you, decline it: approving fails with "That connector is already installed."

Restrict actions within connected services

Owners on Team and Enterprise plans can limit which actions a connected service can take across your organization. For example, you can allow a connector to read data from a service while preventing it from writing any changes back. This applies org-wide to everyone using the connector—individual users can't override it.

Common use cases:

  • Allow Claude to search and summarize email, but prevent it from sending messages.

  • Allow Claude to read files in Google Drive, but prevent it from creating or editing documents.

  • Allow Claude to view Linear issues, but prevent it from creating new ones or changing status.

To configure action restrictions:

  1. Select the connector, then open its Tools tab. If you don't see any tools to set, connect the service to your own account first.

  2. The permissions will be categorized by type (for example, read-only tools, write/delete tools).

  3. For each permission category or individual permission, select Always allow, Always ask (previously Needs approval), or Blocked.

Note: Action restrictions work alongside source-system permissions. Even when you allow a write action in Claude, a person still needs the underlying permission in the source system to make that change. Restricting actions in Claude never grants more access than the source system permits—it only narrows it.

Note: On Enterprise plans, a member's custom role can also limit connector permissions. Claude applies the stricter of the role's permission and the setting you choose here, so "Always allow" doesn't raise members above a role set to "Always ask". Role limits apply only to members whose role is set to “Custom,” so an Owner or Admin testing with their own account may not see what those members see. Learn more about connector permissions in custom roles.

Turn on file transfers

On Team and Enterprise plans, file transfers with connectors (beta) are off until an Owner or Primary Owner turns them on:

  1. Under File transfers, turn on File uploads to connectors, File downloads from connectors, or both.


Use connected services

Once you connect to a service on Claude or Claude Desktop, it will be available to use the next time you log in to your account on Claude for iOS or Android.

Once connected, services become available in your conversations:

  1. Click the “+” button in the lower left of the chat interface (you can also type “/” to open this menu).

  2. Hover over “Connectors” to open the menu.

  3. Enable the specific services you want Claude to use for that conversation by toggling them on.

  4. Claude will now be able to use these services when relevant to your requests.

For example, after connecting Linear, you can ask Claude to "Create a new issue for the login bug" and Claude will use Linear to create the issue in your workspace.

Some connectors are interactive and can render live interfaces—like dashboards, task boards, and design tools—directly within your conversation. Look for the Interactive badge in the Connectors Directory to find connectors with this capability.


Choose how connectors load in your conversation

When you add many connectors, Claude gives you control over how they load. You can find the Tool access setting by clicking the “+” button in the lower left corner of your chat, or typing “/” to open the menu. Hover over “Connectors,” then “Tool access” to choose your preferred mode. For most users, Auto (the default) works well. If you have 10 or more connectors active, consider switching to On demand to give your conversations more room.

Learn more about tool access modes: Manage Claude's tool access.


Manage your connectors

To manage your connected services:

  1. View all your connected services in the Connectors section.

  2. Select a service to review its permissions or disconnect it. “Disconnect” is on the connector’s page or in its three-dot menu.

Disconnecting a service doesn't delete your account with it.

To have Claude ask before each use of a specific connector tool in chat and Cowork, see Have Claude always ask before using a connector tool.


Custom connectors

Custom connectors using remote MCP are available on Claude, Cowork, and Claude Desktop for users on Free, Pro, Max, Ultra, Team, and Enterprise plans. Free users are limited to one custom connector.

In addition to directory connectors, you can add custom connectors:

  1. Click “Add.”

  2. Hover over “Custom,” then select “Web.”

  3. Enter a name for the connector. This is the name users see in the connectors list.

  4. Add your connector's remote MCP server URL. Click “Continue.”

  5. Review the authentication settings Claude detected, and change them if your server needs something different. Click “Continue.”

  6. Under Authentication, choose how people connect to the server: “Sign in now,” “Sign in when needed,” or “No sign in.”

  7. Under OAuth client, choose how Claude identifies itself to the server’s authorization server: “Use Claude’s published identity (Recommended),” “Register automatically,” or “Use your own OAuth client.” Note: You won’t see the OAuth client setting if you selected "No sign in" under Authentication.

  8. Under Request headers, add fixed credentials such as API keys that Claude sends on every request if your MCP server authenticates with an API key, bearer token, or other fixed credential instead of OAuth. Learn how to authenticate with request headers.

  9. Click “Add,” then follow the same connection process as directory connectors.

Custom connectors connect to your MCP server from Anthropic's cloud, not from your local device. Your server must be reachable over the public internet, unless your organization connects it through an MCP tunnel. If it's behind a firewall or on a private network, see Get started with custom connectors using remote MCP for network requirements and private network options.

Important: Custom connectors allow you to connect Claude to services that haven't been verified by Anthropic. Only connect to servers from trusted organizations and review authentication permissions carefully.


Security and privacy

All data transfers are encrypted. When using connectors, you can only sync content to Claude that you have permission to view in the original source.

Connected services process data on their own infrastructure, under their own terms, which may be located outside the United States. Settings that control where Claude's inference runs, like the US-only inference setting on Enterprise plans, don't change where third-party services operate.

When connecting to services from the directory, review what access the service is requesting during the connection process. Disconnect services you no longer need or use.

For Team and Enterprise plans:

  • Access permissions are enforced at the user level. Users need to authenticate with the third-party service when first using the connector, even after an Owner or Primary Owner enables it, unless the connector uses a shared credential.

  • If your organization turns off Share chats that use connectors, users can’t share chats that use connectors or synced content. This includes every chat in a project that has synced content.


Troubleshoot connection issues

If you're having trouble connecting to a service, try these steps:

  1. Check that you have a stable internet connection.

  2. Verify you have an active account with the service.

  3. Review any permissions or account type requirements for the service.

  4. If a connector is connected but one of its tools fails, there’s no reference ID. Send Support the connector, the tool name, and the time it failed.

  5. If authentication fails, disconnect the connector and connect it again, in a private window with other Claude tabs closed. If it still fails, remove Claude’s access in the service’s own settings and connect again. The service’s admin may also need to turn on access. If you contact Support, include the newest ofid_ reference from the error, the connector name, and the time and timezone.

  6. For connector-specific requirements and known issues (Slack, GitHub, Google Drive, Gmail, Google Calendar, Microsoft 365), see the connector's page in Claude Docs: Connectors.

See a message that says, "This corporate identity belongs to an Enterprise that manages access through their own Claude account"?

The service you're trying to connect uses an email address on a domain that an Enterprise organization has verified, and that organization restricts connections to its own Claude accounts only. To use this connection, sign in to your organization's Claude account and connect the service there. If you don't have a Claude account in that organization, contact your admin for access.

Custom connector not connecting or timing out?

Custom connectors (remote MCP servers) are reached from Anthropic's cloud infrastructure, not from your local machine. This is true even if you're using Cowork or Claude Desktop, which run locally on your computer. If your MCP server is behind a corporate firewall, on a private network, or not reachable over the public internet, the connection will fail unless it uses an MCP tunnel.

To resolve this, you can allowlist Anthropic's IP ranges in your firewall. On Enterprise plans, you can use an MCP tunnel instead. Learn more about MCP tunnels. For detailed guidance, see the network requirements section in Get started with custom connectors using remote MCP.

Did this answer your question?