# Anthropic's AI for Science Program

Our AI for Science Program is specifically designed to support researchers working on high-impact scientific projects, with a particular focus on biology and life sciences applications, by providing free API credits.

If you are a researcher working on applying Generative AI to scientific research and are interested in receiving free API credits, you might qualify for our AI for Science Program. Please complete the following application form with details about your team and research project: [Application Form - Anthropic's AI for Science Program](https://docs.google.com/forms/d/e/1FAIpQLSfwDGfVg2lHJ0cc0oF_ilEnjvr_r4_paYi7VLlr5cLNXASdvA/viewform?usp=header).

## About this Program

**Please note that you can access the Claude model family immediately via API by simply creating a [Claude Console](https://platform.claude.com/) account – you do not need to contact us first.**

- This program provides free API credits for our standard model suite to researchers in academia and nonprofit organizations working on scientific research topics we consider high priority.

- Note that these credits are for API use and do not apply to the Claude web app.

- This program does not provide access to non-standard or non-public models.

- Applicants through this program do not receive exemption from our [Usage Policy](https://www.anthropic.com/legal/aup). Our Trust & Safety team will follow our standard enforcement procedures and take action whenever an organization's prompt activity hits our violation rate thresholds.

## About our Process

- We evaluate submissions on the first Monday of each month. This schedule helps us manage the program sustainably. Please note that if this timeline poses a significant obstacle for the applicant, it does not block them from simply purchasing API credits in the interim.

- If successful, we will apply up to $20,000 in API credits to your account for a 6-month period.

- Please note that given the substantial number of applications we receive, we regret that we cannot provide individual responses to unapproved submissions. However, we appreciate the time and effort put into each submission and will carefully review all entries.

## Frequently Asked Questions

### Who is eligible for the AI for Science Program?

The AI for Science program is designed for researchers attached to research institutions working on high-impact scientific projects, with a particular focus on biology and life sciences applications. We evaluate applications based on scientific merit, potential impact, technical feasibility, and the team's credentials in both their subject area and AI.

### What types of scientific research does this program support?

We support research across various scientific fields, including:

- Biology/Life Sciences

- Chemistry

- Medicine/Healthcare

- Environmental Science

- Physics

- Computer Science

- Earth Sciences

- Other fields with potential for significant scientific impact

We are particularly interested in applications where Claude can assist with understanding complex biological systems, accelerating drug discovery, analyzing genetic data, and other life sciences applications.

### How are applications evaluated?

Applications are evaluated based on:

- Scientific merit: team credentials in subject area and with AI, attached to a research institution

- Potential impact: contribution to critical foundational research and/or clear path to scale an application

- Technical feasibility: value of our model as applied to your use case

- Biosecurity screening: ensuring proposed research could not enable harmful applications

### I would like access to non-standard or nonpublic models for my research. Is this possible?

We understand the potential value this could bring to your work, however, to maintain the sustainability of this free, high-volume program, we are unable to extend access to any nonpublic or experimental models through this AI for Science program. This non-standard or nonpublic model access is reserved for a very limited number of pre-deployment testing partnerships, which are not part of this program. We do not currently provide finetuning access via an API at this time. Finetuning access to Claude models is in preview mode via AWS Bedrock and not covered via this program. We continually evaluate our offerings and may consider expanding access to additional models in the future.

### I run a research program with many researchers and collaborators. What's the best way for us to apply for free API credits via this program?

For research programs with multiple researchers and collaborators, we recommend setting up a single account to represent your entire program, and submit an application through our application form.

If approved, we'll allocate credits to a single organization ID, which you can then flexibly distribute among your researchers. This enables you to easily add or remove collaborators as needed, monitor usage across your team, and ensure compliance with our policies.

If your program's needs change significantly over time, please submit an updated application to discuss potential adjustments to your allocation.

### I am performing red-teaming or jailbreaking research. Is there a way to make sure our account does not get flagged for potentially breaking your Usage Policy while our researchers are purposefully red-teaming?

We appreciate your interest in conducting red-teaming or jailbreaking research, as it plays a crucial role in improving AI safety. However, to maintain the sustainability of our AI for Science Program, participants are not exempt from our [Usage Policy.](https://www.anthropic.com/legal/aup) Our Trust & Safety team will follow our standard enforcement procedures and take action whenever an organization's prompt activity hits our violation rate thresholds.