Skip to main content

Claude 4 Invite Contest

The Claude 4 Invite Contest is a chance to win four months of Max plan for Claude by inviting friends and family to try Claude 4, our newest and most powerful AI model.

What are the rewards?

Selected participants who successfully refer new users are entered into a drawing to win:

  • Four months of Max plan for Claude apps (valued at $400)

  • For current Max plan users: you’ll receive a $100 off coupon applied for four months.

    • Max 5x users: You will receive four months of Max plan, completely free.

    • Max 20x users: You will receive a $100 off coupon that will be applied for four months. You will still be responsible for $100/month if you want to remain on the 20x usage level.

  • For iOS users: You'll need to cancel your App Store subscription first so we can apply the free month credits.

Claude 4 Overview

Claude 4 represents our most capable AI model yet, designed to help you do your best work and solve complex problems with unprecedented intelligence. With Claude 4, you can:

  • Access advanced reasoning capabilities.

  • Handle more complex tasks and conversations.

  • Enjoy improved performance across all use cases.

  • Experience our newest features and capabilities.

With the Max plan, you get the complete experience of Claude. The Max plan gives you two powerful AI products in one subscription (Claude app and Claude Code), our highest individual usage limits, and priority access to the most advanced features.

See Introducing the Max Plan to learn more about this paid plan.

How does the contest work?

  1. Get your unique referral link: Find it in the in-app banner on desktop or mobile, located in the bottom left corner.

  2. Share your link with friends and family.

  3. Earn entries: You receive one entry for each new user who:

    • Signs up with Claude using your link.

    • Sends at least one message to Claude.

    • Entries accumulate for the entire 10-day duration of the contest. Maximum of 100 entries per use.

  4. Win rewards: The more successful referrals you have, the better your chances of receiving four months of Max plan access.

We’ll select 10 winners daily for 10 days.

Official Rules

For complete details about the contest, including eligibility requirements and rules of play, please review the Claude 4 Invite Sweepstakes Official Rules.

Frequently Asked Questions

Who can participate in this contest?

Existing Claude users, who are at least 18 years of age and located in one of the following countries or regions:

  • United States (excluding Florida, New York, and Rhode Island)

  • Argentina

  • Austria

  • Barbados

  • Bermuda

  • France

  • Germany

  • Ireland

  • Japan

  • Latvia

  • New Zealand

  • Serbia

  • South Africa

  • South Korea

  • Switzerland

  • United Kingdom

How do I receive the free four months of Max plan for Claude?

10 winners are randomly selected each day from May 27 to June 4. You get one entry per new sign-up. A new sign-up needs to be unique and send at least 1 message.

Who is able to participate? Do I get to participate if I’m part of a Team or Enterprise plan? What if I use the API Console?

The invite contest is only available to Free, Pro, and Max plan users. Team, Enterprise, and API users are not eligible to participate. Users must be 18 years old to participate.

If I share my referral link on social media, will I get a new entry for every person who uses my invite link?

Yes, you can share your referral link on social media. You will get a new entry for every unique new user who sends at least one message.

When will winners be notified?

Winners will be notified via email after the contest period ends. You'll receive instructions on how to claim your reward. Winners must respond with the requested information within 72 hours.

What if I'm already a Max plan subscriber?

If you're selected as a winner and are already subscribed to the Max plan, we’ll apply a $100 off coupon for the next four months beginning in the next month after your current month. If you’re subscribed to the Max 20x plan, you’ll still pay $100/month for the next four months after your current month, as the $100 off coupon still applies to your 20x plan.

If I win, what will happen to my subscription at the end of the four months?

After the four months expire, you will be put back into the original subscription or plan you started on before winning.

Did this answer your question?