Skip to main content

Public vulnerability reporting

Report a model safety issue

If you come across a model safety issue in Claude, please report it through our Model Safety Disclosure Program on HackerOne. This includes jailbreaks, prompt injections, and harmful outputs, such as content that could meaningfully assist cyber, biological, or chemical threats.

Before you submit, please review the program policy for scope, reporting guidelines, and what to include in your report. This is a disclosure program, not a bug bounty, and it does not offer monetary rewards.

Report a security vulnerability

The security of our systems and user data is Anthropic’s top priority. We appreciate the work of security researchers acting in good faith in identifying and reporting potential vulnerabilities. Please review our Responsible Disclosure Policy, which includes a section on How to Submit a Report.

Thank you very much for helping us to keep Anthropic safe.

Did this answer your question?