# Retrieval augmented generation \(RAG\) for projects

RAG for projects is available on paid plans (Pro, Max, Ultra, Team, and Enterprise).

Projects can now handle much more content without running into limits, giving Claude better context to help you. As you add more files and information to your projects, Claude automatically switches to a faster mode (powered by RAG) that keeps response times quick while maintaining quality responses.

## What is RAG for projects?

RAG or retrieval augmented generation is a technology that allows your projects to store and access significantly more knowledge than before. When your project knowledge approaches the context window limit, Claude will automatically enable RAG mode to expand your project's capacity by up to 10x while maintaining quality responses.

Previously, projects had a knowledge capacity limit based on the **[context window](https://support.claude.com/en/articles/8606394-how-large-is-the-context-window-on-paid-claude-plans)**. Once you reached this threshold, it wasn't possible to add more content. With RAG, you can continue adding knowledge beyond these limits while maintaining full functionality.

## How RAG works

When RAG is enabled for your project, Claude uses a **project knowledge search tool** to retrieve relevant information from your uploaded documents. Instead of loading all project content into memory at once, Claude intelligently searches and retrieves only the most relevant information needed to answer your questions.

This approach allows for:

- **Enhanced capacity**: Store up to 10x more content in your projects.

- **Maintained quality**: Response accuracy remains consistent with in-context processing.

- **Faster responses**: Optimized retrieval keeps response times quick.

- **Seamless transition**: Automatic activation when needed, no setup required.

## When RAG activates

RAG automatically activates when your project approaches or exceeds the context window limits. You'll see a visual indicator showing that your project is RAG-enabled.

If your project knowledge later drops below the context window threshold, Claude can automatically convert back to context-based processing.

## Using projects with RAG

Working with RAG-enabled projects feels similar to working with regular projects. You can:

- Upload documents, images, and other files as usual

- Ask questions about your project knowledge

- Reference specific documents or information

- Add and remove content at any time

The main difference is that you'll see Claude using a **project knowledge search tool** when it needs to find relevant information from your uploaded content.

## Best practices for RAG projects

To get the most out of your RAG-enabled projects:

### Upload comprehensive content

Add all relevant documents and files to your project upfront. The more context Claude has access to, the better it can assist you.

### Use clear, descriptive filenames

Well-named files help Claude understand and retrieve the right information more effectively.

### Organize related content together

Group related documents in the same project to enable Claude to draw connections between different sources.

### Reference specific documents

When asking questions, you can reference specific documents by name to help Claude focus its search.

---

## Frequently asked questions

### Will having RAG enabled on my project affect response quality?

No. RAG maintains consistent response quality as in-context processing while enabling larger project capacity.

### Do I need to do anything to enable RAG?

No, RAG activates automatically when needed. No setup or configuration is required.

### Can I control when RAG is used?

RAG activation is handled automatically based on the size of your project knowledge. When possible, projects will use in-context processing for optimal performance.

### Will my existing projects work with RAG?

Yes. All existing projects will automatically benefit from RAG when the project knowledge exceeds context limits.

### Does RAG work with all Claude tools?

Yes. RAG works with all Claude features, including web search, extended thinking, and Research.