Enterprise plan billing has two parts: a fixed seat fee and separate usage charges. The seat fee covers platform access. Usage is billed on top of that, based on what your team actually consumes. Enterprise plans are billed in USD, whether you're on a self-serve or sales-assisted plan. If your Team plan is billed in another currency, contact our Sales team to upgrade.
How billing works depends on whether your organization is on a self-serve or sales-assisted Enterprise plan, and whether you're using the current single Enterprise seat or a legacy seat type. The sections below are organized by plan type—make sure you're reading the section that matches your setup. If you're unsure which plan type you're on, check with the person who set up your Enterprise account or contact your Anthropic account manager. Price and plans are subject to change at Anthropic's discretion.
Important: The main sections of this article describe the current Enterprise seat billing model, which applies to all new Enterprise plans.
If your organization was provisioned before the transition to the single Enterprise seat and you see Chat and Chat + Claude Code seat types in Organization settings > Organization and access, skip to the Chat and Chat + Claude Code seats section.
If your organization is on a seat-based plan with Standard and Premium seats, skip to the seat-based plans section.
Chat-only seats and Standard/Premium seats are no longer available for new contracts—both legacy plan types are transitioning to the single Enterprise seat at their next renewal.
Seat fees
All usage-based Enterprise plans (self-serve and sales-assisted) use the same seat pricing: priced per user per month and billed annually.
The seat fee gives each person access to Claude on web, desktop, and mobile, plus Claude Code and Cowork, but doesn't include any usage. Every token your team consumes is billed separately at standard API rates.
You're charged for the number of seats on your plan at the start of your annual billing cycle. If you add seats during your term, you're charged the prorated amount immediately for the remainder of the year.
Example: Your annual plan starts January 1 with 50 seats. You are charged upfront for the seats. On April 1, you add 10 seats. You'll be charged immediately for the remaining months.
Note: Seats cannot be removed mid-term on self-serve Enterprise plans. For step-by-step instructions on purchasing, adding, and managing seats, see Purchase and manage seats on Enterprise plans.
Usage billing and payment methods
On usage-based Enterprise plans, usage is charged separately from your seat fee and is based on actual token consumption at standard API rates. For current per-model pricing, see our API pricing page.
Important: If your organization has the US-only inference setting turned on, usage is billed at 1.1x standard API rates for Claude Opus 4.6, Claude Sonnet 4.6, and later models. This applies to both self-serve and sales-assisted plans. Learn more about enabling US-only inference for your organization.
How and when you're billed for usage depends on your plan type:
Self-serve Enterprise
Usage billing
Usage is purchased upfront in credits. Your credits draw down as your team uses Claude and Claude Code. When your credits run out, usage stops until an Owner, Primary Owner, or custom role with the Billing permission set to "Can manage" purchases more.
After setup, Owners, Primary Owners, and custom roles with the Billing permission set to "Can manage" can purchase additional credits at any time from Organization settings > Usage.
All credits are shared across your organization—any team member can draw from the same pool.
Note: If you purchased your Enterprise plan through AWS Marketplace, billing works like sales-assisted plans, except that you pay through AWS. You're billed monthly in arrears based on your organization's consumption rather than purchasing credits upfront.
Payment methods
Self-serve Enterprise organizations can pay by credit card, debit card, or ACH bank transfer. Owners, Primary Owners, and custom roles with the Billing permission set to "Can manage" can switch between payment methods at any time in Organization settings > Billing.
For details on ACH, including activation timing and auto-reload, see What is the Enterprise plan?
Sales-assisted Enterprise
Usage billing
Usage is billed monthly in arrears based on your organization's actual consumption during each billing period. You'll receive a monthly invoice reflecting usage for that period. If a usage invoice in Organization settings > Billing has "View detail" next to it, click it to see usage by product and model. You can also download it as a PDF or CSV. Speak with your account manager for questions about your usage invoices.
Payment methods
On sales-assisted Enterprise plans, invoices aren’t charged automatically to a saved card. Each invoice, including your seat invoice and each monthly usage invoice, is emailed to your organization’s billing contact with a secure payment link. The payment terms are shown on the invoice.
You can pay by bank transfer (ACH or wire) or by credit card. Invoices of $50,000 or more can only be paid by bank transfer. The credit card option won’t appear on the payment page for invoices at or above this amount.
To have future invoices charged automatically to a card, contact your Anthropic account manager, who will arrange it with our billing team. With automatic payment, your card is charged on the invoice date instead of at the end of your payment term. You can’t set this up in Organization settings > Billing because those payment method settings only apply to self-serve Enterprise plans.
PO number and invoice recipients
You can change the purchase order (PO) number and invoice recipients in Organization settings > Billing. You need to be an Owner or Primary Owner, or have a custom role with the Billing permission set to "Can manage". Changes apply to invoices issued afterward.
If these details are read-only for you, ask an owner or your Anthropic account manager to change them. Plans billed through AWS Marketplace don't have these settings.
How usage works across your team
Enterprise seats don't come with an individual token allowance. All usage across your organization is billed together at API rates, regardless of who consumed it.
What this looks like in practice depends on your plan type:
Self-serve Enterprise
Everyone's usage draws from the same credit balance. One person's heavy usage depletes credits faster for everyone, so monitoring and spend limits matter here. When the balance hits zero, usage stops for the whole organization until an Owner purchases more.
Sales-assisted Enterprise
There's no balance to deplete. Everyone's usage is metered and added to the same monthly invoice. One person's heavy usage doesn't block anyone else — it just increases what shows up on the bill. If you want a ceiling, set spend limits.
Spend limits
Owners, Primary Owners, and custom roles with the Billing permission set to "Can manage" can set spend limits to manage your organization's consumption. This applies to both self-serve and sales-assisted plans.
To configure spend limits, navigate to Organization settings > Usage.
You can set limits at two levels:
Organization level: Maximum spend for all usage across your organization.
Individual level: Maximum spend for a specific user.
These limits work hierarchically, so a user cannot exceed their individual limit or the organization limit, whichever is lower.
On self-serve plans, spend limits work alongside your credit balance. If a user hits their individual limit or the organization limit, their usage will stop even if credits remain. Owners can adjust limits at any time.
On sales-assisted plans, spend limits prevent usage from continuing past the limit threshold. If a limit is reached, usage stops until the next billing period begins or an owner raises the limit.
Owners can set limits to "unlimited," but consumption will still be billed. You cannot disable billing for usage—usage-based pricing is a core part of the Enterprise plan.
Monitoring usage and spend
You can track your organization's usage and spending in a few places:
Organization settings > Usage
View month-to-date spending for each member, current spend limit status, and credit balance (self-serve plans).
At the top of this page is a section called Blocked by a spend limit with a view of how often members reach their spend limits. Blocked by a spend limit is built for usage-based Enterprise plans. Orgs without usage-based seats only see how many members are blocked or near their limit right now.
You'll see three metrics at the top:
Blocked right now: the number of users currently locked out because they've reached a spend limit. Click this to see who they are.
Near their limit: the number of users approaching their spend limit.
Member-days lost this month: total days of blocked usage across your organization this month, compared to the same day last month.
Below this, a chart shows the time at limit per active seat this month, for all members and your power users (top 10% by spend), plotted against prior months with a forecast of where this month is headed. It also calls out which group or limit type accounts for the most time at limit, so you can quickly see where limits are working as intended and where your most engaged users may need more headroom.
You can adjust limits from the same page, including raising a seat type's default or increasing the limits of the members who reached it.
Note: If a user’s extra-usage spend limit is set to $0, extra usage is turned off for them entirely. They can appear in the "Blocked right now" count, but their time isn't counted as time lost to a spend limit. The member-days figure and the chart include only members whose limit is above $0 and who reached their limit.
Monthly invoices
See your organization's usage for the billing period (sales-assisted plans).
Spend limit notifications
Get alerts when users or your organization approach configured spending thresholds.
What happens when usage stops
If usage stops on your Enterprise plan, here's how Owners, Primary Owners, and custom roles with the Billing permission set to "Can manage" can resume:
Self-serve plans: If credits run out or a spend limit is reached, purchase additional credits or raise the spend limit from Organization settings > Usage.
Sales-assisted plans: If a spend limit is reached, you can raise the limit, or usage will resume at the start of the next billing period. Contact your account manager with questions.
AWS Marketplace plans: If your organization is new, you may not be able to raise or remove the organization spend limit yet. You can still lower it. To request a higher limit, contact support: select your name, then "Help," then "Get help."
Chat and Chat + Claude Code seats
Important: Chat and Chat + Claude Code are legacy seat types that are no longer available for new Enterprise contracts. This section only applies to organizations that were provisioned with these seat types before the transition to the single Enterprise seat. If you recently signed a new Enterprise contract, the main sections of this article apply to you—your plan uses the single Enterprise seat.
Some existing usage-based Enterprise organizations currently have two seat types with different pricing. If you see Chat and Chat + Claude Code seats in Organization settings > Organization and access, this section applies to you.
Seat fees are billed annually. Usage billing works the same way as described in the Usage billing section above: separately from seat fees, at API rates, and in arrears on sales-assisted plans.
Transition to the single Enterprise seat
At your next contract renewal, your plan will automatically transition to the single Enterprise seat model. When that happens, all users—regardless of their current seat type—will move to the Enterprise seat. This seat includes Claude Code, Cowork, Chat and more.
If you have questions about your upcoming renewal, reach out to your Anthropic Contact or our Sales team.
Seat-based plans
Important: Standard and Premium are legacy seat types that are no longer available for new Enterprise contracts. This section only applies to organizations that were provisioned with these seat types before the transition to usage-based billing. If you recently signed a new Enterprise contract, the main sections of this article apply to you.
Some Enterprise organizations are on older seat-based plans with Standard and Premium seats. These plans charge a flat monthly fee per seat that includes a usage allowance, which is a different model than the usage-based billing described above.
If you see "Standard" and "Premium" seats in Organization settings > Organization and access, this section applies to you.
On seat-based plans, usage credits are available to allow team members to continue working after reaching their seat's included limits. For details on how usage credits work and how they're billed on your plan, see Manage usage credits for Team and seat-based Enterprise plans.
Transitioning to usage-based Enterprise
At your next contract renewal, your plan will transition to the usage-based single Enterprise seat model described in this article. If you'd like to migrate before your renewal, reach out to your Anthropic Contact or our Sales team.
Important: Before you move to the single Enterprise seat, review your organization, group, and individual spend limits in Organization settings > Usage. After the move, they count all usage, not just usage credits, so a low limit can quickly block your users. To learn more, see Claude Enterprise seat type migration guide.
