Skip to main content

Designated Point of Contact for Users in the EU

Users in the EU can open a support inquiry from this page via the chat tool, which serves as our single point of contact for EU users under the DSA.

Follow these instructions to get support.

European Union Monthly Active Recipients

In accordance with our obligations under Article 24(2) of the DSA, Anthropic publishes information on the average ‘monthly active recipients’ of our online services in the European Union, calculated over a six-month period.

Anthropic has calculated its average monthly active recipients in the EU for the six-month period ending 31 October 2025, and has concluded that it falls well below the 45 million threshold set out in Article 33(1) of the DSA.

Anthropic will continue to monitor the number of average monthly active recipients of its services in the EU and will publish updated information at least every 6 months.

Did this answer your question?