The Connectors Directory FAQ has moved to the Claude developer docs.View the FAQ → · Partnership FAQ →Related ArticlesUse connectors to extend Claude's capabilitiesBuild custom connectors via remote MCP serversWhen to use desktop and web connectorsAnthropic Software Directory PolicyBrowse skills, connectors, and plugins in one directory