# How do usage and length limits work?

When working with Claude, you may encounter two different types of limits that work in distinct ways: **usage limits** and **length limits**. Understanding the difference between these can help you use Claude more effectively. For more information on your plan’s usage, refer to the following resources.

- **[Free Claude](https://support.claude.com/en/articles/8114491-getting-started-with-claude#h_57262af5ae)**

- **[Pro plan](https://support.claude.com/en/articles/8325606-what-is-the-pro-plan#h_62ccc00135)**

- **[Max plan](https://support.claude.com/en/articles/11049741-what-is-the-max-plan#h_cfd2904008)**

- **[Ultra plan](https://support.claude.com/en/articles/17154008)**

- **[Team plan](https://support.claude.com/en/articles/9266767-what-is-the-team-plan#h_b59203dff2)**

- **[Enterprise plan](https://support.claude.com/en/articles/9797531-what-is-the-enterprise-plan#h_8294bce903)**

## What are usage limits?

Usage limits control how much you can interact with Claude over a specific time period. Think of this as your "conversation budget" that determines how many messages you can send to Claude, or how long you can work with Claude Code, before needing to wait for your limit to reset. Paid plans have two types of usage limits: a session limit that resets every five hours, and weekly limits that reset once every week.

Your usage is affected by several factors, including the length and complexity of your conversations, the features you use, which Claude model you're chatting with, and the effort level you've selected. Different subscription plans (Pro, Max, Ultra, Team, etc.) have different usage allowances, with paid plans offering higher limits.

Note that your usage of all different Claude product surfaces (claude.ai, Claude Code, Claude Desktop) counts towards the same usage limit.

Learn more about **[changing model, effort, and thinking settings](https://support.claude.com/en/articles/8664678)**.

### How does the five-hour limit work?

The five-hour limit controls how much you can use Claude within a five-hour period. The period starts when you send your first message, and your limit resets in full five hours later. If you reach the limit before then, you can use Claude again once it resets.

You can see how much you've used and the time remaining under Current session in **[Settings > Usage](https://claude.ai/settings/usage)**.

Verified Ultra accounts don't have a five-hour limit. Learn more about **[verified Ultra accounts](https://support.claude.com/en/articles/17728952-what-is-the-ultra-plan#h_ff4fcea367)**.

### How do weekly limits work?

Weekly limits apply across all models, and some plans also have a separate weekly limit for Fable. Weekly limits reset at a fixed time each week that is assigned to your account. Your reset day and time stay the same regardless of when you start using Claude or when your subscription begins, and you receive your full weekly allowance each cycle. You can see your next reset time in **[Settings > Usage](https://claude.ai/settings/usage)**.

### Can usage limits change?

Yes. We may adjust usage limits at our discretion to manage capacity and ensure fair access to all users. For example, we may limit your usage with weekly and monthly caps or model and feature usage. We don't guarantee uninterrupted service.

## How can I get unlimited usage?

There are a couple of different ways to increase your usage depending on your plan:

- If you're using a paid plan, including Pro, Max, Ultra, Team, or seat-based Enterprise plans, see these articles for details about purchasing usage credits:

  - **[Manage usage credits for paid Claude plans](https://support.claude.com/en/articles/12429409-)**

  - **[Manage usage credits for Team and seat-based Enterprise plans](https://support.claude.com/en/articles/12005970-)**

- If your organization has a usage-based Enterprise plan, your usage is based on consumption. See this article for additional information: **[How am I billed for my Enterprise plan?](https://support.claude.com/en/articles/11526368-how-am-i-billed-for-my-enterprise-plan)**

For strategies to maximize your message allotment, see **[Usage limit best practices](https://support.claude.com/en/articles/9797557-usage-limit-best-practices)**.

## What are length limits?

Length limits relate to Claude's context window—the amount of information Claude can work with in a single chat. Think of the context window as Claude's working memory that determines how much content it can process and remember at once.

**Note**: The context window size depends on which model you're using. On paid plans, the newest models support up to a 1M token context window, while others support 500K or 200K tokens. A portion of the context window is always reserved for Claude's response, so the longest possible conversation is slightly smaller than the full window. For the current per-model breakdown, refer to **[How large is the context window on paid Claude plans?](https://support.claude.com/en/articles/8606394-how-large-is-the-context-window-on-paid-claude-plans)**

## Automatic context management

For users with code execution enabled, Claude now automatically manages long conversations. When your conversation approaches the context window limit, Claude summarizes earlier messages to continue the conversation seamlessly. This means you can have longer, more natural conversations with fewer interruptions.

Your full chat history is preserved so Claude can reference it even after summarization. You may occasionally see that Claude is "organizing its thoughts" during long conversations—this indicates automatic context management is working.

Longer conversations that trigger automatic context management consume more of your usage limit. Try starting a new conversation if you're approaching your usage limit in a longer chat.

**Note:** **[Code execution must be enabled](https://support.claude.com/en/articles/12111783-create-and-edit-files-with-claude#h_1c99382190)** for automatic context management. Rare edge cases (such as very large first messages) may still encounter context limits.

## How can I increase the size of Claude’s context window?

While you can't increase the fixed context window size for your plan, you can use these strategies to maximize available context space and optimize both your context window and usage limits:

- **Utilize projects effectively:** Projects use retrieval-augmented generation (RAG), which allows Claude to work with larger amounts of information more efficiently by only loading relevant content into the context window.

- **Shorten project instructions:** Keep your project instructions concise and focused on essential information. Claude performs best when you use project instructions for general context around your project, key guidelines, and Claude's role. Reserve task-specific instructions for the chat itself.

- **Remove unused project files:** Regularly clean up files you're no longer actively using in your projects.

- **Turn thinking off:** On models that offer a thinking toggle, turn it off when you don’t need Claude’s enhanced reasoning. On models where thinking is always on, such as Claude Opus 5.5 and Sonnet 5.5, choose a lower effort level instead.

- **Lower the effort level:** Choose a lower effort level for routine tasks that don't need Claude's most thorough responses. Higher effort uses more tokens.

- **Turn off tools you don't need:** Turn off apps you've connected when a conversation doesn't need them, and ask Claude not to search the web when you don't need current information.

**Note:** Tools and connectors are token-intensive, so managing them helps both maximize your available context window and optimize your usage limits.

## Key differences

The main distinction is that usage limits control *how much* you can use Claude across all your conversations, while length limits control *how long* any single conversation can become. Usage limits are about quantity over time, while length limits are about the depth and complexity of individual conversations.

If you hit your session limit or weekly limit, you can wait for it to reset or upgrade your plan. If you upgrade, your new plan’s limits apply right away. With usage credits enabled, your work continues on usage credits instead of stopping. If you hit a length limit, you can start a new conversation or use **[features like projects](https://support.claude.com/en/articles/9517075-what-are-projects)** to work with larger amounts of information more efficiently.