Skip to main content

When to use desktop and web connectors

Claude can connect to your tools in two ways: through the web (remote connectors) or through the Claude Desktop app (desktop extensions). Most connectors are remote—they're the default choice and work everywhere you use Claude.

Use a remote connector when

  • The tool is a cloud service you sign into (Slack, Notion, Linear, GitHub, your company's SaaS)

  • You want the connector available everywhere—web, mobile, Cowork, Desktop, and Claude Code

  • You're connecting something from the Connectors Directory

Remote connectors work across all Claude surfaces. Once connected, they're available everywhere without extra setup.

Use a desktop extension when

  • The tool runs on your computer—local files, a database on localhost, a desktop application

  • The tool needs OS-level access (filesystem, clipboard, local processes)

  • There's no cloud version to connect to

Desktop extensions run locally and are only available in Claude Desktop and Claude Code—not on web or mobile.

Plugins work with both

A plugin can bundle either remote or local MCP servers (or both). Adding a plugin that references a remote MCP makes it available everywhere. One that references a local MCP works in Cowork and Claude Code, not in chat.

Quick guide

Your tool is…

Use

Available on

A cloud/SaaS product

Remote connector

All surfaces

In the Connectors Directory

Remote connector

All surfaces

Running on your machine

Desktop extension

Desktop, Claude Code

A local file or folder

Desktop extension

Desktop, Claude Code

Something you built with a public URL

Remote connector (add as custom)

All surfaces

Something you built that runs locally

Desktop extension

Desktop, Claude Code

Get started

  • Browse and add remote connectors: Go to the connectors page or the Connectors Directory

  • Install a desktop extension: Open Claude Desktop → Settings → Desktop app → "Manage" next to Extensions (or Settings → Extensions in the older Settings layout)

  • Building your own? See the connector building docs for remote connectors or the MCPB guide for local ones.

Did this answer your question?