# Set up the Claude LTI in Canvas by Instructure

This article provides information on how to enable the Claude LTI integration in Canvas LMS. These steps are intended for Claude for Education administrators and Learning Management Systems (LMS) administrators.

## Creating Claude LTI Developer Key in Canvas

1. In Canvas, sign in as an administrator and navigate to **Admin -> Developer Keys**.

2. Click "+ Developer Key" then "+ LTI Key."

3. Enter the following:

  1. **Key Name:** Claude LTI

  2. **Description:** Enter a short description for the Canva LTI 1.3 app

  3. **Redirect URIs:** <https://claude.ai/lti/launch>

  4. **Title:** Claude LTI

  5. **Target Link URI:** <https://claude.ai/lti/launch>

  6. **OpenID Connect Initiation Url:** <https://claude.ai/api/lti/login>

  7. **JWK method:** <https://claude.ai/api/lti/keys>

4. Under **Additional Settings**, toggle Privacy Level to **Public**.

5. Under **Placements**, we recommend removing the defaults and adding "Course Navigation" and "Assignment Edit" as the options.

6. Click "Save."

7. Toggle the state to **On**.

## Installing Claude LTI as an App

1. In Canvas, go to Admin -> Settings -> Apps.

2. Click "View App Configurations" then select "+ App."

3. Select **Configuration Type** “By Client ID.”

4. Input the Client ID generated for your developer key (from Step 6 under Creating Claude LTI Developer Key in Canvas).

5. Click "Install" and refresh the course page.

![](https://downloads.intercomcdn.com/i/o/lupk8zyo/1611422430/c8e0875feac1f2c7cb033be74fc9/AD_4nXfLU_bui3EXcCjQ0qm70HD97neqjGayKeDer_t76utlci8gZSUjYRhw6ZSOlDdqSEcwXBzd_shAh7pQEJ-8OoE0O21DM5coOgxmO_WD5hlwiuwtS2iYXcTavhIRyQT5zKFWvfn3NA?expires=1795530600&amp;signature=6b31bcb2a5114dae3bdec689d74cb75c6268495f9c733f81f95a608de5211d9e&amp;req=dSYmF818n4VcWfMW1HO4zTEDa%2B4bmPOHEv2ojHLMylaFg13FWihvoUWsf3Bs%0APp8qyDKN6kArtw1PCCo%3D%0A)

## Turn on the Claude LTI Integration in Claude for Education organization settings

1. In Claude for Education, sign in as an administrator.

2. Navigate to **[Organization settings > Connectors](https://claude.ai/admin-settings/connectors)**.

3. Find **Canvas** and click "Enable."

4. In the settings modal that pops up, input the required information to enable the integration

  1. **Canvas Domain**

  2. **Client ID** (found in Canvas Admin -> Developer Keys)

  3. **Deployment ID** (found in Canvas Admin -> Settings -> Apps -> View App Configurations -> Claude LTI Settings Button -> Deployment ID)

5. Click "Save Changes." The integration should now show as enabled.

## Questions

If you have any questions about your Claude for Education plan account or the Claude LTI, we encourage you to contact your university’s administrator(s).