Skip to main content

Who owns and manages the data of my Claude for Education account?

This article provides important information about your Claude for Education account associated with your university’s Claude for Education partnership. It includes details about data access and control that were shared with you when your Claude for Education account was set up.

This article is about Claude for Education (a commercial product). For more information about our other commercial products such as Claude for Work and the Anthropic API see here. For our consumer products such as Claude Free, Pro, Max and when accounts from those plans use Claude Code, see here.

Default Settings and Account Management

Your university’s organization's designated Primary Owner manages your Claude for Education account and all associated data.

On Claude for Education, by default, the following capabilities are disabled by default:

  • Primary Owner Data Exports

  • Audit Log

  • Thumbs Feedback

These settings reflect Anthropic’s default approach to Claude for Education, but we understand that universities may have legitimate needs to access data. In these situations, the Primary Owner will need to reach out to Anthropic support to request and enable access.

This includes the ability to request access to your user data through data exports, which may contain your conversations with Claude, uploaded files, and usage patterns. Primary Owners can also remove your access to the Claude for Education account if necessary.

Your organization determines which Claude services and features you can access in your Claude for Education account and they may choose to limit certain functionality.

Governing Agreements

The use of your Claude for Education plan account is governed by the agreement between Anthropic and your university. Please contact your Claude for Education administrator for details of this agreement.

While Anthropic’s Privacy Policy describes how we collect, use and share personal information when acting as a data controller in providing the Claude services to your university, please note that the Anthropic Consumer Terms of Service and Privacy Policy do not apply to the use of the Claude for Education plan where Anthropic acts as the data processor.

Organizational Policies

Your organization may have its own internal policies regarding usage of Claude for Education. Please refer to your university’s policies for guidance.

Questions

If you have any questions about your Claude for Education plan account, we encourage you to contact your university’s administrator(s).

Did this answer your question?