Skip to main content

Use Claude’s chat search and memory to build on previous context

You can prompt Claude to search through your previous conversations to find and reference relevant information in new chats. Claude can also remember context from your chats and carry it into new conversations and Cowork tasks. This article explains how chat search and memory work, what Claude does and doesn't remember, how to review and edit what's saved, and how to turn these features on or off.


Search past chats with Claude

Searching past chats is available to users on paid plans (Pro, Max, Ultra, Team, and Enterprise plans) on the web, Claude Desktop, and Claude Mobile apps.

You can prompt Claude to search through your previous conversations to find relevant information across sessions and reference specific details when needed. Simply ask Claude to find what you discussed before, and it will pull together the appropriate context to keep your conversation flowing. These searches use Retrieval-Augmented Generation (RAG) and will appear as tool calls during your conversations.

What Claude can search

You can prompt Claude to search conversations within these boundaries:

  • All chats outside of projects.

  • Individual project conversations (searches are limited to within each specific project).

Claude is designed not to search chats in which it has used your linked accounts in Personal Finance.

Search and reference past chats

Once the ability to search past chats is rolled out to your account, it will be enabled by default. Just ask Claude about your previous conversations naturally to use it, such as:

  • "What did we discuss about [topic]?"

  • "Can you find our conversation about [subject]?"

  • "Let's continue where we left off with [project]."

When Claude searches your previous chats, you will see this reflected in your current chat as a tool call.

Can I prevent Claude from searching my past chats?

Yes, navigate to Settings > Your Claude (or Settings > Memory in the older Settings layout) and switch the toggle next to Search and reference chats off.

Note: This setting also controls whether Claude Duet, a research preview for Pro, Max, and Ultra plans, can search your past chats. Learn more about getting started with Claude Duet.

Can I exclude a specific past chat from searches?

Incognito chats are available to all Claude users (Free, Pro, Max, Ultra, Team, and Enterprise plans). See Use incognito chats for more information.

When starting a new chat with Claude outside of a project, you'll see a ghost icon in the upper right corner of your screen.

Clicking the ghost icon will open an incognito chat, creating a temporary conversation that isn’t saved to your chat history. Claude won’t pull information from incognito chats when searching previous conversations.

Important: If you’re using an Enterprise or Team plan account, incognito chats are included in standard data exports and follow your organization's data retention policies. You can't search past chats if your organization uses customer-managed encryption keys on an Enterprise plan because conversation content is encrypted.


What is Claude's memory?

Claude can generate memory based on your chats. With the addition of memory, Claude transforms from a stateless chat interface into a knowledgeable collaborator that builds understanding over time.

Memory is on by default for Free, Pro, Max, and Ultra plans on the web, Claude Desktop, and Claude Mobile (update to the latest version of the app). On Team and Enterprise plans, owners control whether memory is available. In most organizations created on or after October 31, 2026 (Pacific Time), memory starts on for each member unless they've turned it off before with the same account. In older organizations, it's off for each member until they turn it on. For the exceptions, see Controls for Team and Enterprise plan owners. Memory is shared between Chat and Claude Cowork when Cowork runs in the cloud; Cowork sessions that run locally on your computer don't use memory.

How does Claude’s memory work?

In addition to searching past chats, enabling Claude's memory feature adds several capabilities.

How Claude stores memory

Claude saves memory as a set of individual topics as you chat, rather than summarizing conversations after they end. Mention that a deadline moved, and your next conversation already knows. Claude saves on its own, and you can also tell Claude to "remember this" to save something directly.

How Claude reviews your memory

From time to time, Claude reviews your memory in the background on Pro, Max, and Ultra plans. It links related notes, merges duplicates, and moves outdated lines under a History heading in the same note. It doesn't add new facts.

Lines it removes are kept for up to 30 days and may be restored, then deleted. To ask for a restore, contact our support team within 14 days.

You can review and edit your memory any time in Settings. Pausing or resetting memory stops this, and the lines that are kept are usually deleted within a week.

As with other deleted data, copies can remain in our systems for up to 30 more days, or longer where the law or our safety policies require.

Project memory

Each project has its own memory. While working in a project, Claude uses the project's memory alongside your memory from chats outside of projects, but not memory from other projects. New memory is saved to the project, and if you have memory turned on, Claude can reference it in chats outside of projects too. To keep a project's memory fully separate, turn off "Use account memory" under Memory on the project's page.

One memory across chat and Claude Cowork

What Claude remembers from your chats is available when you hand it a task in Cowork in the cloud, and what comes up in a Cowork task carries back to chat. For example, ask Cowork to draft an update for your manager, and it already knows who that is and how they like updates written.

Claude Duet, a research preview for Pro, Max, and Ultra plans, also uses and adds to your memory, so what Claude knows about you is there from your first message.

To run a single chat or Cowork task without memory, open a new chat, click the “+” menu, and turn off "Memory." Claude won't use or add to your memory in that chat or task, and your other chats and tasks aren't affected. Your memory setting is set when the task starts and can't be changed later.

Note: Memory across Cowork and chat only works when Cowork runs in the cloud. It isn't available in Cowork sessions that run locally on your computer. Learn more about Cowork in the cloud.

Turn memory on or off for your account

Note: Members of Team and Enterprise plans can turn memory on or off for themselves unless it's turned off for their organization. On Enterprise plans, members whose role is set to Custom also need memory in one of their custom roles. For more information, see Controls for Team and Enterprise plan owners.

You can toggle Claude's memory on by navigating to Settings > Your Claude (or Settings > Memory in the older Settings layout) and turning on Generate memory from chats.

If you want to disable Claude’s memory, click the toggle and you'll see two options:

  • Pause memory: Claude keeps its existing memory, including sensitive topics if you have it turned on, but won't use memory or make new memories. Conversations while memory is paused won't be added to memory if you turn it back on. If you unpause memory, both your memory and sensitive topics memory will be on.

  • Reset memory: Permanently deletes all memories including project memories. Once you select this option and click "Reset memory," this cannot be undone. Upon re-enabling the feature, you’ll start from scratch and Claude will not have its previous memory.

Turn off memory for a single chat

Turning off memory for a single chat is available on the web, Claude Desktop, and the latest version of Claude Mobile.

You can leave memory on for your account and still turn it off for one chat. Claude won't use what it remembers about you in that chat, and nothing from the chat is saved to memory. Unlike an incognito chat, the chat stays in your chat history and Claude can still find it when searching past chats from your other conversations.

You need to turn memory off before you send the first message. Once the chat starts, the setting can't be changed. To change it, start a new chat.

On the web and Claude Desktop

  1. Start a new chat.

  2. Click "+" in the message box.

  3. Click "Memory" to turn it off for this chat.

  4. Send your first message.

After you send your first message, a crossed-out memory icon appears next to the chat title. Chats with memory on don't show an icon.

On Claude Mobile

  1. Start a new chat.

  2. Tap "+" next to the message box.

  3. Turn off the "Memory" switch and close the sheet. If you don't see the switch, tap “More” first.

  4. Send your first message.

After you send your first message, the switch stays visible in the "+" menu (under “More” in some versions) but locked, so you can check a chat's settings at any time.

This works the same way in projects. A chat started with memory off in a project doesn't use your memory or the project's memory. If you want to start the chat in voice mode, turn memory off first, then tap the voice button.

Note: This option only turns memory off. If memory is already off for your account or your organization, or your plan doesn't include it, you won't see "Memory" in the "+" menu. It doesn't appear in incognito chats either.

What Claude remembers

Claude remembers the everyday context that helps it work with you, such as:

  • Your role, projects, and professional context

  • The people and places in your work and life

  • Communication preferences and working style

  • Technical preferences and coding style

  • Project details and ongoing work

​We apply safeguards and conduct evaluations to memory to help keep users safe.

Sensitive topics in memory

By default, Claude does not store topics related to personal or sensitive subject matter, like your health, race, ethnicity, religious beliefs, politics, gender identity, and other similar areas.

If these are topics you'd rather not keep re-explaining, you can choose to include them. Turn on Include sensitive topics in memory in Settings > Your Claude (or Settings > Memory in the older Settings layout). You can also turn it on from the one-time notice Claude shows in chat the first time it declines to save a memory because it referenced a sensitive topic.

Once the setting is on:

  • Claude saves sensitive topics going forward. Anything from before you turned it on isn't saved retroactively.

  • Each time Claude saves something on one of these topics, a notice appears above the message box so you can review it or update your settings.

    • If you’re using Claude for iOS or Android, this notice will only appear if you’re on the latest version of the mobile app. If you’re using an older version or the mobile app, you will not see this notice, and Claude won't save the sensitive topic to its memory.

If you decline the notice, or turn the setting off later, Claude removes any sensitive items already saved to memory.

Important: Some information is never saved to memory, even if you ask. This includes government ID numbers, criminal history, financial account numbers, and immigration status. Claude will let you know when it can't save something for this reason.

What Claude doesn't remember

Incognito chats

Incognito chats are available to all Claude users (Free, Pro, Max, Ultra, Team, and Enterprise plans).

When starting a chat with Claude outside of a project, you will see a ghost icon in the upper right corner of your screen; clicking this enables incognito chats. When this mode is switched on, Claude won’t remember your chats, so they won’t be saved to Claude’s memory or your chat history. Close your current incognito chat when you’re ready for Claude to start remembering your conversations again.

Chats with memory turned off

If you turn off memory in the “+” menu when you start a new chat, Claude doesn't use memory in that chat, doesn’t search your past chats from it, and doesn’t save anything from it to memory. Unlike incognito chats, they stay in your chat history.

Chats that used your linked accounts

Once Claude has used your linked accounts in Personal Finance in a chat, it's designed not to save anything from that chat to memory or search that chat later. Learn more in Use Personal Finance in Claude.


Data retention and privacy

  • Claude updates memory as you chat.

  • When a conversation is deleted, including under a retention period, memory entries generated from it aren’t removed, but you can delete individual memories while memory is on.

  • Your saved memory is included in data exports.

  • Enterprise data retention policies apply to chat search and incognito chats.

Important: If your organization has set a custom data retention period that covers chats, it also applies to your memory, except project memory, while the new unified Claude experience is on for your organization. A memory entry that hasn’t been updated for longer than that period is deleted, and parts of an entry can be removed while the rest stays. This includes entries saved before the period was set, and it still applies while your memory is paused. Project memory is deleted when the project is deleted. As with chat, we may retain content flagged by our trust and safety systems or as required by law.


User controls and visibility

You have several mechanisms for managing and overseeing Claude's memory.

View and manage your memory

See exactly what Claude remembers about you in Settings > Your Claude by selecting "Manage" next to Your memory (or in Settings > Memory in the older Settings layout). Everything Claude remembers is listed under Topics. Select any topic to read it, then use the edit icon to change it or select "Delete" to remove it. Fix something in one topic and the change applies to every conversation from then on.

You can also update memory directly from a chat. Tell Claude what you'd like it to remember, change, or forget, and the update applies to your next conversation.

Past chat citations

When Claude references previous conversations through search, you'll see citations linking back to the original chats, along with the option to delete specific conversations.

Toggle search past chats and memory on/off

You maintain control over Claude’s ability to search past chats and use memory. You can turn these features on and off again when needed in Settings > Your Claude (or Settings > Memory in the older Settings layout), or turn memory off for a single chat or task from the "+" menu before you send the first message.

Importing your memory from other AI tools

You can now transfer your memory between Claude and other AI services. This feature lets you import memories from other AI assistants or export your Claude memory for backup or migration. This feature is experimental and still in active development, but for best practices, see this article: Importing and exporting your memory from Claude.


Controls for Team and Enterprise plan owners

Memory and sensitive topics are two separate controls for your organization. Owners control whether memory is available. In organizations created on or after October 31, 2026 (Pacific Time), memory starts on for each member unless they've turned it off before with the same account, and they can turn it off at any time. In older organizations, it's off for each member until they turn it on. If your organization was upgraded from another plan, what counts is when it was first created, not the date of the upgrade. In HIPAA-enabled organizations, organizations on Claude's government platforms, and Claude for Teachers organizations, memory doesn't start on. Each member can check their own setting in Settings > Your Claude (see Turn memory on or off for your account).

Organization-level memory controls

Owners and Primary Owners can turn memory on or off for the organization in Organization settings > Capabilities. This organization-wide setting is on by default. While it's on, individual users manage their own memory settings. Owners can't turn memory on for individual users.

Enabling memory doesn't enable sensitive topics, and even if you allow sensitive topics for your organization, nothing in those categories is saved until each user opts in themselves. Once a user has opted in, they control their own sensitive memories: they can view and delete individual entries, or turn sensitive topics off to stop saving new ones. Owners can't view or edit a user’s individual memories.

When an owner turns memory off for the organization, Claude stops using and saving memory for all users, and users can’t turn it back on for themselves. This doesn’t apply to Claude products that have their own memory, like Claude Tag and Claude Science. Some projects also keep using their own project memory.

Important: Turning off memory at the organization level doesn’t delete existing memory entries. Claude can use them again if an owner turns memory back on. While memory is off, users can’t view or delete their entries in Settings.
​
If your organization has a custom data retention period that covers chats, it still applies while memory is off (see Data handling and compliance below).

The new memory experience isn’t available to organizations with HIPAA or public-sector agreements. Organizations with a custom data retention period that covers chats get it only when the new unified Claude experience is on.

Data handling and compliance

  • Memory entries are stored with encryption at rest. When a conversation is deleted, including under a retention period, memory entries generated from it aren’t removed, but members can delete individual memories while memory is on.

  • If your organization has a custom data retention period that covers chats, it also applies to current members’ memory, except project memory, while the new unified Claude experience is on for your organization. Project memory is deleted when the project is deleted, including under a data retention period that covers projects. For what custom data retention doesn’t cover, see “Data retention and deletion” in Set up and manage the new unified Claude experience.

  • Incognito chats don't contribute to memory and aren't visible in members' chat histories, but they remain available to owners through data export and are subject to your data retention policies (retained for at least 30 days for safety purposes).

Audit logging and data exports

  • Audit logging (Enterprise plans only): The system logs when owners turn org-level memory controls on or off. Standard conversation access logging applies to memory entries. Individual member memory edits aren't logged.

  • Data exports: Memory entries are included in standard conversation history exports. Turning memory off doesn't remove memory from data exports. Incognito chats are included in organizational data exports.


Information for legacy memory users

Important: We've introduced an improved experience for memory from chats. If you see Settings > Memory, or a Generate memory from chats setting in Settings > Your Claude in the updated Settings layout, you're using the new memory experience and the sections above apply to you. The sections below only apply to people who have the legacy memory experience and see Memory in Settings > Capabilities, or a Generate memory from chats setting in the updated Settings layout.

Search past chats with Claude

Searching past chats is available to users on paid plans (Pro, Max, Ultra, Team, and Enterprise plans) on the web, Claude Desktop, and Claude Mobile apps.

You can prompt Claude to search through your previous conversations to find relevant information across sessions and reference specific details when needed. Simply ask Claude to find what you discussed before, and it will pull together the appropriate context to keep your conversation flowing. These searches use Retrieval-Augmented Generation (RAG) and will appear as tool calls during your conversations.

What Claude can search

You can prompt Claude to search conversations within these boundaries:

  • All chats outside of projects.

  • Individual project conversations (searches are limited to within each specific project).

Search and reference past chats

Once the ability to search past chats is rolled out to your account, it will be enabled by default. Just ask Claude about your previous conversations naturally to use it, such as:

  • "What did we discuss about [topic]?"

  • "Can you find our conversation about [subject]?"

  • "Let's continue where we left off with [project]."

When Claude searches your previous chats, you will see this reflected in your current chat as a tool call.

Can I prevent Claude from searching my past chats?

Yes, navigate to Settings > Your Claude (or Settings > Capabilities in the older Settings layout) and find the Memory section. Switch the toggle next to “Search and reference chats” off:

Can I exclude a specific past chat from searches?

Incognito chats are available to all Claude users (Free, Pro, Max, Ultra, Team, and Enterprise plans). See Use incognito chats for more information.

When starting a new chat with Claude outside of a project, you'll see a ghost icon in the upper right corner of your screen:

Clicking the ghost icon will open an incognito chat, creating a temporary conversation that isn’t saved to your chat history. Claude won’t pull information from incognito chats when searching previous conversations.

Important: If you’re using an Enterprise or Team plan account, incognito chats are included in standard data exports and follow your organization's data retention policies. You can’t search past chats if your organization uses customer-managed encryption keys on an Enterprise plan because conversation content is encrypted.


What is Claude's memory?

A small number of Team and Enterprise organizations still use the legacy memory from chats experience. Memory applies to chats on the web, Claude Desktop, and Claude Mobile, and is not currently available for Cowork.

Claude can now generate memory based on your chat history. With the addition of memory, Claude transforms from a stateless chat interface into a knowledgeable collaborator that builds understanding over time.

How does Claude’s memory work?

In addition to searching past chats, enabling Claude’s memory feature adds several capabilities.

Memory summary

Claude will automatically summarize your conversations and create a synthesis of key insights across your chat history (not including chats in projects). This synthesis is updated every 24 hours and provides context for every new standalone conversation.

Project memory and summary

Each project has its own separate memory space and dedicated project summary, so the context within each of your projects is focused, relevant, and separate from other projects or non-project chats.

Enable Claude’s memory

Note: Members of Enterprise plans can only enable this feature individually when it’s enabled by an Owner for their organization. See Controls for Enterprise plan Owners for more information.

You can toggle Claude's memory on by navigating to Settings > Your Claude (or Settings > Capabilities in the older Settings layout):

If you want to disable Claude’s memory, click the toggle to see two options:

  • Pause memory: Claude keeps its existing memory but won’t use memory or make new memories. Conversations with Claude while memory is paused will not be summarized into its memory should you turn the feature back on.

  • Reset memory: Permanently deletes all memories including project memories. Once you select this option and click “Reset memory,” this cannot be undone. Upon re-enabling the feature, you’ll start from scratch and Claude will not have its previous memory.

Note: Turning memory off also hides your monthly recap. Learn more about the monthly recap.

What does Claude remember?

Claude focuses on work-related context that helps improve collaboration. You will see this information reflected in your memory or project summary:

  • Your role, projects, and professional context

  • Communication preferences and working style

  • Technical preferences and coding style

  • Project details and ongoing work

What Claude doesn't remember

Incognito chats

Incognito chats are available to all Claude users (Free, Pro, Max, Ultra, Team, and Enterprise plans).

When starting a chat with Claude outside of a project, you will see a ghost icon in the upper right corner of your screen; clicking this enables incognito chats. When this mode is switched on, Claude won’t remember your chats, so they won’t be saved to Claude’s memory or your chat history. Close your current incognito chat when you’re ready for Claude to start remembering your conversations again.


Data retention and privacy

All memory will be retained in accordance with existing chat data retention policies.

  • Deleted conversations are removed from memory synthesis.

  • Claude’s memory is updated within 24 hours when conversations are created, modified, or deleted.

  • All memory data is included in data exports.

  • Enterprise data retention policies apply to chat search and incognito chats.


User controls and visibility

You have several mechanisms for managing and overseeing Claude's memory.

View and manage your memory summary

See exactly what Claude remembers about you by navigating to Settings > Your Claude and selecting "Manage" next to Your memory (or, in the older Settings layout, Settings > Capabilities and clicking "View and manage memory"). The Manage memory modal displays everything Claude remembers about you. In addition to asking Claude to edit the existing summary, you can also tell Claude what you want it to remember. To add custom instructions to Claude’s memory, click the pencil icon in the lower left corner of the summary.

You can also update your memory summary directly from your chats. Simply tell Claude what you'd like it to remember, and it will update your memory summary without needing to leave the conversation. Any edits made in this way will immediately apply to your next conversation, so you don’t need to wait for the daily synthesis to run.

Past chat citations

When Claude references previous conversations through search, you'll see citations linking back to the original chats, along with the option to delete specific conversations.

Toggle search past chats and memory on/off

You maintain control over Claude’s ability to search past chats and use memory – you can always disable these features and enable them again when needed in Settings > Your Claude (or Settings > Capabilities in the older Settings layout).

Importing your memory from other AI tools

You can now transfer your memory between Claude and other AI services. This feature lets you import memories from other AI assistants or export your Claude memory for backup or migration. This feature is experimental and still in active development, but for best practices, see this article: Importing and exporting your memory from Claude.


Controls for Team and Enterprise plan owners

Team and Enterprise plan Owners and Primary Owners have specific controls for managing memory features across their organizations.

Organization-level memory controls

The organization-wide Generate memory from chat history toggle is enabled by default. When enabled, individual users can manage their own memory settings. Owners can disable the memory summary feature for their entire organization in Organization settings > Capabilities. When an owner disables it, Claude stops using and generating memory for all users, and individual users cannot turn it back on for themselves. This does not apply to Claude products that have their own memory, like Claude Tag and Claude Science.

Important: Disabling Claude’s memory at the organization level does not delete existing memory synthesis data. Claude can use it again if an owner re-enables memory.

Data handling and compliance

  • Chat summaries are stored alongside conversation data and follow your organization's existing data retention policies. When a conversation is deleted, its summary is also deleted.

  • Memory synthesis is stored with encryption at rest and is tied to underlying conversations. As conversations are deleted, or expire under a custom data retention period on Enterprise plans, the synthesis updates accordingly.

  • Incognito chats don't contribute to memory and aren't visible in users' chat histories, but they remain available to owners through data export features and are subject to your existing data retention policies (retained for at least 30 days for safety purposes).

Audit logging and data exports

  • Audit logging (Enterprise plans only): The system logs when org-level memory toggles are enabled or disabled by owners. Standard conversation access logging applies to memory synthesis. Individual user memory edits are not logged.

  • Data exports: Memory synthesis and chat summaries are included in standard conversation history exports. Turning memory off doesn't remove memory from data exports. Incognito chats are included in organizational data exports. All exported chat summaries remain tied to their source conversations.

Important: All memory will be retained and exportable by admins in accordance with your organization's data retention policies.

Did this answer your question?