Skip to main content

How to update Claude for iOS

If you aren’t seeing the latest features on Claude for iOS, you may need to update your mobile app manually by following these instructions from Apple:

  1. Open the App Store.

  2. Tap the "My Account" button or your photo at the top of the screen.

  3. Scroll down to see pending updates.

  4. Tap "Update" next to Claude for iOS to update it to the newest version.

Note: If you use Claude for Intune, the managed version of Claude for iOS for Enterprise plans, your IT team controls when it updates if your organization installed it through Intune. See Set up Claude for Intune for details.

Did this answer your question?