Skip to main content

Use Claude Code with your Team or Enterprise plan

Updated over 3 weeks ago

What is Claude Code?

Claude Code is a command line tool that gives you access to Claude models directly in your terminal, allowing you to delegate complex coding tasks while maintaining transparency and control.

Claude Code is included with every Team plan seat. Premium seats offer more usage for team members with heavier workloads. For Enterprise plans, Claude Code is included with the single Enterprise seat on new and self-serve plans. On older Enterprise plans, Claude Code is available on Chat + Claude Code seats (usage-based billing) and Premium seats (seat-based billing).

With a Team or Enterprise plan, you can access Claude on the web, desktop, and mobile apps, plus Claude Code in your terminal—all with one unified subscription.

Why use Claude and Claude Code?

Combine two powerful AI products in one unified subscription:

  • Use Claude for writing, research, analysis, and collaboration across teams.

  • Use Claude Code for terminal-based coding workflows and development tasks.


Connect Claude Code to your Team or Enterprise plan

Step 1: Confirm Claude Code access (Enterprise plans only)

If your organization is on a new or self-serve Enterprise plan, Claude Code is already included with every Enterprise seat — no additional purchase is needed. Proceed to Step 2.

Note: If your organization has a HIPAA-ready Enterprise plan, Claude Code is included in your seat but is not covered under the HIPAA-ready offering. See HIPAA-ready Enterprise plans for details.

If your organization is on an older Enterprise plan with Chat and Chat + Claude Code seats, or Standard and Premium seats, you'll need to ensure you have a seat type that includes Claude Code. Owners can purchase or reassign Chat + Claude Code / Premium seats in Organization settings > Organization. See Purchasing and managing seats on Enterprise plans for details.

Step 2: Download and install Claude Code

Note: If you already have Claude Code installed on your computer, proceed to Step 3.

Once you confirm you have access, follow the installation instructions in our Claude Code Docs for the environment you're using.

Step 3: Authenticate with the Team or Enterprise account

  1. Type claude within your Terminal window to start a Claude Code session.

  2. When prompted during setup or first use, select a login method.

    1. If you're already logged in to Claude Code via a different account, run /login to select a different login method.

  3. Select “Claude account with subscription” to be routed to an OAuth prompt.

  4. Select your Team or Enterprise plan and click “Authorize.”

  5. Your premium seat subscription will be linked to Claude Code.

Having trouble using your Team or Enterprise account to access Claude Code?

If you're not seeing the option to authenticate with your preferred account, follow these steps to update Claude Code:

  1. Log out of your active session completely using the /logout command.

  2. Run claude update.

  3. Restart your terminal completely for the change to take effect.

  4. Run claude and select the correct account to use Claude Code.


What happens when you hit usage limits

If your organization is on a usage-based Enterprise plan (including self-serve Enterprise), there are no per-seat usage limits—usage is based on consumption and billed at API rates. See How am I billed for my Enterprise plan? for details on how usage billing works.

If your organization is on a Team plan or a seat-based Enterprise plan, you can enable extra usage to allow team members to continue working with Claude and Claude Code after reaching their included usage limits. See Extra usage for Team and seat-based Enterprise plans for more information.

Did this answer your question?