Skip to main content

Use Claude with iOS apps

Claude can now connect with your iOS device's system apps to help you take action directly from your conversations. When you chat with Claude, it can draft messages, emails, or calendar events, find locations, manage reminders, and analyze your health and fitness data — all seamlessly integrated with your mobile apps.

This feature is supported on all Claude plans and works with iOS system apps (Messages, Mail, Calendar, Maps, Reminders, and Location Services), as well as compatible third-party apps. Health features are currently in beta, require a Pro, Max, or Ultra plan, and are available in the US only.

What can Claude do with iOS apps?

Claude can help you:

  • Draft and send messages through the Messages app or any messaging platform like WhatsApp, Slack, or Messenger.

  • Compose emails that open directly in the Mail app or any other email platform like Gmail or Outlook with the subject and content pre-filled.

  • Access your location to provide contextual suggestions for nearby places and services.

  • Display locations on maps and help you navigate to restaurants, stores, and other destinations.

  • Read and manage your calendar to check availability, create events, and schedule meetings.

  • Create and manage reminders to help you stay organized with tasks and lists.

  • Read and analyze your health data to help you understand fitness patterns, track progress toward goals, and visualize trends with native charts (Pro, Max, and Ultra plans only).

Limitations

  • Location: Members of Team or Enterprise plans can’t access the location tool at this time.

  • Calendar: Ability to edit events depends on your ownership of the event.

  • Reminders: Claude cannot create or edit reminder lists themselves, only items within existing lists.

  • Contacts: Claude does not have direct access to your contacts.

  • Health: Available in beta on Pro, Max, and Ultra plans only. Currently limited to users in the US. Claude can read health data but cannot write or modify entries in Apple Health.


How Claude helps you take action

When Claude determines that using one of these features would be helpful, it will automatically suggest it. You'll see a card or prompt within your conversation that lets you review and take action with Claude’s help.

Send texts and emails with Messages and Mail

  1. Ask Claude to help draft a message or email (for example: "Help me write a text to my team about tomorrow's meeting").

  2. Claude will prepare the message and show you a preview.

  3. Tap the message card to open your Messages app or Mail app.

    1. Third-party apps (WhatsApp, Messenger, Signal) are also supported.

  4. Review the pre-filled content and make any changes if needed.

  5. Send the message as you normally would.

Example: "Draft an email to my manager explaining that I'll be late to the morning meeting due to a doctor's appointment."

Use location for contextual suggestions

  1. Ask Claude for location-based recommendations (for example: "What's nearby for dinner?").

  2. Claude will request access to your location if not already granted.

  3. Based on your location, Claude provides relevant suggestions.

  4. You can view locations on a map and get navigation directions.

Example: "Find good restaurants near me that are open now."

Display locations with Maps

  1. When Claude suggests locations, they can be displayed on an interactive map.

  2. Tap on any location to see more details.

  3. Select a location to open it in Apple Maps for navigation.

  4. Get turn-by-turn directions directly from the map.

Example: "Show me coffee shops within walking distance on a map."

Manage your calendar

  1. Ask Claude to check your schedule or create events.

  2. Claude will request calendar access if not already granted.

  3. For checking availability: Claude reads your calendar and identifies free slots.

  4. For creating events: Claude prepares event details and adds them to your calendar.

  5. You can edit or delete events as needed.

Examples:

  • "When am I free this week for a 30-minute meeting?"

  • "Schedule a dentist appointment for next Friday at 10 AM."

  • "Add a weekly team standup every Monday at 9 AM."

Create and manage reminders

  1. Ask Claude to create reminders or add items to lists.

  2. Claude will request Reminders access if not already granted.

  3. Claude can add items to existing lists or create new reminders.

  4. Set due dates, priorities, and notes for reminders.

  5. Manage recurring reminders for regular tasks.

Examples:

  • "Add milk and eggs to my grocery list."

  • "Remind me to call the dentist tomorrow at 2 PM."

  • "Create a packing list for my trip next week."

Note that when Claude uses tools to take these actions, their use is preserved in the conversation history in the same way as any tool.


Access and analyze your health data

Note: Health features are available in beta on Pro, Max, and Ultra plans only, and currently limited to users in the US.

Claude can read your health and fitness data from Apple Health to help you understand patterns, track progress, and make informed decisions about your wellbeing. When you ask Claude about your health data, it can display insights using native charts that feel integrated with iOS.

Important: We are not a medical device and cannot provide medical guidance. Always consult a licensed professional.

What health data can Claude access?

With your permission, Claude can read the following types of data from Apple Health:

  • Activity metrics: Steps, distance, flights climbed, active calories, exercise minutes, move and stand hours.

  • Workouts: Type (running, cycling, strength, yoga, etc.), duration, distance, heart rate data, and calories burned.

  • Vitals: Heart rate, resting heart rate, heart rate variability (HRV), blood pressure, respiratory rate, and blood oxygen.

  • Body measurements: Weight, height, body mass index, and body fat percentage.

  • Sleep: Total sleep time, sleep stages, time in bed, and sleep efficiency.

  • Nutrition: Calories consumed, macronutrients, water intake, and micronutrients (if tracked).

Note: By default, Claude doesn't save health information to memory. If you turn on Include sensitive topics in memory, Claude may remember health-related context from your conversations. Learn more about sensitive topics in memory.

How to use health features

  1. Ask Claude a question about your health or fitness data (for example: "How have my runs been trending this month?" or "Show me my sleep patterns over the past two weeks").

  2. Claude will request access to your health data if not already granted.

  3. Review the permission prompt and select your preferred option.

  4. Claude analyzes your data and provides insights, often with visual charts to help you understand trends.

Example prompts

  • "Help me create a training plan for my upcoming half-marathon based on my recent running data."

  • "Why have I been feeling tired lately? Can you look at my sleep and activity data?"

  • "Show me how my resting heart rate has changed over the past three months."

  • "Compare my workout consistency this month versus last month."

  • "What patterns do you see in my step count throughout the week?"

Understanding health visualizations

Claude displays health insights using native iOS charts that appear directly in your conversation. These charts can show:

  • Bar charts for comparing activity across days or weeks.

  • Line charts for tracking trends over time (pace, heart rate, weight)

  • Progress indicators for goals and milestones

Tap on chart elements to see more details about specific data points.

Usage guidelines for optimal results

To get the best results, be specific about what you want, include relevant details like dates, times, and locations in your requests, and review content before sending or saving. Claude understands natural language, so you can make requests conversationally.


What data can Claude access?

Claude only accesses the data necessary for each specific request:

  • Location: Current location only when relevant to your request.

  • Calendar: Event details to check availability and create/modify events.

  • Messages/Email: Claude does not read existing messages or emails, only creates new content.

  • Reminders: Existing lists and items to add/manage tasks.

  • Health: Activity, workout, vital signs, body measurements, sleep, and nutrition data — only when you ask a question that requires this information and have granted permission.

Claude's connection to your iOS apps works through your device's built-in sharing and permission systems—the same secure methods you use with any iPhone app.

Do I need to grant permission to Claude for iOS?

Permission requirements vary by feature:

  • Messages and Email: No permissions required (uses your device’s built-in sharing system).

  • Calendar Events: Permission required for reading calendar; writing can use system UI without permission.

  • Location and Maps: Permission required when Claude needs to access your location.

  • Reminders: Prompted when Claude needs to access reminder lists.

  • Health: Permission required. Claude will request access to specific health data categories when needed.

For features requiring permissions (like location or calendar access), Claude will request permission contextually with clear explanations of why the access is needed. You’ll be prompted to approve the action with three options: Allow once, Always allow, or Don't allow.

These permissions can be managed at any time in your device settings by going to Settings > Claude. You'll see all available permissions like Location, Calendar, and Reminders and can tap on each permission to adjust access levels. You can toggle between "While Using App” and “Ask next time” to change Claude’s access, or remove permissions by choosing “Never.”

Health permissions work differently from other app permissions. When Claude requests health access, you'll see the standard iOS Health permissions screen where you can choose exactly which data types to share. You can modify these permissions at any time by going to Settings > Health > Data Access & Devices > Claude.

Claude will only request permissions if needed for specific features, and you can always choose to decline while still using other capabilities.


Troubleshooting

Claude isn't offering to use my apps

  • Make sure you're using the latest version of the Claude iOS app. For instructions, see How to update Claude for iOS.

  • Try being more specific in your request (refer to the examples listed above).

  • Restart Claude for iOS and try again.

Permission prompts don't appear

  • Check that the app for which Claude needs permissions is installed and set up on your phone.

  • Verify iOS system permissions by navigating to Settings > Privacy & Security.

  • Ensure Claude for iOS has the necessary permissions enabled.

Features aren't working as expected

  • Your iOS mobile apps may format content slightly differently than Claude.

  • You can always edit the content in the destination app before sending or saving.

  • Some features may vary based on your iOS version.

Calendar events aren't opening correctly

  • Verify you have a calendar app installed.

  • Check that your preferred calendar app is set as the default for calendar events.

  • Make sure the calendar app you’re trying to use is up to date.

Health data isn't appearing or seems incomplete

  • Verify that you have a Pro, Max, or Ultra plan and are located in the US.

  • Check that you've granted Claude access to the relevant health data types in Settings > Health > Data Access & Devices > Claude.

  • Ensure your health data is being recorded. Some data types require an Apple Watch or compatible device.

  • If you recently started tracking a metric, there may not be enough historical data for trend analysis.

  • Try asking about a specific data type to confirm which categories Claude can access.

Need more help? If you're experiencing issues with these features, try restarting Claude for iOS or updating to the latest version from the App Store.

Did this answer your question?