# Use Claude with Android apps

Claude can now connect with your Android device's system apps to help you take action directly from your conversations. When you chat with Claude, it can draft messages, emails, calendar events, set alarms and timers, find locations, and more—all through your everyday apps without copy-paste.

This feature is supported on all Claude plans and works with your device's native and third-party apps, including messaging, email, calendar, alarms, timers, location services, maps, and Health Connect (in beta on Pro, Max, and Ultra plans only).

## What can Claude do with Android apps?

Claude can help you:

- **Draft and send messages** through your default messaging app or third-party apps (e.g. WhatsApp, Slack, Messenger).

- **Compose emails** that open directly in your Android device's email app with content pre-filled.

- **Access your location** to provide contextual suggestions for nearby places and services.

- **Display locations on maps** and help you navigate to restaurants, stores, and other destinations.

- **Read and manage your calendar** to check availability, create events, and schedule meetings.

- **Set alarms** directly through your Clock app.

- **Set timers** directly for cooking, workouts, or any activity.

- **Read and analyze your health data** through Health Connect to help you understand fitness patterns, track progress toward goals, and visualize trends with native charts.

### Limitations

- **Location:** Members of Team or Enterprise plans can’t access the location tool at this time.

- **Calendar:** Ability to edit events depends on your ownership of the event.

- **Reminders:** These are exclusively available on Claude for iOS, so Claude can’t create and manage reminders on Android.

- **Contacts:** Claude does not have direct access to your contacts.

- **Health:** Available on Pro, Max, and Ultra plans only. Requires Android 14 or later and Health Connect. Currently limited to users in the US. Claude can read health data but cannot write or modify entries in Health Connect.

---

## How Claude helps you take action

When Claude determines that using one of these features would be helpful, it will automatically offer to help. You'll see a card or prompt within your conversation that lets you review and take action with Claude’s help.

### Send texts and emails with Messages and Mail

1. Ask Claude to help draft a message or email (for example: "Draft an email to my supervisor about the project update").

2. Claude will prepare the content and show you a preview.

3. Tap the message card to open your messaging or email app.

4. Review the pre-filled content and make any changes if needed.

5. Send the message as you normally would.

**Example:** "Draft a message to my study group about canceling tonight's session."

### Use location for contextual suggestions

1. Ask Claude for location-based recommendations (for example: "What restaurants are near me?").

2. Claude will request access to your location if not already granted.

3. Based on your location, Claude provides relevant suggestions.

4. You can view locations on a map and get navigation directions.

**Example:** "Find nearby parks for jogging."

### Display locations with Maps

1. When Claude suggests locations, they can be displayed on an interactive map.

2. Tap on any location to see more details.

3. Select a location to open it in Google Maps for navigation.

4. Get turn-by-turn directions directly from the map.

**Example:** "Show me hardware stores within five miles on a map."

### Manage your calendar

1. Ask Claude to check your schedule or create events.

2. Claude will request calendar access if not already granted.

3. For checking availability: Claude reads your calendar and identifies free slots.

4. For creating events: Claude prepares event details and adds them to your calendar.

5. You can edit or delete events as needed.

**Examples:**

- "What meetings do I have tomorrow?"

- "Schedule a team lunch for next Thursday at noon."

- "Create a recurring workout session every Tuesday and Thursday at 6 AM."

### Set alarms and timers using Clock apps

1. Ask Claude to set an alarm or timer.

2. Claude will automatically create the alarm or start the timer.

3. Your device's Clock app will handle the alarm or timer.

4. You'll receive notifications as normal when the alarm goes off or timer ends.

**Examples:**

- "Set an alarm for 7 AM tomorrow."

- "Start a 20-minute timer for my workout."

---

## Access and analyze your health data

**Note:** Health features are available in beta on Pro, Max, and Ultra plans only, require Android 14 or later, and are limited to users in the US.

Claude can read your health and fitness data from Health Connect to help you understand patterns, track progress, and make informed decisions about your wellbeing. When you ask Claude about your health data, it can display insights using native charts that feel integrated with Android.

**Important:** We are not a medical device and cannot provide medical guidance. Always consult a licensed professional.

### What is Health Connect?

Health Connect is Android's centralized platform for health and fitness data. It aggregates information from various fitness apps and wearables (like Fitbit, Samsung Health, and Google Fit) into a single, secure location. Claude accesses your health data through Health Connect, which means it can see data from any app you've connected to Health Connect.

If you haven't set up Health Connect yet, you can find it in your device settings or download it from the Google Play Store.

### What health data can Claude access?

With your permission, Claude can read the following types of data from Health Connect:

- **Activity metrics:** Steps, distance, floors climbed, active calories, and exercise duration

- **Workouts:** Type (running, cycling, strength training, etc.), duration, distance, heart rate data, and calories burned

- **Vitals:** Heart rate, resting heart rate, heart rate variability (HRV), blood pressure, respiratory rate, and blood oxygen

- **Body measurements:** Weight, height, body mass index, and body fat percentage

- **Sleep:** Total sleep time, sleep stages, and time in bed

- **Nutrition:** Calories consumed, macronutrients, hydration, and micronutrients (if tracked)

**Note:** By default, Claude doesn't save health information to memory. If you turn on **Include sensitive topics in memory**, Claude may remember health-related context from your conversations. Learn more about **[sensitive topics in memory](https://support.claude.com/en/articles/11817273-use-claude-s-chat-search-and-memory-to-build-on-previous-context#h_6fe1d0e66f)**.

### How to use health features

1. Ask Claude a question about your health or fitness data (for example: "How active have I been this week?" or "Show me my sleep trends").

2. Claude will request access to your health data through Health Connect if not already granted.

3. Review the permission prompt and select the data types you want to share.

4. Claude analyzes your data and provides insights, often with visual charts to help you understand trends.

### Example prompts

- "Help me understand my workout patterns over the past month."

- "I've been sleeping poorly—can you analyze my sleep data and look for patterns?"

- "Show me how my daily step count compares week over week."

- "What's my average resting heart rate, and how has it changed recently?"

- "Create a summary of my fitness activity for the past 30 days."

### Understanding health visualizations

Claude displays health insights using native Android charts that appear directly in your conversation. These charts can show:

- **Bar charts** for comparing activity across days or weeks

- **Line charts** for tracking trends over time (pace, heart rate, weight)

- **Progress indicators** for goals and milestones

Tap on chart elements to see more details about specific data points.

## Usage guidelines for optimal results

Be specific about what type of action you want Claude to take and include all relevant details like recipients, dates, times, and durations in your request. For alarms, specify AM/PM and any recurring days you need. For timers, mention what the timer is for to help with labeling. Always review content in the destination app before sending or saving.

---

## What data can Claude access?

Claude only accesses the data necessary for each specific request:

- **Location:** Current location only when relevant to your request.

- **Calendar:** Event details to check availability and create/modify events.

- **Messages/Email:** Claude does not read existing messages or emails, only creates new content.

- **Alarms and timers:** Created directly without accessing personal data.

- **Health:** Activity, workout, vital signs, body measurements, sleep, and nutrition data from Health Connect — only when you ask a question that requires this information and have granted permission.

Claude's connection to your Android apps works through your device's standard sharing system and intent system—the same secure methods used by all Android apps.

## Do I need to grant permissions to Claude for Android?

Permission requirements vary by feature:

- **Messages and Email:** No permissions required (uses Android's sharing system).

- **Calendar Events:** Claude needs your permission to read your calendar and view events, but can write to your calendar or draft calendar events using just the system UI (no permissions required).

- **Location and Maps:** Permission required when Claude needs to access your location.

- **Alarms and Timers:** Uses your device's standard alarm and timer functions.

- **Health Connect:** Permission required. Claude will request access to specific health data categories when needed.

For features requiring permissions (like location or calendar access), Claude will request permission contextually with clear explanations of why the access is needed. You’ll be prompted to approve the action with three options: Allow once, Always allow, or Don't allow.

![](https://downloads.intercomcdn.com/i/o/lupk8zyo/1707351614/ccb910e4b87b1e96ad9a11bbd835/b57b2130-d8d6-4499-89f6-6c12de236fd4?expires=1795533300&amp;signature=9c167e57759ddf6dd374f8bbe996d4fc5cfd8fbd34c5c862659f33e2c4b952ca&amp;req=dScnEcp7nIdeXfMW1HO4zQe5G1qK2Cb3S5x65TIld%2FCI3VAJL6xiwPYBFM4C%0A8FDR8Kciy7%2FdtehM88w%3D%0A)

These permissions can be managed at any time in your device settings by going to Settings > Apps > Claude > Permissions. Click into each permission listed under **Allowed** and **Not allowed** to make changes. You can toggle between “Allow only while using the app” or “Ask every time” to change Claude’s access, or remove permissions by choosing “Don’t allow.” Claude will only request permissions if needed for specific features, and you can always choose to decline while still using other capabilities.

Health Connect permissions are managed separately from other app permissions. When Claude requests health access, you'll see the Health Connect permissions screen where you can choose exactly which data types to share. You can modify these permissions at any time by going to Settings > Apps > Health Connect > App permissions > Claude.

---

## Troubleshooting

### Claude isn't offering to use my apps

- Make sure you're using the latest version of Claude for Android. For instructions, see **[How to update Claude for Android](https://support.claude.com/en/articles/11825394-how-to-update-claude-for-android)**.

- Try being more specific about wanting to send a message, create an event, or set a timer (see examples above).

- Restart Claude for Android and try again.

### Permission prompts don't appear

- Check that the app for which Claude needs permissions is installed and set up on your phone.

- Navigate to Settings > Apps > Claude to verify that Claude for Android has the required permissions.

- Ensure your Android OS is up to date.

### Sharing options don't appear for messages or emails

- Check that you have messaging and email apps installed and set up.

- Try clearing the Claude for Android cache in your device settings:

  - Navigate to your app settings and select "Claude" from the list.

  - Select "Storage & cache."

  - Tap "Clear cache."

### Calendar events aren't opening correctly

- Verify you have a calendar app installed.

- Check that your preferred calendar app is set as the default for calendar events.

- Make sure the calendar app you’re trying to use is up to date.

### Alarms or timers aren't being created

- Ensure your device's Clock app is enabled and up to date.

- Check that "Do Not Disturb" settings aren't preventing alarms.

### Content appears different than expected

- Your Android mobile apps may format content slightly differently than Claude.

- You can always edit the content in the destination app before sending or saving.

- Some features may vary depending on your specific Android version and device manufacturer.

### Health data isn't appearing or seems incomplete

- Verify that you have a Pro, Max, or Ultra plan and are located in the US.

- Ensure you're running Android 14 or later.

- Check that Health Connect is installed and that your fitness apps are connected to it.

- Verify that you've granted Claude access to the relevant health data types in Settings > Apps > Health Connect > App permissions > Claude.

- If you recently started using Health Connect, there may not be enough historical data for trend analysis.

- Some data types require a compatible wearable device (like a Fitbit or Samsung Galaxy Watch).

- Health Connect isn’t supported when using work profiles on Android devices.

**Need more help?** If you're experiencing issues with these features, try restarting Claude for Android or **[updating the app to the latest version from the Google Play Store](https://support.claude.com/en/articles/11825394-how-to-update-claude-for-android)**.