# Automated security reviews in Claude Code

Claude Code now includes automated security review features to help you identify and fix vulnerabilities in your code. This guide explains how to use the `/security-review` command and GitHub Actions to improve your code security.

**Note:** While automated security reviews help identify many common vulnerabilities, they should complement, not replace, your existing security practices and manual code reviews.

## Overview

Automated security reviews in Claude Code help developers catch vulnerabilities before they reach production. These features check for common security issues including SQL injection risks, cross-site scripting (XSS) vulnerabilities, authentication flaws, insecure data handling, and dependency vulnerabilities.

You can use security reviews in two ways: through the `/security-review` command for on-demand checks in a Claude Code session, or through GitHub Actions for automatic review of pull requests.

## Availability

These features are available for all Claude Code users, including:

- Users on individual paid plans (Pro, Max, or Ultra).

- Individual users or enterprises with pay-as-you-go API Console accounts.

## Use the /security-review command

The `/security-review` command lets you run security analysis directly from Claude Code before committing code.

### Run a security review

To check your code for vulnerabilities:

1. Open a Claude Code session in your project, in the “Code” tab of Claude Desktop or by running `claude` in your project directory in the terminal.

2. Run `/security-review`.

3. Claude will analyze your codebase and identify potential security concerns.

4. Review the detailed explanations provided for each issue found.

### Implement fixes

After Claude identifies vulnerabilities, you can ask it to implement fixes directly. This keeps security reviews integrated into your development workflow, allowing you to address issues when they're easiest to resolve.

### Customize the command

You can customize the `/security-review` command for your specific needs. See the[security review documentation](https://github.com/anthropics/claude-code-security-review/tree/main?tab=readme-ov-file#security-review-slash-command) for configuration options.

## Set up GitHub Actions for automated PR reviews

After installing and configuring the GitHub action, it will automatically review every pull request for security vulnerabilities when it's opened.

### Installation

To set up automated security reviews for your repository:

1. Navigate to your repository's GitHub Actions settings

2. Follow the[step-by-step installation guide](https://github.com/anthropics/claude-code-security-review) in our documentation

3. Configure the action according to your team's security requirements

### How it works

Once configured, the GitHub action:

- Triggers automatically when new pull requests are opened.

- Reviews code changes for security vulnerabilities.

- Applies customizable filtering rules to reduce false positives.

- Posts inline comments on the PR with identified concerns and recommended fixes.

This creates a consistent security review process across your entire team, ensuring code is checked for vulnerabilities before merging.

### Customization options

You can customize the GitHub action to match your team's security policies, including setting specific rules for your codebase and adjusting sensitivity levels for different vulnerability types.

## What security issues can be detected?

Both the `/security-review` command and GitHub action check for common vulnerability patterns:

- **SQL injection risks**: Identifies potential database query vulnerabilities.

- **Cross-site scripting (XSS)**: Detects client-side script injection vulnerabilities.

- **Authentication and authorization flaws**: Finds issues with access control.

- **Insecure data handling**: Identifies problems with data validation and sanitization.

- **Dependency vulnerabilities**: Checks for known issues in third-party packages.

## Get started

To start using automated security reviews:

- **For the `/security-review` command**: Update Claude Code to the latest version (run), then run `/security-review` in your project directory.

  - Claude Code automatically keeps itself up to date to ensure you have the latest features and security fixes, but you can also run `claude update` to update manually.

- **For the GitHub actions**: Visit our[documentation](https://github.com/anthropics/claude-code-security-review) for installation and configuration instructions.

## Best practices

For optimal results, we recommend running `/security-review` before committing significant changes and configuring the GitHub action for all repositories containing production code. Consider adjusting the filtering rules based on your team's specific security requirements and codebase characteristics.