Skip to main content

Manage usage credits for Team and seat-based Enterprise plans

This article explains how Team and seat-based Enterprise plan Owners and Primary Owners can purchase usage credits, allowing members to continue using Claude, Claude Cowork, and Claude Code after reaching usage limits for their assigned seat.

What are usage credits?

Usage credits allow Team and seat-based Enterprise plan members on Standard and Premium seats to continue working with Claude, Cowork, and Claude Code after reaching their included usage limits. Instead of being blocked upon hitting limits, members can keep working without interruption.

Important: Usage credits don't apply to current usage-based Enterprise plans. On those plans, there's no included usage allowance to run out of—all usage is billed at API rates from the first token. For details on how usage and spend limits work on usage-based plans, see How am I billed for my Enterprise plan?


How usage credits work

After an organization Owner or Primary Owner configures your account for usage credits, you'll start using them as soon as you reach your seat's usage limit. Your subsequent usage will be billed at standard API pricing rates as you continue working.

For Team plans: Owners can pre-purchase usage credits that they can control using spend limits.

For seat-based Enterprise plans: Usage credits are billed at the end of each month based on your actual usage during the billing period.


Enable usage credits

For Team owners

  1. Log in to your Team organization as an Owner or Primary Owner.

  2. Click "Enable" in Usage credits to turn this on for your organization.

  3. You'll be prompted to pay for usage credits.

  4. Next, you'll see the option to enable auto-reload; choose "Reload when balance reaches" and enter the amount to reload.

  5. Set a monthly spend limit to apply organization-wide.

  6. Enable usage credits for specific users or the entire organization.

For seat-based Enterprise owners

  1. Log in to your seat-based Enterprise organization as an Owner or Primary Owner.

  2. Click "Enable" in Usage credits to turn this on for your organization.

  3. You'll be prompted to set monthly spend limits for the organization as a whole, by seat tier, or for individual members.

How can members switch to usage credits once they're enabled?

Once an organization owner has enabled usage credits:

  1. Continue using Claude or Claude Code normally.

  2. When you reach your usage limit and choose to continue working, your usage credit consumption will be tracked and billed according to your plan type.


Organization-wide spend limits

Owners and Primary Owners of Team and seat-based Enterprise plans can set organization-wide spend limits to ensure predictable costs while providing flexibility for critical work.

Note: If you're on an Enterprise plan, you can also set spend limits at the group level. See Manage groups and group spend limits on Enterprise plans.

Spend limits

After navigating to Organization settings > Usage and enabling this feature, Owners can set a monthly spend limit on the entire organization's usage credits. Setting a limit here controls total usage credit spend across your whole organization, regardless of individual or seat limits.

The Usage and spend limits section will show the current limit (if any) or Unlimited. Clicking on "Adjust limit" opens a modal where you can either input an amount and click "Set spend limit," or click "Set to unlimited" to remove the organization-wide monthly spend limit.

Changes to your organization’s overall spend limit go into effect immediately.

Seat spend limits for seat-based Enterprise plans

Owners and Primary Owners on seat-based Enterprise plans only can set spend limits that apply to all users within a specific seat tier.

Select the "By group" tab to see Standard seats and Premium seats groups. Click the "..." icon next to the current limit, then "Edit limit." This opens a modal where you can either select "Set dollar amount" and input an amount, or click "Unlimited" to remove the limit for that seat type. Click "Set limit" to save your changes.


User-level spend limits

Owners and Primary Owners can also set individual monthly spend limits for each member by finding Spend limits by user and clicking the "..." button next to the user, then "Edit limit."

Enter the amount and click "Set limit." Alternatively, selecting "Set to unlimited" will remove that member's monthly spend limit (they will still be subject to any organization or seat-level spend limits).

This allows owners fine control over usage credits, so you can set limits for different members based on their roles or individual needs. Once a user reaches their defined spend limit, this will automatically pause their usage credits until the end of the month. They will need to wait for their usage limits to reset before using Claude again.

Note that the Spend limits by user section has a MTD Spend column, so you can track members' usage patterns and optimize seat assignments.


Usage credit pricing

Usage credits are billed at standard API rates; see our pricing page for details.

Price and plans are subject to change at Anthropic's discretion.


Request usage credits for seat-based Enterprise plans

Members of seat-based Enterprise plans will see a "Request usage credits" link upon hitting their included usage limit.

Click this to send a request to organization Admins to either switch you to a Premium seat (if you're currently assigned to a Standard seat) or enable usage credits for your user account. This will change to Request sent to admin after clicking it, indicating that you submitted a request for a seat tier increase or usage credits to an organization Admin.

Admins and Owners can review these requests in Organization settings > Usage. Clicking into "Review requests" will open a modal where each requester is listed, along with their current seat, and the time they asked for more usage. Click "Increase limit" next to each request you want to approve. Admins and above will also receive a daily email including all your organization's outstanding requests.

Disable usage credit requests

If you want to prevent users from submitting requests for usage credits, an organization owner can follow these steps:

  1. Scroll to the bottom of the page and find Usage credit requests.

  2. Toggle it off.


Frequently asked questions

What happens when I reach my spend limit?

If your account is configured for usage credits and you exceed your set spend limit, you won't be able to use Claude, Cowork, or Claude Code again until the next billing period, or until your limits are adjusted.

Why was I able to exceed my spend limit?

It's possible to slightly exceed your defined spend limit. Our system checks if you're within your limit before you're allowed to make a single request or send a message. Once the request is processed, we calculate your token consumption, which means you may bypass your limit with that request. Once this happens, any subsequent requests will be blocked.

Can usage credits be disabled completely?

Yes, Owners and Primary Owners can choose to disable usage credits entirely, which means that members of the organization will be unable to continue working once they reach their usage limits and will need to wait for them to reset.

Did this answer your question?