Skip to main content

Get started with Claude in Chrome

Claude in Chrome is a browser extension that allows Claude to read, click, and navigate websites alongside you. You can launch Claude in Chrome tasks from the side panel in your Chrome browser, or through Claude Cowork or Claude Code.

Availability

Claude in Chrome is available on paid plans (Pro, Max, Ultra, Team, and Enterprise), in the Chrome side panel, Claude Cowork, and Claude Code. The side panel runs as a Claude Cowork session. On Enterprise plans, this requires an owner to enable Claude in Chrome and Cowork in the cloud; until then, the side panel uses the classic experience.

Important: Claude in Chrome allows Claude to interact directly with websites on your behalf. Claude in Chrome is enhanced with our safety classifiers but is still risky. Please review Use Claude in Chrome safely before use.


Where you can use Claude in Chrome

Claude Code integration

Claude Code and the Chrome extension work together for a build-test-verify workflow:

  • Build with Claude Code in your terminal, then deploy to a URL Claude can reach.

  • Test and verify in the browser with the Chrome extension.

  • Debug issues using console logs—Claude can read errors, network requests, and DOM state directly.

This integration is especially useful for design verification (comparing Figma mocks to built output), live debugging, and automated testing.

Control browser actions from Claude Desktop (Chat, Claude Cowork, and Claude Code)

When you start a chat, task, or session in Claude Cowork that touches a website, Claude can open the browser directly in Chrome and do the work, clicking, typing, and filling out forms the way a person would. You can let Claude handle work in the browser without switching windows.

Note: Claude Cowork also has a browser built into the Claude Desktop app, with nothing to install. It's rolling out gradually this week. If you already use Claude in Chrome, it stays your preferred browser for Cowork; otherwise Cowork uses the built-in browser by default. Choose either one in Settings > Cowork > Preferred browser. Learn more in Use the built-in browser in Claude Cowork.

Follow these steps to connect Claude in Chrome in your desktop app:

  1. Click your initials in the lower left corner, then select “Settings.”

  2. Find Claude in Chrome in the list and click “Configure.”

  3. Toggle the connector on, then download and install the extension if you haven’t already.

Completing these steps will add Claude in Chrome to the “Connectors” drop-down on your chats with Claude. This is disabled by default, so you’ll need to enable it manually for each conversation.

Chat with Claude in the browser side panel

Open the Claude side panel to work with Claude right next to the page you're on. Claude sees what's on the page and can act on it, reading, clicking, typing, navigating, and filling forms, so you can get help without leaving your browser window.

On Max, Ultra, and Team plans, on Pro plans as the rollout reaches you, and on Enterprise plans where your admin has enabled it, the side panel runs as a Claude Cowork session, which means:

  • Your conversations are saved. Every side panel session appears in your history like any other Cowork session.

  • Sessions move with you. Start a session in the side panel and pick it up on the web, in Claude Desktop, or on Claude Mobile. Sessions live with your Claude account rather than with the machine you started on.

  • Your skills, plugins, and connectors work here. They behave the same way they do in Cowork on desktop. Save a skill in the side panel and run it from any surface.

The side panel is a good fit for in-the-moment browsing tasks:

  • Summarize or compare what's open across your tabs.

  • Pull details off a page into a note, doc, or form.

  • Walk through a task on a site step by step while you watch.

The side panel starts in "Automatically approve" mode: Claude works continuously, reviews each action for safety, and pauses to ask you when something needs your approval. If you switch to a different mode, the side panel keeps your choice for future sessions. Learn more in the Claude in Chrome permissions guide.

Note: On Enterprise plans, the Cowork side panel requires your admin to enable Cowork in the cloud and Claude in Chrome for your organization. If you see the classic side panel, contact your admin. Learn more in Claude in Chrome admin controls.

To open the side panel, click the Claude icon in your Chrome toolbar. It stays visible while you browse. If you haven't installed the extension yet, see Install Claude in Chrome below.

Note: The side panel reads the tab you're on with no extra setup. Tasks that need your local files, your computer, or Claude driving Chrome from another surface still need the Claude Desktop app open and connected, even though your session runs in the cloud.

To switch back to the classic side panel:

If you'd rather use the previous side panel, you can switch back at any time:

  1. Open the side panel in Chrome.

  2. Click the three dots in the upper right corner.

  3. Select "Switch back to classic."

Note: Recorded workflows are available in the classic side panel only.

Model selection

Claude in Chrome is available on all public models.


Install Claude in Chrome

  1. Open a Google Chrome browser window.

    1. Note: Claude in Chrome is not supported on other Chromium-based web browsers or mobile devices.

  2. Visit the Chrome Web Store to find Claude in Chrome.

  3. Click "Add to Chrome" to install the extension.

  4. Sign in with your Claude account credentials when prompted.

  5. Pin the extension by clicking the puzzle piece icon, then the thumbtack next to "Claude."

  6. Grant the necessary permissions to enable Claude to interact with your browser.

The Claude icon will appear in your Chrome toolbar. Click it to open Claude in a side panel that stays visible while you browse.


Permissions required to install Claude in Chrome

You will need to grant Claude in Chrome the following permissions to install and use the extension:

Permission

Why Claude needs this

sidePanel

This lets Claude appear as a panel on the side of your browser, so you can chat with Claude while browsing any website.

storage

This lets Claude save your preferences so they're still there when you close and reopen your browser.

scripting

This lets Claude read text on webpages so it can help you with tasks.

debugger

This is what allows Claude to actually control your browser – clicking buttons, typing text, and taking screenshots – when you ask it to complete tasks for you.

tabGroups

This lets Claude organize tabs it opens into a separate group with a different color, so you can easily tell which tabs Claude is using versus your personal browsing.

tabs

This lets Claude open, close, and switch between browser tabs when completing tasks for you.

alarms

This lets Claude run scheduled tasks at specific times you choose – like checking something on a website at a set time every day.

notifications

This lets Claude send you a notification on your computer when it finishes a task or needs you to take action.

system.display

This lets Claude know the size of your screen so it can accurately click in the right places when automating tasks.

webNavigation

This lets Claude intervene if it detects that you are on a high-risk website.

declarativeNetRequestWithHostAccess

This lets the extension identify itself to Anthropic's servers, helping us understand how the browser extension is being used and troubleshoot any issues.

offscreen

This lets Claude play notification sounds in the background when your attention is needed.

nativeMessaging

This will let the extension seamlessly integrate with other Anthropic products on your computer like Claude Desktop or Claude Code once we enable that capability.

downloads

This lets Claude download files from websites and open them when you ask it to save or work with files as part of an automated workflow.

unlimitedStorage

This lets Claude store more data locally (like complex instructions for a detailed workflow) beyond the normal limits that Chrome sets for extensions.

Refer to the Google Chrome Permissions documentation for more information.

Core capabilities

Record a workflow (classic side panel)

In the classic side panel, you can teach Claude a workflow by recording the steps yourself, and Claude learns to repeat them. This is useful for repetitive browser tasks that follow the same pattern each time. Recording isn't available when the side panel runs as a Cowork session. To record a workflow in the classic side panel:

  1. Click the record icon in the extension panel.

  2. Perform the steps you want Claude to learn.

  3. Stop recording when finished.

  4. Save the workflow as a shortcut for future use.

Console logs

Claude can now read browser console output, including errors, network requests, and DOM state. This helps developers identify and debug issues without leaving the browser.

Scheduled tasks

Set recurring browser tasks to run automatically on your schedule. Set it once and Claude handles it from there—daily, weekly, monthly, or annually. You can schedule your Claude in Chrome shortcuts to run automatically by clicking the clock icon in the upper right corner of the extension panel.

Multi-tab functionality

Claude can manage multiple browser tabs simultaneously. Drag tabs into Claude's designated tab group to enable Claude to view and interact with all grouped tabs at once—eliminating the need to manually switch between tabs to compile information.

Enhanced site navigation

Claude has built-in knowledge of how to navigate popular platforms including Slack, Google Calendar, Gmail, Google Docs, and GitHub. Simple commands like "schedule a meeting" or "update the doc" work without detailed step-by-step instructions. We're continuously expanding Claude's site-specific capabilities.

Sign in with 1Password

When a task requires signing in, Claude can request the login from 1Password instead of stopping at the login page. You approve each request with biometrics, and 1Password fills the credential directly so Claude never sees your password or one-time code. 1Password for Claude is in beta on macOS. Learn more in Get started with 1Password for Claude.

Background workflows

Claude handles complex, multi-step workflows and keeps working even when you switch tabs (as long as Chrome is open). Enable notifications to receive alerts when Claude requires permission or completes a task, allowing you to focus on other work while Claude processes tasks in the background.

Visual context sharing

Share visual information directly with Claude by uploading images or capturing screenshots of specific screen regions. Point Claude to the exact button, field, or detail—much faster than describing complex layouts in words.

Image uploads

Give Claude an image and tell it where to upload, whether it's an expense report, form attachment, or picture upload.

Shortcuts

Save your best-working prompts as shortcuts and reuse these proven workflows instantly:

  1. After crafting a prompt that works well, save it as a shortcut.

  2. Access your saved shortcuts by typing "/" in the chat.

  3. Select your shortcut to instantly apply the same instructions.

  4. Edit or delete shortcuts through the extension settings.

You can also schedule shortcuts to automate recurring tasks.

Contextual suggestions

Get prompt suggestions and helpful tips based on the website you're visiting, so you always have a starting point with Claude.


For Team and Enterprise users

If you're using Claude in Chrome on a Team or Enterprise plan, your admin may have configured settings that affect your experience:

  • Extension availability: Your admin controls whether the extension is enabled for your organization.

  • Site access: Your admin can restrict which websites Claude is allowed to access using allowlists and blocklists.

If you're unable to install or use the extension, contact your organization's admin. For admin documentation, see Claude in Chrome admin controls.

Did this answer your question?