Skip to main content

Get started with Claude in Chrome

Claude in Chrome is a browser extension that allows Claude to read, click, and navigate websites alongside you. You can launch Claude in Chrome tasks from the side panel in your Chrome browser, or through Claude Cowork or Claude Code.

Availability

Claude in Chrome is available on paid plans (Pro, Max, Ultra, Team, and Enterprise), in the Chrome side panel, Claude Cowork, and Claude Code. The side panel runs as a Claude Cowork session. On Enterprise plans, this requires an owner to enable Claude in Chrome and Cowork in the cloud; until then, the side panel uses the classic experience.

Important: Claude in Chrome allows Claude to interact directly with websites on your behalf. Claude in Chrome is enhanced with our safety classifiers but is still risky. Please review Use Claude in Chrome safely before use.


Where you can use Claude in Chrome

Claude Code integration

Claude Code and the Chrome extension work together for a build-test-verify workflow:

  • Build with Claude Code in your terminal, then deploy to a URL Claude can reach.

  • Test and verify in the browser with the Chrome extension.

  • Debug issues using console logs—Claude can read errors, network requests, and DOM state directly.

This integration is especially useful for design verification (comparing Figma mocks to built output), live debugging, and automated testing.

Control browser actions from Claude Desktop (Chat, Claude Cowork, and Claude Code)

When you start a chat, task, or session in Claude Cowork that touches a website, Claude can open the browser directly in Chrome and do the work, clicking, typing, and filling out forms the way a person would. You can let Claude handle work in the browser without switching windows.

Note: Claude Cowork also has a browser built into the Claude Desktop app, with nothing to install. It's rolling out gradually this week. If you already use Claude in Chrome, it stays your preferred browser for Cowork; otherwise Cowork uses the built-in browser by default. Choose either one in Settings > Cowork > Preferred browser. Learn more in Use the built-in browser in Claude Cowork.

Follow these steps to connect Claude in Chrome in your desktop app:

  1. Click your initials in the lower left corner, then select “Settings.”

  2. Find Claude in Chrome in the list and click “Configure.”

  3. Toggle the connector on, then download and install the extension if you haven’t already.

Completing these steps will add Claude in Chrome to the “Connectors” drop-down on your chats with Claude. This is disabled by default, so you’ll need to enable it manually for each conversation.

Chat with Claude in the browser side panel

Open the Claude side panel to work with Claude right next to the page you're on. Claude sees what's on the page and can act on it, reading, clicking, typing, navigating, and filling forms, so you can get help without leaving your browser window.

On Max, Ultra, and Team plans, on Pro plans as the rollout reaches you, and on Enterprise plans where your admin has enabled it, the side panel runs as a Claude Cowork session, which means:

  • Your conversations are saved. Every side panel session appears in your history like any other Cowork session.

  • Sessions move with you. Start a session in the side panel and pick it up on the web, in Claude Desktop, or on Claude Mobile. Sessions live with your Claude account rather than with the machine you started on.

  • Your skills, plugins, and connectors work here. They behave the same way they do in Cowork on desktop. Save a skill in the side panel and run it from any surface.

The side panel is a good fit for in-the-moment browsing tasks:

  • Summarize or compare what's open across your tabs.

  • Pull details off a page into a note, doc, or form.

  • Walk through a task on a site step by step while you watch.

The side panel starts in "Automatically approve" mode: Claude works continuously, reviews each action for safety, and pauses to ask you when something needs your approval. If you switch to a different mode, the side panel keeps your choice for future sessions. Learn more in the Claude in Chrome permissions guide.

Note: On Enterprise plans, the Cowork side panel requires your admin to enable Cowork in the cloud and Claude in Chrome for your organization. If you see the classic side panel, contact your admin. Learn more in Claude in Chrome admin controls.

To open the side panel, click the Claude icon in your Chrome toolbar. It stays visible while you browse. If you haven't installed the extension yet, see Install Claude in Chrome below.

Note: The side panel reads the tab you're on with no extra setup. Tasks that need your local files, your computer, or Claude driving Chrome from another surface still need the Claude Desktop app open and connected, even though your session runs in the cloud.

Note: Recorded workflows are available in the classic side panel only.

Model selection

Claude in Chrome is available on all public models.


Install Claude in Chrome

  1. Open a Google Chrome browser window.

    1. Note: Claude in Chrome is not supported on other Chromium-based web browsers or mobile devices.

  2. Visit the Chrome Web Store to find Claude in Chrome.

  3. Click "Add to Chrome" to install the extension.

  4. Sign in with your Claude account credentials when prompted.

  5. Pin the extension by clicking the puzzle piece icon, then the thumbtack next to "Claude."

  6. Grant the necessary permissions to enable Claude to interact with your browser.

The Claude icon will appear in your Chrome toolbar. Click it to open Claude in a side panel that stays visible while you browse.


Permissions required to install Claude in Chrome

You will need to grant Claude in Chrome the following permissions to install and use the extension:

Permission

Why Claude needs this

sidePanel

This lets Claude appear as a panel on the side of your browser, so you can chat with Claude while browsing any website.

storage

This lets Claude save your preferences so they're still there when you close and reopen your browser.

scripting

This lets Claude read text on webpages so it can help you with tasks.

debugger

This is what allows Claude to actually control your browser – clicking buttons, typing text, and taking screenshots – when you ask it to complete tasks for you.

tabGroups

This lets Claude organize tabs it opens into a separate group with a different color, so you can easily tell which tabs Claude is using versus your personal browsing.

tabs

This lets Claude open, close, and switch between browser tabs when completing tasks for you.

alarms

This lets Claude run scheduled tasks at specific times you choose – like checking something on a website at a set time every day.

notifications

This lets Claude send you a notification on your computer when it finishes a task or needs you to take action.

system.display

This lets Claude know the size of your screen so it can accurately click in the right places when automating tasks.

webNavigation

This lets Claude intervene if it detects that you are on a high-risk website.

declarativeNetRequestWithHostAccess

This lets the extension identify itself to Anthropic's servers, helping us understand how the browser extension is being used and troubleshoot any issues.

offscreen

This lets Claude play notification sounds in the background when your attention is needed.

nativeMessaging

This will let the extension seamlessly integrate with other Anthropic products on your computer like Claude Desktop or Claude Code once we enable that capability.

downloads

This lets Claude download files from websites and open them when you ask it to save or work with files as part of an automated workflow.

unlimitedStorage

This lets Claude store more data locally (like complex instructions for a detailed workflow) beyond the normal limits that Chrome sets for extensions.

Refer to the Google Chrome Permissions documentation for more information.

Core capabilities

Record a workflow (classic side panel)

Recording a workflow is only available in the classic side panel, which some Enterprise organizations still have. If your side panel runs as a Cowork session, you can't switch back to the classic one. On Pro, Max, Ultra, and Team plans, you can record a skill in Claude for Mac instead.
​
In the classic side panel, you can teach Claude a workflow by recording the steps yourself, and Claude learns to repeat them. This is useful for repetitive browser tasks that follow the same pattern each time. To record a workflow:

  1. Click the record icon in the extension panel.

  2. Perform the steps you want Claude to learn.

  3. Stop recording when finished.

  4. Save the workflow as a shortcut for future use.

Console logs

Claude can now read browser console output, including errors, network requests, and DOM state. This helps developers identify and debug issues without leaving the browser.

Scheduled tasks

To run a task on a schedule, use scheduled tasks in Claude. If the task needs Chrome, set it up in Claude Desktop and turn on Require this computer. It runs while your computer is awake and Claude Desktop is open.

On Team and Enterprise plans, shortcuts you already scheduled in the extension keep running, and the classic side panel can still schedule new ones.

Multi-tab functionality

Claude can manage multiple browser tabs simultaneously. Drag tabs into Claude's designated tab group to enable Claude to view and interact with all grouped tabs at once—eliminating the need to manually switch between tabs to compile information.

Enhanced site navigation

Claude has built-in knowledge of how to navigate popular platforms including Slack, Google Calendar, Gmail, Google Docs, and GitHub. Simple commands like "schedule a meeting" or "update the doc" work without detailed step-by-step instructions. We're continuously expanding Claude's site-specific capabilities.

Sign in with 1Password

When a task requires signing in, Claude can request the login from 1Password instead of stopping at the login page. You approve each request with biometrics, and 1Password fills the credential directly so Claude never sees your password or one-time code. 1Password for Claude is in beta on macOS. Learn more in Get started with 1Password for Claude.

Sign in with the secure form

When a task requires signing in, Claude can show you a secure sign-in form in Claude Desktop, on the computer where Chrome is open. Check that the form names the site you expect, then enter your password or one-time code. The browser fills it in for you. Support for PINs and API keys is rolling out gradually. Claude can also look for a one-time code in your connected apps, such as email, and ask you to approve it.

The form and codes work in chats and Cowork tasks when Claude Desktop is open on macOS or Windows. They aren't available for some organizations, including those that have enabled HIPAA. Learn more about what Claude can see in Use Claude in Chrome safely.

The form isn't available on every site. If it doesn't appear, sign in on the site yourself, and don't type your password into the chat.

Background workflows

Claude handles complex, multi-step workflows and keeps working even when you switch tabs (as long as Chrome is open). Enable notifications to receive alerts when Claude requires permission or completes a task, allowing you to focus on other work while Claude processes tasks in the background.

Visual context sharing

Share visual information directly with Claude by uploading images or capturing screenshots of specific screen regions. Point Claude to the exact button, field, or detail—much faster than describing complex layouts in words.

Image uploads

Give Claude an image and tell it where to upload, whether it's an expense report, form attachment, or picture upload.

Skills and shortcuts

To reuse instructions, save them as a skill and type "/" in the side panel to run it.

Shortcuts are the older way to do this. They work only in the classic side panel, on Team and Enterprise plans:

  1. After crafting a prompt that works well, save it as a shortcut.

  2. Access your saved shortcuts by typing "/" in the chat.

  3. Select your shortcut to instantly apply the same instructions.

  4. Edit or delete shortcuts through the extension settings.

On Pro and Max plans, shortcuts no longer run. If you saved some, you can still see and copy them in the extension's settings.

Contextual suggestions

Get prompt suggestions and helpful tips based on the website you're visiting, so you always have a starting point with Claude.


For Team and Enterprise users

If you're using Claude in Chrome on a Team or Enterprise plan, your admin may have configured settings that affect your experience:

  • Extension availability: Your admin controls whether the extension is enabled for your organization.

  • Site access: Your admin can restrict which websites Claude is allowed to access using allowlists and blocklists.

If you're unable to install or use the extension, contact your organization's admin. For admin documentation, see Claude in Chrome admin controls.

Did this answer your question?