Skip to main content

What happens to a user's data when they are removed from a Team or Enterprise organization?

This article explains what happens to projects, chats, and skills when a member is removed from your Team or Enterprise plan organization.

Delete individual accounts within an organization

If you are a non-Owner member of a Team or Enterprise plan, you will need to contact an organization Owner to have your account removed.

Removing a user from your organization doesn’t delete their account or data. If you’re an Owner or Primary Owner, you can ask Support to permanently delete a removed user’s account and data:

  1. If you need a copy of the user’s data, run an organization data export from the Primary Owner’s account first. The export still includes a removed user’s data. It lists the user’s artifacts as links, not copies. You may not be able to open private ones, and the links stop working once the account is deleted. Data exports don't include the new version of projects (beta) yet.

  2. If your organization provisions users through SCIM, remove the user in your identity provider (IdP). Otherwise, they may be provisioned again.

  3. Contact Support from your own email address. Include the user’s email address, and confirm in writing that their account and data should be deleted.

Important: Deletion is permanent and can’t be undone.

Delete organization-level accounts

For help with deleting your organization’s Team or Enterprise plan, please reach out to our Support team. Note that organization level account deletion requests must be made by your account's Primary Owner.

Will a user’s projects still be accessible after removing them?

Once a user is removed from your Team or Enterprise organization, whether remaining members can access their projects or not depends on the project's visibility settings.

Private projects

If the project’s visibility was set to private, other members of the organization will not be able to access it once the team member has been removed from the account. If a team member knows they're working on something in a private project they want to pass on, they will need to adjust the project’s permissions so either everyone in the organization can edit it, or invite specific users and grant them "Can edit" permissions.

In the new version of projects (beta), projects stay with the removed user's account, and other members can't open them. If the account is re-added, its projects come back.

Shared projects

If a deleted team member shared their project with the entire organization, it will appear under the "Team" tab where remaining members can view or edit the project, depending on their permissions. If the deleted team member shared the project with specific users only, it will appear under the "Shared with me" tab for those specific users after the member is removed from the organization.

Will a user’s chats still be accessible after removing them?

When a user is removed from your Team or Enterprise organization, remaining members will no longer be able to access their chats. This applies to chat snapshots that are shared with the organization. After the user who created the chat is removed, remaining members will see this message when they try to access any shared chat URLs: "Conversation not found. The requested conversation either doesn't exist or you don't have permission to access it."

Note that the removed user’s data will still be included in any data exports run by your organization’s Primary Owner. For Enterprise organizations specifically, the removed user’s data will still be subject to any configured custom data retention settings. Custom data retention doesn’t cover memory of members who have left your organization.

Data exports don't include the new version of projects (beta) yet.

Will a user's skills still be accessible after removing them?

Removing a user from your Team or Enterprise organization doesn't delete the skills they uploaded to their own account. Skills the user uploaded and never shared stay on their account and remain recoverable. If the user is later added back to the organization with the same email address, those skills will reappear under Customize > Skills, where they can download them.

What happens if a member is re-added to an organization?

If a team member is removed and later added back to the same organization using the same email address, previous chats, projects, and skills will be restored. The Primary Owner can also always export the member's project data and chats (note that customer data retention settings may impact this, and data exports don’t include the new version of projects (beta) yet).

To learn more about Anthropic’s data retention periods see here.

Did this answer your question?