Skip to main content

Change your Team plan from monthly to annual billing

Updated over a month ago

Owners and Primary Owners of Team plans with monthly subscriptions can switch from the monthly plan to an annual plan by following these steps:

  1. You’ll see a banner confirming your current monthly plan in your Billing settings; click the “Switch to Annual” button.

  2. Or from /upgrade, click the “Switch to Annual plan” button:

  3. The confirmation screen will display the total cost for your upgrade from monthly to annual billing:

  4. Click “Confirm subscription.”

  5. Your new annual Team plan will start immediately and you will be credited for any unused time on your previous monthly plan.

Did this answer your question?