Skip to main content

Creating a new account after deletion

If you receive the following message, "The email you used is either associated with an existing account or an account that was active within the last 30 days," this is due to having a deleted account with multiple attempts to create new accounts with the same email address.

If your previous account was disabled for Usage Policy violations, you won't be able to create new accounts with the email address associated with the disabled account, regardless of waiting period.

Did this answer your question?