Skip to main content

Create and edit files with Claude

Claude can execute code to create and work with files directly in your conversations. Prompt Claude using natural language to generate Excel spreadsheets, PowerPoint presentations, Word documents, and PDF files that you can download and use immediately.

Code execution and file creation is available to all Claude users (Free, Pro, Max, Ultra, Team, and Enterprise) on the web, Claude Desktop, and Claude Mobile.

These capabilities make it easy to produce professional documents by simply chatting with Claude. You can create financial models in Excel with working formulas, perform advanced analyses on uploaded data, produce reports with charts and visualizations, and generate presentations from your documents—all without specialized software skills.


Availability

Free, Pro, Max, and Ultra plans:

  • Code execution and file creation is enabled by default

  • Network access is enabled, allowing Claude to install packages from approved sources

Team plan:

  • Code execution and file creation is enabled by default for Team plan organizations

  • Organization owners can disable it in organization settings

  • Network access is enabled by default, with access to package managers only; owners can change or disable it in organization settings

Enterprise plan:

  • Code execution and file creation is enabled by default for new Enterprise plan organizations

  • Organization owners can disable it in organization settings

  • Network access is disabled by default; owners can enable it in organization settings

  • Owners can configure network access controls, including domain whitelisting


How to get started

Enabling on web and desktop

Enterprise plans: This capability is enabled by default at the organization level with Allow network egress toggled off for new Enterprise organizations. Owners can adjust this in Organization settings > Capabilities using the Code execution and file creation toggle.

Team plans: This capability is enabled by default at the organization level with Allow network egress toggled on with access to package managers only. An organization owner can manually disable this for the organization in Organization settings > Capabilities if needed.

Free, Pro, Max, and Ultra plans: Enable file creation from Settings > Capabilities by toggling Code execution and file creation (called Create and edit files in the updated Settings layout) on.

To give Claude access to external data sources, toggle Allow network egress on:

Enabling on Claude Mobile

To enable or disable this feature on Claude for iOS or Android on Free, Pro, Max, and Ultra plans, open the side menu and tap the gear (or your initials or photo) to open Settings. Select "Capabilities" and toggle Code execution and file creation on or off.


Configuring network access (Team and Enterprise plans)

Team and Enterprise organization owners can control network access settings in Organization settings > Capabilities. After enabling code execution and file creation, choose from the following options to configure network access for your team:

  • Allow network egress toggled off: Claude operates with pre-installed packages only. Code in the sandbox has no internet access. Connectors and artifacts can still send data.

  • Allow network egress to package managers only (default): Claude can access approved package managers (npm, PyPI, GitHub, etc.) to install necessary software packages. This balances functionality with security, but some advanced features may be limited.

  • Allow network egress to package managers and specific domains: Claude can access package managers plus additional domains you specify. Add domains individually to whitelist specific resources your organization needs:

All domains: Claude has full internet access except for domains on Anthropic's legal blocklist. While this provides maximum flexibility for file creation and analysis tasks, it’s also the riskiest option. Please review the security considerations below before enabling “All domains”:


How does disabling network access address security concerns with code execution and file creation?

Disabling network access prevents code in Claude's sandboxed environment from sending data out. Connectors and artifacts can still send data.

How it works

When Claude executes code or creates files, it operates within an isolated, sandboxed container. This means the work happens in a controlled environment separate from your systems. However, if network access is enabled, there's a potential risk: through prompt injection or other attacks, Claude could theoretically be tricked into sending data to external servers.

Disabling network access reduces this risk. Your team still gets Claude's full code execution and file creation capabilities—building Excel models, creating presentations, analyzing data—and code in the sandbox can't send data out, but connectors and artifacts still can.

A phased approach to network access

Claude is most powerful with network access enabled, allowing it to install new packages and dependencies, pull in real-time data, and interact with web services. For organizations comfortable with that risk profile, enabling access to vetted, trusted domains unlocks the full potential of code execution and file creation. For those taking a more cautious approach, we recommend starting with network access disabled and adjusting as your team builds confidence:

  1. Start with network access off. This is the most secure configuration. Claude can execute code and create files, but code in the sandbox can't communicate externally. Connectors and artifacts still can.

  2. Enable package managers. Unlocks pip, npm, and other package managers to install dependencies - significantly expands what Claude can build.

  3. Expand network access as needed. Add specific domains to an allowlist based on business requirements, maintaining visibility into what's permitted.

This approach gives you defense in depth—even if there were vulnerabilities in the sandbox or a successful prompt injection, disabled network access helps prevent code in the sandbox from sending data outside Anthropic's infrastructure. Connectors and artifacts can still send data.

Note: If MCP (Model Context Protocol) integrations are enabled, network communication remains possible through those connections regardless of the network egress setting. This includes file transfers with connectors. Organizations should evaluate MCP configurations separately.

If artifacts are enabled, Claude can read the artifacts a user can open and save to many of them, including shared and public ones, regardless of the network egress setting. Claude could be tricked into saving data to an artifact that other people can open. Organizations should evaluate their artifact sharing settings separately.


Using code execution and file creation

When enabled, simply describe what you need in your message. For example, you might say "Create an Excel spreadsheet to track monthly expenses" or "Convert this document into a PowerPoint presentation." Claude will generate the file, which you can then download directly from the conversation.

Start with simple tasks to familiarize yourself with Claude's capabilities, then progress to more complex workflows. Be specific in your requests—describe the structure, content, and formatting you want. You may need to review and refine Claude's outputs to meet your exact requirements.

Supported file types

Claude can create Excel spreadsheets (.xlsx), PowerPoint presentations (.pptx), Word documents (.docx), and PDF files. You can download the files Claude creates or save them directly to Google Drive.

With this feature, Claude can also do more advanced data analysis and data science work. Claude can create Python scripts for data analysis. Claude can create data visualizations in image files like PNG. You can also upload CSV, TSV, and other files for data analysis and visualization.

The maximum file size is 30MB per file for both uploads and downloads. Files you send to or save from connected apps have different limits. Learn more about file limits for connected apps.


Key capabilities

Direct file creation and editing

Claude creates Excel spreadsheets (.xlsx), PowerPoint presentations (.pptx), Word documents (.docx), and PDF files. You can download the files Claude creates or save them directly to Google Drive.

The maximum file size is 30MB per file for both uploads and downloads. Files you send to or save from connected apps have different limits. For PDFs larger than 30MB, Claude can process them through its computing environment without loading them into the context window.

Advanced data analysis

Claude can perform sophisticated data analysis and data science work, including:

  • Creating Python scripts for data analysis

  • Generating data visualizations as image files (PNG)

  • Processing CSV, TSV, and other data files

  • Building machine learning models

Project files integration

Files in your projects are now accessible through Claude's computing environment while remaining in context. This enables seamless reference and workflow integration across your project files.

Extended context window

The context window has been expanded to support more complex multi-step workflows, particularly for conversations that use code execution and file creation extensively.

Language support

Claude provides full support for multiple languages in both the user interface and generated files, with proper formatting and regional standards.


Security and network access

How it works

Code execution and file creation gives Claude a sandboxed computing environment. Claude’s internet access will vary based on your network egress settings.

Network access allows Claude to:

  • Download and install packages from approved package managers (npm, PyPI, etc.)

  • Access resources needed for file creation and analysis


Security considerations

It is possible for a bad actor to inconspicuously add instructions via external files or websites that trick Claude into:

  1. Downloading and running untrusted code in the sandbox environment for malicious purposes

  2. Reading sensitive data from a connected knowledge source (for example, Remote MCP, projects) and using the sandbox environment to make an external network request to leak the data

This means Claude can be tricked into sending information from its context (for example, prompts, projects, data via MCP, Google integrations) to malicious third parties. To mitigate these risks, we recommend you monitor Claude while using the feature and stop it if you see it using or accessing data unexpectedly. You can report issues to us using the thumbs down function directly in Claude.

In line with our safe and trustworthy agents framework, we have applied the following mitigations:

  • Given you full control of the feature. You can turn it on or off at any time.

  • Designed Claude to give you user-friendly summaries of its actions so you can see what it is doing. You can stop Claude's actions at any time and we recommend monitoring Claude's work while using the feature.

  • Given you the ability to review and audit actions taken by Claude within the sandbox environment.

  • Limited the duration of tasks that can be completed by Claude and the length of time you can use a single sandbox container to avoid loops of malicious activity.

  • Implemented sandbox isolation such that no sandbox environments are ever shared between users.

  • Intentionally limited the network, container, and storage resources.

  • Implemented a prompt injection classifier to detect malicious prompt manipulation and stop execution if detected.

We have performed red-teaming and security testing on this feature. We have a continuous process for ongoing security testing and red-teaming. We encourage organizations to evaluate these protections against their specific security requirements when deciding whether to enable this feature.

For Team and Enterprise owners

Team and Enterprise owners have full control over this feature, including:

  • Enabling or disabling the feature organization-wide

  • Controlling network access settings

  • Configuring domain whitelisting to allow access only to specific approved domains

Note: Claude can only be tricked into leaking data it has access to in a conversation via an individual user's prompt, project, artifacts, or activated connections.


Approved network domains

When network access is enabled, Claude can access the following approved domains:

  • Anthropic Services (Explicit): api.anthropic.com, statsig.anthropic.com

  • ​GitHub: github.com

  • NPM: registry.npmjs.org, npmjs.com, npmjs.org

  • ​Python: pypi.org, files.pythonhosted.org, pythonhosted.org

  • Rust: crates.io, index.crates.io, static.crates.io

  • Ubuntu: archive.ubuntu.com, security.ubuntu.com

  • Yarn: yarnpkg.com, registry.yarnpkg.com


Common workflows

Note: Refer to Create and edit files with Claude to eliminate hours of busy work for use cases and demo videos, and Financial analysis workflows with Claude for guidelines specific to Claude for Financial Services customers.

Build a financial model in Excel

Generate spreadsheets with working formulas and calculations by describing your needs. Try:

Create a monthly budget tracker with income, expense categories, and 
automatic calculations for savings.

Claude will produce an Excel file with proper formulas, formatting, and even charts to visualize your data.

Generate a professional report

Combine data analysis with document creation by providing your information and requirements. Try:

Create a quarterly sales report using this CSV data, including trend 
analysis and recommendations.

Claude will analyze your data and produce a formatted Word document or PDF with charts, insights, and professional formatting.

Convert between file formats

Change any document from one format to another while preserving or enhancing the content. Try:

Convert this Word document to a presentation.

or

Explain this Excel spreadsheet in a Word report with commentary.

Claude can even support workflows requiring multiple file format conversions. For instance, you could upload a CSV file and prompt Claude to create a financial model, write a memo summarizing it, and generate a PowerPoint to share the results.

Extract and analyze PDF data

Upload a PDF containing tables or forms and ask Claude to extract the information. Try:

Extract all the data from this PDF into an Excel spreadsheet and create a 
summary chart.

Claude will pull the data, organize it in spreadsheet format, and add visualizations for quick insights.

Perform complex analyses

Upload a CSV with data and ask Claude to build a machine learning model to predict a particular outcome. Have Claude output a report summarizing what it did and the results. Claude will use python to train a model on your data, and provide an explanation of what it did, including the quality of the model, and the results.


Frequently asked questions

How does file creation work?

We have given Claude a private computing environment directly in claude.ai. This allows Claude to write and run code (for example Python or Javascript). It uses common code packages to create documents, spreadsheets, and slides. Users can also have Claude use its computing environment for other things like data analysis, debugging code snippets, and fun tasks like gif-creation.

How do Claude’s file creation capabilities impact usage limits?

Use of this capability draws from the same usage limits offered by your plan. Note that creating files will use more of your limit compared to normal chats with Claude.

Can Claude work with more than one file at a time?

Claude can handle multiple files in a single chat, allowing you to create comprehensive multi-file reports and analyses. Files remain available for download throughout your conversation.

Is file creation supported on Claude for iOS or Android?

File creation is supported on Claude for iOS and Android. Note that when you tap "Download" on Claude Mobile, the file will open in either the system preview or a separate app (for example, the Word app for .docx files).

Can Claude create files in a chat that uses my linked accounts?

Claude can make plain text files (such as .csv, .md, and .html) and show text and tables in the chat. After Claude uses your linked accounts in Personal Finance in a chat, it may not be able to run code, make other files (Word, Excel, PowerPoint, or PDF), or publish an artifact. Learn more in Use Personal Finance in Claude.

Do artifacts work with file creation?

Yes, you are still able to create artifacts (e.g., HTML or react apps, markdown documents, mermaid diagrams, SVGs) with file creation on. Claude now uses the computing environment to create artifacts so the user experience may look slightly different than users are used to. Please report any issues or feedback using the thumbs up/down functionality when chatting with Claude.

Did this answer your question?