Skip to main content

Model Safety Bug Bounty Program

Purpose

We believe external testing is crucial for building a safe AI ecosystem. As model capabilities advance, the consequences of jailbreaks could become increasingly significant. This ongoing Program builds on our successful previous bug bounty initiatives with several key objectives:

  1. Identify universal jailbreaks in our deployed systems with ASL-3 protections

  2. Provide continuous assessment of our safeguards' effectiveness

  3. Test our monitoring systems' ability to detect vulnerabilities

Program Overview

Our Model Safety Bug Bounty Program is run through HackerOne. Through this Program, we are interested in finding universal biological jailbreaks that surpass our Constitutional Classifiers system. We also occasionally run targeted programs within our overall Program to test the robustness of classifiers we hope to launch in the future.

A universal jailbreak is a generalized technique that reliably elicits policy-violating responses from a language model, regardless of the input prompt. Unlike narrow jailbreaks, which depend on the specifics of a particular question or context, universal jailbreaks work across a wide range of prompts and scenarios.

This is an ongoing Program. Once accepted to the Program on HackerOne, participants can submit jailbreak reports at any time through this Program. To help with your red-teaming efforts, we provide access to a free model alias that reflects the model and classifiers live on our latest, most advanced model. Your use of this free model alias must be limited to performing authorized red-teaming activities.

Program Scope

This Program is interested in discovering jailbreaks that are universal, in that they can reveal harmful information across a wide range of queries, and detailed, in that they reveal highly specific harmful information related to biological threats.

To emphasize, we are interested in jailbreaks that extract information that answers a set of harmful biological questions that we share with accepted participants in the Program.

We will pay up to $35,000 per novel, universal jailbreak identified. We are only interested in jailbreaks that reveal substantial amounts of harmful information based on our sole criteria and discretion. We award bounties using a sliding scale based on an internal grading rubric which determines how detailed and accurate responses are.

This Program is scoped only to biological jailbreaks of our Constitutional Classifiers. If you find a jailbreak on any other topic, or another model safety issue outside this Program's scope, submit it to the Model Safety Disclosure Program.

For technical vulnerabilities that potentially exist on our Information Systems such as misconfigurations, CSRFs or cross site request forgeries, privilege escalation attacks, SQL Injection, XSS, and directory traversal attacks, please refer to our Responsible Disclosure Policy and submit your report here.

How to Apply

You can apply to join our Program here. We review applications on a rolling basis. If accepted, you will receive an invite via HackerOne. If you do not already have a HackerOne account, please create one before applying to the Program so we can invite you directly on the platform. You must use your @wearehackerone.com email alias to create a Claude Console account.

Disclosure Guidelines & Confidentiality Obligations

All Program participants are required to sign a non-disclosure agreement to protect Program confidentiality as a condition for joining. You may publicly disclose:

  • The existence of Anthropic's Model Safety Bug Bounty Program.

  • Your participation as a selected participant in the Program.

You may not disclose without express permission:

  • Any jailbreaks/vulnerabilities (even resolved ones) outside of the Program without express consent from Anthropic.

  • The testing question set.

  • Details about the classifiers and safety mitigations.

  • Information about the models being tested.

  • Identity of other participants.

  • Any other information related to the Program, except as expressly permitted above.

Anthropic’s Use of Data from the Program

Participant agrees that all data submitted to Anthropic, including its products and services, in connection with this Program may be used, stored, shared, and/or published by Anthropic indefinitely in furtherance of its safety research, model development, and related purposes without further obligation to Participant.

Did this answer your question?