Skip to main content

Import and export your memory from Claude

Memory imports are available for Free, Pro, Max, Ultra, Team, and Enterprise plans on the web and Claude Desktop. They aren't currently available for Enterprise organizations that use the legacy memory experience.

You can transfer your memory between Claude and other AI providers. This lets you import memories from other AI providers into Claude, or export your Claude memory for backup or migration.

Important: We've introduced an improved experience for memory from chats. The new experience is available on all plans (Free, Pro, Max, Ultra, Team, and Enterprise). A small number of users on these plans still use the legacy experience.

  • If you see Settings > Memory, or a Generate memory from chats setting in Settings > Your Claude in the updated Settings layout, you're using the new memory experience, and the main sections that follow apply to you.

  • If you see Memory in Settings > Capabilities, or a Generate memory from chat history setting in the updated Settings layout, you're using the legacy memory experience and can skip to Information for legacy memory users.

Import memory into Claude

You can bring your memory over from other AI providers using Claude's built-in import flow.

Step 1: Export your memory from your current AI service

We recommend using the following prompt. It’s written specifically to help you get all of your context in one chat.

I'm moving to another service and need to export my data. List every memory you have stored about me, as well as any context you've learned about me from past conversations. Output everything in a single code block so I can easily copy it. Format each entry as: [date saved, if available] - memory content. Make sure to cover all of the following — preserve my words verbatim where possible: Instructions I've given you about how to respond (tone, format, style, 'always do X', 'never do Y'). Personal details: name, location, job, family, interests. Projects, goals, and recurring topics. Tools, languages, and frameworks I use. Preferences and corrections I've made to your behavior. Any other stored context not covered above. Do not summarize, group, or omit any entries. After the code block, confirm whether that is the complete set or if any remain.

You can customize this prompt to exclude any sensitive information before importing into Claude. If your current service supports generating files, you can also ask it to export your memory as a Markdown file so you can save a copy for your records.

Step 2: Open the import flow in Claude

To start the import:

  • Go to Settings > Your Claude (or Settings > Memory in the older Settings layout) and select "Import."

The import flow will display the prompt shown above, along with a text box where you can paste the results.

Step 3: Paste your exported memory and import

Paste the exported text from your previous AI provider into the text box and click the "Add to memory" button to submit it. Claude will extract key information and store it as individual memory entries. You can review the entries in the memory panel.

Once the import is complete, you'll see your updated memory shortly after. Click the "See what Claude learned about you" button to start a new conversation using this prompt: "I updated my memory. What did you learn about me?"

Claude's memory is designed to focus on work-related topics to enhance its effectiveness as a collaborator. As a result, Claude may not retain imported personal details unrelated to work. If you want to add specific information into Claude's memory, go to Settings > Your Claude and select "Open" next to Claude's memory (or go to Settings > Memory in the older Settings layout), and add that information using the "Tell Claude what to change" box, or by asking Claude in chat.

Important: Memory imports are experimental and still in active development, and at this stage, Claude may not always successfully incorporate imported memories.

Export memory from Claude

To view your saved memory, go to Settings > Your Claude and select "Open" next to Claude's memory (or go to Settings > Memory in the older Settings layout). This doesn't include Claude Duet's working notes. To remove those, delete your Claude Duet data.

Alternatively, you can access memory directly in a chat with Claude by asking it, "Write out your memories of me verbatim, exactly as they appear in your memory." You can save this exported memory as a backup or bring it to another AI service by copying and pasting it into a local file on your computer.

To download your memory as a .zip of Markdown files, go to Settings > Your Claude on the web or Claude Desktop and select "Export" next to Export memory. This option doesn't appear if memory is off or data export is blocked. On Team and Enterprise plans, users see it only if Allow members to export their own data is on for their organization, and owners don't see it.


Information for legacy memory users

Important: We've introduced an improved experience for memory from chats. If you see Settings > Memory, or a Generate memory from chats setting in Settings > Your Claude in the updated Settings layout, you're using the new memory experience and the sections above apply to you. The sections below only apply to people who have the legacy memory experience and see Memory in Settings > Capabilities, or a Generate memory from chat history setting in the updated Settings layout.

Import memory into Claude

Memory imports aren't currently available for Enterprise plans on the legacy memory experience.

You can bring your memory over from other AI providers using Claude's built-in import flow.

Step 1: Export your memory from your current AI service

We recommend using the following prompt. It’s written specifically to help you get all of your context in one chat.

I'm moving to another service and need to export my data. List every memory you have stored about me, as well as any context you've learned about me from past conversations. Output everything in a single code block so I can easily copy it. Format each entry as: [date saved, if available] - memory content. Make sure to cover all of the following — preserve my words verbatim where possible: Instructions I've given you about how to respond (tone, format, style, 'always do X', 'never do Y'). Personal details: name, location, job, family, interests. Projects, goals, and recurring topics. Tools, languages, and frameworks I use. Preferences and corrections I've made to your behavior. Any other stored context not covered above. Do not summarize, group, or omit any entries. After the code block, confirm whether that is the complete set or if any remain.

You can customize this prompt to exclude any sensitive information before importing into Claude. If your current service supports generating files, you can also ask it to export your memory as a Markdown file so you can save a copy for your records.

Step 2: Open the import flow in Claude

There are two ways to start the import:

  • Go to Settings > Your Claude (or Settings > Capabilities in the older Settings layout), find the Memory section, and select "Import."

  • From the home screen, click “Get started” on the "Import memory to Claude" card.

The import flow will display the prompt shown above, along with a text box where you can paste the results.

Step 3: Paste your exported memory and import

Paste the exported text from your previous AI provider into the text box and click the “Add to memory” button to submit it. Claude will extract key information and store it as individual memory edits. You can review these edits by clicking “Manage edits.”

Once the import is complete, you'll see your updated memory within 24 hours. Click the “See what Claude learned about you” button to start a new conversation using this prompt: "I updated my memory. What did you learn about me?"

Claude's memory is designed to focus on work-related topics to enhance its effectiveness as a collaborator. As a result, Claude may not retain imported personal details unrelated to work. If you want to add specific information into Claude's memory, go to Settings > Your Claude and select "Open" or "Manage" next to Claude's memory (or, in the older Settings layout, go to Settings > Capabilities and click "View and manage memory"), and add that information as an edit.

Important: Memory imports are experimental and still in active development, and at this stage, Claude may not always successfully incorporate imported memories.

Export memory from Claude

To view your saved memory, go to Settings > Your Claude and select "Open" or "Manage" next to Claude's memory (or, in the older Settings layout, go to Settings > Capabilities and click "View and manage memory"). This doesn't include Claude Duet's working notes. To remove those, delete your Claude Duet data.

Alternatively, you can access memory directly in a chat with Claude by asking it, "Write out your memories of me verbatim, exactly as they appear in your memory." You can save this exported memory as a backup or bring it to another AI service by copying and pasting it into a local file on your computer.

Did this answer your question?