# Import and export your memory from Claude

Memory imports are available for Free, Pro, Max, Ultra, Team, and Enterprise plans on the web and Claude Desktop.

You can transfer your memory between Claude and other AI providers. This lets you import memories from other AI providers into Claude, or export your Claude memory for backup or migration.

**Important:** We've introduced an improved experience for memory from chats. The new experience is available on all plans (Free, Pro, Max, Ultra, Team, and Enterprise). A small number of Team and Enterprise organizations still use the legacy experience.

- If you see **Settings > Memory**, or a **Memory from chats** setting in **Settings > Your Claude** in the updated Settings layout, you're using the new memory experience, and the main sections that follow apply to you.

- If you see **Memory** in **Settings > Capabilities**, or a **Generate memory from chat history** setting in the updated Settings layout, you're using the legacy memory experience and can skip to **Information for legacy memory users**.

## Import memory into Claude

You can bring your memory over from other AI providers using Claude's built-in import flow.

## Step 1: Export your memory from your current AI service

We recommend using the following prompt. It’s written specifically to help you get all of your context in one chat.

*I'm moving to another service and need to export my data. List every memory you have stored about me, as well as any context you've learned about me from past conversations. Output everything in a single code block so I can easily copy it. Format each entry as: [date saved, if available] - memory content. Make sure to cover all of the following — preserve my words verbatim where possible: Instructions I've given you about how to respond (tone, format, style, 'always do X', 'never do Y'). Personal details: name, location, job, family, interests. Projects, goals, and recurring topics. Tools, languages, and frameworks I use. Preferences and corrections I've made to your behavior. Any other stored context not covered above. Do not summarize, group, or omit any entries. After the code block, confirm whether that is the complete set or if any remain.*

You can customize this prompt to exclude any sensitive information before importing into Claude. If your current service supports generating files, you can also ask it to export your memory as a Markdown file so you can save a copy for your records.

## Step 2: Open the import flow in Claude

To start the import:

- Go to **Settings > Your Claude** (or **Settings > Memory** in the older Settings layout) and select "Start import."

The import flow will display the prompt shown above, along with a text box where you can paste the results.

## Step 3: Paste your exported memory and import

Paste the exported text from your previous AI provider into the text box and click the "Add to memory" button to submit it. Claude will extract key information and store it as individual memory entries. You can review the entries in the memory panel.

Once the import is complete, you'll see your updated memory shortly after. Click the "See what Claude learned about you" button to start a new conversation using this prompt: "I updated my memory. What did you learn about me?"

Claude's memory is designed to focus on work-related topics to enhance its effectiveness as a collaborator. As a result, Claude may not retain imported personal details unrelated to work. If you want to add specific information into Claude's memory, go to **Settings > Your Claude** and select "Manage" next to **Your memory** (or go to **Settings > Memory** in the older Settings layout), and add that information using the "Tell Claude what to change or remove" box, or by asking Claude in chat.

**Important:** Memory imports are **experimental and still in active development,** and at this stage,  Claude may not always successfully incorporate imported memories.

## Export memory from Claude

To view your memory exactly how Claude sees it, go to **Settings > Your Claude** and select "Manage" next to Your memory (or go to Settings > Memory in the older Settings layout). Alternatively, you can access memory directly in a chat with Claude by asking it, "Write out your memories of me verbatim, exactly as they appear in your memory." You can save this exported memory as a backup or bring it to another AI service by copying and pasting it into a local file on your computer.

---

## Information for legacy memory users

**Important:** We've introduced an improved experience for memory from chats. If you see **Settings > Memory**, or a **Memory from chats** setting in **Settings > Your Claude** in the updated Settings layout, you're using the new memory experience and the sections above apply to you. The sections below only apply to people who have the legacy memory experience and see **Memory** in **Settings > Capabilities**, or a **Generate memory from chat history** setting in the updated Settings layout.

### Import memory into Claude

You can bring your memory over from other AI providers using Claude's built-in import flow.

**Step 1: Export your memory from your current AI service**

We recommend using the following prompt. It’s written specifically to help you get all of your context in one chat.

*I'm moving to another service and need to export my data. List every memory you have stored about me, as well as any context you've learned about me from past conversations. Output everything in a single code block so I can easily copy it. Format each entry as: [date saved, if available] - memory content. Make sure to cover all of the following — preserve my words verbatim where possible: Instructions I've given you about how to respond (tone, format, style, 'always do X', 'never do Y'). Personal details: name, location, job, family, interests. Projects, goals, and recurring topics. Tools, languages, and frameworks I use. Preferences and corrections I've made to your behavior. Any other stored context not covered above. Do not summarize, group, or omit any entries. After the code block, confirm whether that is the complete set or if any remain.*

You can customize this prompt to exclude any sensitive information before importing into Claude. If your current service supports generating files, you can also ask it to export your memory as a Markdown file so you can save a copy for your records.

**Step 2: Open the import flow in Claude**

There are two ways to start the import:

- Go to **Settings > Your Claude** (or **Settings > Capabilities** in the older Settings layout), find the **Memory** section, and select "Start import."

- From the home screen, click “Get started” on the "Import memory to Claude" card.

The import flow will display the prompt shown above, along with a text box where you can paste the results.

**Step 3: Paste your exported memory and import**

Paste the exported text from your previous AI provider into the text box and click the “Add to memory” button to submit it. Claude will extract key information and store it as individual memory edits. You can review these edits by clicking “Manage edits.”

Once the import is complete, you'll see your updated memory within 24 hours. Click the “See what Claude learned about you” button to start a new conversation using this prompt: "I updated my memory. What did you learn about me?"

Claude's memory is designed to focus on work-related topics to enhance its effectiveness as a collaborator. As a result, Claude may not retain imported personal details unrelated to work. If you want to add specific information into Claude's memory, go to **Settings > Your Claude** and select "Manage" next to **Your memory** (or, in the older Settings layout, go to **Settings > Capabilities** and click "View and manage memory"), and add that information as an edit.

**Important:** Memory imports are **experimental and still in active development,** and at this stage,  Claude may not always successfully incorporate imported memories.

### Export memory from Claude

To view your memory exactly how Claude sees it, go to **Settings > Your Claude** and select "Manage" next to **Your memory** (or, in the older Settings layout, go to **Settings > Capabilities** and click "View and manage memory"). Alternatively, you can access memory directly in a chat with Claude by asking it, "Write out your memories of me verbatim, exactly as they appear in your memory." You can save this exported memory as a backup or bring it to another AI service by copying and pasting it into a local file on your computer.