Memory imports are available for Free, Pro, Max, Ultra, Team, and Enterprise plans on the web and Claude Desktop. They aren't currently available for Enterprise organizations that use the legacy memory experience.
You can transfer your memory between Claude and other AI providers. This lets you import memories from other AI providers into Claude, or export your Claude memory for backup or migration.
Important: We've introduced an improved experience for memory from chats. The new experience is available on all plans (Free, Pro, Max, Ultra, Team, and Enterprise). A small number of users on these plans still use the legacy experience.
If you see Settings > Memory, or a Generate memory from chats setting in Settings > Your Claude in the updated Settings layout, you're using the new memory experience, and the main sections that follow apply to you.
If you see Memory in Settings > Capabilities, or a Generate memory from chat history setting in the updated Settings layout, you're using the legacy memory experience and can skip to Information for legacy memory users.
Import memory into Claude
You can bring your memory over from other AI providers using Claude's built-in import flow.
Step 1: Export your memory from your current AI service
We recommend using the following prompt. It’s written specifically to help you get all of your context in one chat.
I'm moving to another service and need to export my data. List every memory you have stored about me, as well as any context you've learned about me from past conversations. Output everything in a single code block so I can easily copy it. Format each entry as: [date saved, if available] - memory content. Make sure to cover all of the following — preserve my words verbatim where possible: Instructions I've given you about how to respond (tone, format, style, 'always do X', 'never do Y'). Personal details: name, location, job, family, interests. Projects, goals, and recurring topics. Tools, languages, and frameworks I use. Preferences and corrections I've made to your behavior. Any other stored context not covered above. Do not summarize, group, or omit any entries. After the code block, confirm whether that is the complete set or if any remain.
You can customize this prompt to exclude any sensitive information before importing into Claude. If your current service supports generating files, you can also ask it to export your memory as a Markdown file so you can save a copy for your records.
Step 2: Open the import flow in Claude
To start the import:
Go to Settings > Your Claude (or Settings > Memory in the older Settings layout) and select "Import."
The import flow will display the prompt shown above, along with a text box where you can paste the results.
Step 3: Paste your exported memory and import
Paste the exported text from your previous AI provider into the text box and click the "Add to memory" button to submit it. Claude will extract key information and store it as individual memory entries. You can review the entries in the memory panel.
Once the import is complete, you'll see your updated memory shortly after. Click the "See what Claude learned about you" button to start a new conversation using this prompt: "I updated my memory. What did you learn about me?"
Claude's memory is designed to focus on work-related topics to enhance its effectiveness as a collaborator. As a result, Claude may not retain imported personal details unrelated to work. If you want to add specific information into Claude's memory, go to Settings > Your Claude and select "Open" next to Claude's memory (or go to Settings > Memory in the older Settings layout), and add that information using the "Tell Claude what to change" box, or by asking Claude in chat.
Important: Memory imports are experimental and still in active development, and at this stage, Claude may not always successfully incorporate imported memories.
Export memory from Claude
To view your saved memory, go to Settings > Your Claude and select "Open" next to Claude's memory (or go to Settings > Memory in the older Settings layout). This doesn't include Claude Duet's working notes. To remove those, delete your Claude Duet data.
Alternatively, you can access memory directly in a chat with Claude by asking it, "Write out your memories of me verbatim, exactly as they appear in your memory." You can save this exported memory as a backup or bring it to another AI service by copying and pasting it into a local file on your computer.
To download your memory as a .zip of Markdown files, go to Settings > Your Claude on the web or Claude Desktop and select "Export" next to Export memory. This option doesn't appear if memory is off or data export is blocked. On Team and Enterprise plans, users see it only if Allow members to export their own data is on for their organization, and owners don't see it.
Information for legacy memory users
Important: We've introduced an improved experience for memory from chats. If you see Settings > Memory, or a Generate memory from chats setting in Settings > Your Claude in the updated Settings layout, you're using the new memory experience and the sections above apply to you. The sections below only apply to people who have the legacy memory experience and see Memory in Settings > Capabilities, or a Generate memory from chat history setting in the updated Settings layout.
Import memory into Claude
Memory imports aren't currently available for Enterprise plans on the legacy memory experience.
You can bring your memory over from other AI providers using Claude's built-in import flow.
Step 1: Export your memory from your current AI service
We recommend using the following prompt. It’s written specifically to help you get all of your context in one chat.
I'm moving to another service and need to export my data. List every memory you have stored about me, as well as any context you've learned about me from past conversations. Output everything in a single code block so I can easily copy it. Format each entry as: [date saved, if available] - memory content. Make sure to cover all of the following — preserve my words verbatim where possible: Instructions I've given you about how to respond (tone, format, style, 'always do X', 'never do Y'). Personal details: name, location, job, family, interests. Projects, goals, and recurring topics. Tools, languages, and frameworks I use. Preferences and corrections I've made to your behavior. Any other stored context not covered above. Do not summarize, group, or omit any entries. After the code block, confirm whether that is the complete set or if any remain.
You can customize this prompt to exclude any sensitive information before importing into Claude. If your current service supports generating files, you can also ask it to export your memory as a Markdown file so you can save a copy for your records.
Step 2: Open the import flow in Claude
There are two ways to start the import:
Go to Settings > Your Claude (or Settings > Capabilities in the older Settings layout), find the Memory section, and select "Import."
From the home screen, click “Get started” on the "Import memory to Claude" card.
The import flow will display the prompt shown above, along with a text box where you can paste the results.
Step 3: Paste your exported memory and import
Paste the exported text from your previous AI provider into the text box and click the “Add to memory” button to submit it. Claude will extract key information and store it as individual memory edits. You can review these edits by clicking “Manage edits.”
Once the import is complete, you'll see your updated memory within 24 hours. Click the “See what Claude learned about you” button to start a new conversation using this prompt: "I updated my memory. What did you learn about me?"
Claude's memory is designed to focus on work-related topics to enhance its effectiveness as a collaborator. As a result, Claude may not retain imported personal details unrelated to work. If you want to add specific information into Claude's memory, go to Settings > Your Claude and select "Open" or "Manage" next to Claude's memory (or, in the older Settings layout, go to Settings > Capabilities and click "View and manage memory"), and add that information as an edit.
Important: Memory imports are experimental and still in active development, and at this stage, Claude may not always successfully incorporate imported memories.
Export memory from Claude
To view your saved memory, go to Settings > Your Claude and select "Open" or "Manage" next to Claude's memory (or, in the older Settings layout, go to Settings > Capabilities and click "View and manage memory"). This doesn't include Claude Duet's working notes. To remove those, delete your Claude Duet data.
Alternatively, you can access memory directly in a chat with Claude by asking it, "Write out your memories of me verbatim, exactly as they appear in your memory." You can save this exported memory as a backup or bring it to another AI service by copying and pasting it into a local file on your computer.
