# Claude Code usage analytics

This feature allows Console users and owners of Team and Enterprise plans to monitor how their organization uses Claude Code, tracking productivity metrics and adoption patterns across teams.

Claude Code usage analytics are available to:

- **Team plans:** Owners and Primary Owners

- **Enterprise plans:** Owners, Primary Owners, and Admins (requires a Chat + Claude Code seat for usage-based plans or Premium seat for seat-based plans)

- **API Console:** Admin, Billing, and Developer roles

## Access Claude Code analytics

### Team and Enterprise plans

1. Log in to your Owner or Primary Owner account.

2. Click your initials or name in the lower left corner.

3. Navigate to **[Analytics > Claude Code](https://claude.ai/analytics/claude-code)**.

4. Select the “Usage” or “Value”  tab.

### API Console users

1. Log in to your **[Claude Console account](https://platform.claude.com)**.

2. Go to the **Claude Code** page (platform.claude.com/claude-code).

---

## Usage tab

The **Usage** tab displays the following metrics for your organization. Data on this tab refreshes daily.

### Organization-level metrics

- **Lines of code accepted**: Total lines of code your team has accepted from Claude Code suggestions.

- **Suggestion accept rate**: Percentage of Claude Code suggestions that your team accepts.

- **Activity trends**: Daily view of active users and sessions over time.

- **Lines accepted over time**: Daily breakdown of accepted code lines.

- **Top commands**: The Claude Code commands used most often across your organization.

![](https://downloads.intercomcdn.com/i/o/lupk8zyo/1717579277/46c512f4b3ed05c359cecd78ed5c/e0ce2c19-39e2-411f-9a1f-cb1d46439a42?expires=1795530600&amp;signature=3066d6d35c8a0c4e7a79cb6f628cf8953c29888b41de0cf042365c638db82706&amp;req=dScmEcx5lINYXvMW1HO4zfiEPqNVjHnICX9h5MbdDjMU51ONLLHPagRcdw9I%0AW0fjBSecoDOfiO0OFhc%3D%0A)

### User-level metrics

**Individual usage**: View each team member's email address and their total lines of code accepted for the current month. You can search for specific users or click the “Export” button to generate a CSV of members’ email addresses and total lines of code.

---

## Value tab

The **Value** tab summarizes usage and cost data to help you understand what Claude Code is returning to your organization at a glance.

- **Estimated productivity lift**

- **Cost per commit**

- **Estimated annual value**

Every formula used on this tab is shown inline. Click any input to adjust it to match your organization's assumptions, and the estimates recalculate.

---

## Contribution metrics (beta)

Contribution metrics are a new feature in public beta that helps Team and Enterprise organizations measure how Claude Code affects engineering velocity. By connecting to your organization's GitHub account, these metrics track code shipping activity with and without Claude Code, so you can see where it's making a difference.

Contribution metrics require GitHub Cloud. They aren't available to Console users or to organizations with zero data retention (ZDR) enabled for Claude Code.

For a more in-depth look at contribution metrics, see **[our Claude Code docs](https://code.claude.com/docs/en/analytics#enable-contribution-metrics)**.

### Set up contribution metrics

Contribution metrics require a few steps beyond the base analytics setup:

1. Install the **[Claude GitHub App](https://github.com/apps/claude)** on your organization's GitHub account.

2. Log in with an Owner or Primary Owner account.

3. Navigate to **[Organization settings > Claude Code](https://claude.ai/admin-settings/claude-code)**.

4. Enable the Claude Code analytics feature if you haven't already.

5. Toggle on **GitHub analytics**.

6. Select the GitHub organization(s) you want included in the comparison.

After setup, metrics begin populating automatically. Allow up to 24 hours for data to appear. The dashboard currently processes data once daily.

If you see "GitHub app required. Install the GitHub app to view analytics," the GitHub App hasn't been installed yet. If the app is authenticated but no data appears, confirm the GitHub App is installed and that your team has started using Claude Code.

### Available contribution metrics

Once enabled, the following metrics appear in your Claude Code analytics dashboard:

1. **Pull requests merged**: Total PRs merged with and without Claude Code assistance, at both the organization and user level.

2. **Lines of code committed**: Total lines committed with and without Claude Code assistance, at both the organization and user level.

3. **Pull requests opened per user**: Individual PR activity across your team.

Data is collected by correlating Claude Code session activity with GitHub commits and pull requests.

---

## Data reset and availability

Usage metrics display data for the current calendar month and reset at the beginning of each month. Historical data visualization shows daily granularity for tracking trends over time.

## Use analytics to optimize Claude Code adoption

Review your organization's code acceptance rate to understand if teams are finding Claude Code's suggestions valuable. If rates are lower than expected, consider providing additional training on effective prompting techniques.

Monitor individual usage patterns to identify power users who can share best practices with the broader team, or to spot team members who might benefit from additional support.

Track activity trends to understand when your team uses Claude Code most effectively and ensure adequate seat allocation during peak periods.

---

## Frequently asked questions

### I'm using an individual paid plan; how can I access usage analytics for Claude Code?

Claude Code usage analytics are not available to individual Pro, Max, or Ultra plans at this time.

### I'm looking for a specific user but they're missing from the reports.

If you notice that a specific user isn't showing up in your analytics, you should have them update Claude Code to the most recent version. The first Claude Code version to support this feature is **version 2.0.28**, so users should run `claude update` to manually update Claude Code if needed.

### Where can I find more information?

See **[Analytics](https://code.claude.com/docs/en/analytics)** in our Claude Code docs for more information.