Skip to main content

Use incognito chats

Note: If you have the new Claude experience, Claude can't create files or run code in incognito chats.

What are incognito chats?

Incognito chats are temporary conversations that aren't saved to your chat history or to Claude’s memory.

Incognito chats are available to all Claude users (Free, Pro, Max, Ultra, Team, and Enterprise plans).

These differ from regular chats in several ways:

  • Incognito chats are not used for training. See our Privacy Center for more information:

  • While incognito chats aren't saved to your chat history, they are retained for either 30 days (default), or longer in accordance with your organization's custom data retention setting (available for Enterprise plans).

  • Claude won’t pull information from incognito chats when searching previous conversations.

  • If you are using Claude’s memory:

    • Starting an incognito chat won’t use Claude’s existing memory.

    • Incognito chats will not be included in future memory entries.

  • Your monthly recap is designed to leave out incognito chats. If you have the monthly recap, we still record the time you have Claude open, in incognito chats too.


How to start an incognito chat

When starting a new chat with Claude outside of a project, you'll see a ghost icon in the upper right corner of your screen:

  1. Click the ghost icon to enable incognito mode.

  2. The interface will indicate you're in an incognito chat with a black border and “Incognito chat” label in the upper left corner.

  3. Begin your conversation with Claude.

  4. When you’re finished chatting, click the “x” in the upper right corner to close the incognito chat.


Important information for Team and Enterprise plans

If you're using incognito chats on a Team or Enterprise plan:

  • Incognito chats are included in organizational data exports available to account Owners.

  • While incognito chats aren’t saved to your chat history, they are retained for 30 days for safety, or longer in accordance with your organization's data retention policy.

  • Incognito chats are included in the Compliance API (available for Enterprise plans).


Frequently asked questions

What's the difference between an incognito chat and a chat with memory turned off?

An incognito chat isn't saved to your chat history or to memory. If you want Claude to skip memory for one conversation but still keep the chat, turn off "Memory" in the "+" menu before you send your first message instead. Claude won't use or add to memory in that chat, and the chat stays in your chat history and Claude can still find it when searching past chats from your other conversations.

Can Claude access my profile information (custom styles, personal preferences, etc.) in incognito chats?

Yes, Claude can access this information within an incognito chat.

Can I convert an incognito chat to a regular chat?

No, once you start an incognito chat, it cannot be converted to a regular chat or saved to your history.

Can I use incognito mode in projects?

Incognito mode is currently only available for chats outside of projects, so you won't see the ghost icon when starting a chat within a project. Instead, you can turn memory off for a single chat in a project by turning off "Memory" in the "+" menu before you send your first message.

What happens if I accidentally close an incognito chat?

Once closed, incognito chats cannot be reopened. Make sure to save any important information before ending your session.

Did this answer your question?