Skip to main content

Use Claude in Xcode

Claude in Xcode is available for individuals with Pro and Max plans, and users with premium seats on Team and Enterprise plans.

Claude Sonnet 4 is now available in Xcode 26, bringing AI-powered coding assistance directly to Apple's integrated development environment (IDE).

What you can do with Claude in Xcode

Claude Sonnet 4 powers several coding intelligence features in Xcode:

Coding assistant

Ask questions about your code in natural language. Claude understands your project's context and remembers your conversation as you work. You can attach files and get help with debugging issues, improving code structure, and developing new features.

Coding tools

  • Generate documentation for your code

  • Get explanations of highlighted sections

  • Create SwiftUI previews and playgrounds

  • Make inline code changes directly in your editor

  • Automatically fix warnings and errors

Getting started with Claude in Xcode

To start using Claude in Xcode:

  1. Download Xcode 26 from the Mac App Store.

  2. Open Xcode preferences and navigate to the Intelligence settings.

  3. Log in with your Claude account.

Usage limits

Your Claude usage limits are shared across all platforms, so your chats with Claude and coding work in Xcode will draw from the same limits with a five-hour reset period, and will count towards your weekly usage limits. You will see the following message upon reaching either of your limits: “You've reached your rate limit, please try again later.”

Did this answer your question?