Skip to main content

Manage API key environment variables in Claude Code

When using Claude Code, it's important to understand how authentication methods are prioritized to avoid unexpected API charges and ensure you're using your intended account.

How authentication works

  • Claude Code prioritizes environment variable API keys over authenticated subscriptions.

  • This is intentional behavior designed to give you flexibility in choosing your authentication method.

  • When an API key is set as an environment variable, you'll be charged via API pay-as-you-go rates using the API account associated with that key.

  • This happens even if you're logged into Claude Code with a claude.ai subscription or a different Console account.

Best practices

To use Claude Code with your Claude subscription: Keep the ANTHROPIC_API_KEY environment variable unset.

  • This prevents unexpected API charges and ensures you're using your subscription's included usage.

  • If you need to use a specific API key occasionally, set it temporarily only when needed.

  • Run /status in Claude Code periodically to verify your current authentication method.

Authentication conflict warnings

Claude Code will notify you when there's a conflict between your authenticated subscription and an environment variable API key:

  1. During initial setup, if an API key is detected in your environment variables, Claude Code will ask you to confirm which authentication method you want to use.

  2. After successful login, you'll see a notification if both credentials are active, alerting you to the potential for unexpected API charges.

Check your current configuration

To verify if an API key is set as an environment variable, run /status in Claude Code. This will show you which authentication method is currently active.

To check your environment variable directly, run one of these commands in a terminal (outside of Claude Code):

macOS/Linux:

echo $ANTHROPIC_API_KEY

Windows CMD:

echo %ANTHROPIC_API_KEY%

Windows PowerShell:

echo $env:ANTHROPIC_API_KEY

Set an API key temporarily

If you need to use an API key for the current terminal session only:

macOS/Linux:

export ANTHROPIC_API_KEY='your-api-key-here'

Windows CMD:

set ANTHROPIC_API_KEY=your-api-key-here

Windows PowerShell:

$env:ANTHROPIC_API_KEY="your-api-key-here"

Set an API key environment variable permanently

macOS/Linux:

For zsh (default on macOS):
bash
# Add to shell config file
echo 'export ANTHROPIC_API_KEY="your-api-key-here"' >> ~/.zshrc

# Apply changes
source ~/.zshrc
For bash:
bash
# Add to shell config file
echo 'export ANTHROPIC_API_KEY="your-api-key-here"' >> ~/.bash_profile

# Apply changes
source ~/.bash_profile

Windows:

  1. Open System Properties → Advanced → Environment Variables

  2. Under "User variables", click "New"

  3. Variable name: ANTHROPIC_API_KEY

  4. Variable value: your-api-key-here

  5. Click OK and restart your terminal

Remove an API key environment variable

macOS/Linux (temporary):

unset ANTHROPIC_API_KEY

macOS (permanent):

# Remove from config file
sed -i '' '/ANTHROPIC_API_KEY/d' ~/.zshrc
source ~/.zshrc

Linux (permanent)

sed -i '/ANTHROPIC_API_KEY/d' ~/.zshrc

Windows CMD:

set ANTHROPIC_API_KEY=

Windows PowerShell:

Remove-Item Env:ANTHROPIC_API_KEY

Windows (permanent): Delete the variable from System Environment Variables settings.

Common issues to avoid

  • Setting environment variables in shell configuration files and forgetting about them.

  • Not restarting your terminal after changing environment variables.

  • Assuming you're using your subscription when an API key is configured in your environment.

If you have any questions, please contact our Support team.

Did this answer your question?