Skip to main content

Report a Concern: Australian DIS Standard compliance

Users in Australia can report concerns about Anthropic's compliance with the Digital Industry Standard (DIS Standard) here.

Information about the role and functions of the eSafety Commissioner

The e-Safety Commissioner is the Australian Government’s independent online safety regulator. The eSafety Commissioner’s role is to help safeguard Australians at risk of online harms and to promote safer, more positive online experiences.The eSafety Commissioner’s functions include the following:

  • raising public awareness about online safety issues, how to prevent risks, how to deal with harms, and the best pathways to support.

  • empowering individuals and communities through training and education.

  • producing free, evidence based, easy-to-use information and advice for general and diverse audiences.

  • protecting Australians by using its legal powers, across most online services and platforms, via its complaints reporting schemes.

  • investigating complaints and helping to stop, remove and limit the impact of online risks.

For further information, please visit the eSafety Commissioner’s website here.

How to report content to us

We are committed to our users’ safety across our products. We provide users with a reporting tool that is accessible within Claude by clicking on the ‘thumbs down’ button on Claude’s response. This will begin the reporting process. We also provide additional reporting options here. You can also make a complaint to us about harmful material or other aspects of the online safety standards here.

How to refer a matter to the eSafety Commissioner

If you wish to refer a matter to the eSafety Commissioner, please follow the instructions provided here.

Did this answer your question?