Skip to main content

Request a refund for a paid Claude plan

Important: Except as expressly provided in our Consumer Terms of Service, where required by law, or in cases of fraud, all payments are non-refundable.

To request a refund for a payment defined as refundable in our Terms of Service, follow these instructions:

  1. Log in to your account and click on your initials or name in the lower left corner.

  2. Select "Help" from the menu, and then select "Get help."

  3. Open the messenger on the right side of the window.

  4. Click the "Send us a message" button.

  5. Click "Accept," then "Claude Refund Request" from the available options.

  6. Select your refund reason from the available options.

  7. Follow the prompts to check your refund eligibility.

  8. If eligible, continue in the support messenger to cancel and refund your plan.

Note: If you’ve claimed monthly API credits on a Max, Ultra, or Team plan, new credits stop when your plan is refunded. Credits you already have stay usable until they expire and can’t be refunded.


Refunds for customers in the European Economic Area (EEA) and the United Kingdom (UK)

In the European Economic Area and the United Kingdom, you may receive a refund within 14 days of purchase. You may find this option available in your Settings. Your refunds will be prorated according to your use.


Refunds for usage credits

Usage credit purchases are non-refundable, including when you cancel your subscription or delete your account. Credits you bought directly from us are refunded when you upgrade to a Team plan in place, when you move your personal account to an organization (for example, with Bring what you can) or close it with Start fresh, or when it closes at a domain claim deadline. Credits you've already used are never refunded.

The exceptions are where local law gives you a refund right for unused credits, and cases of fraud.

If you're eligible, follow the refund request steps at the top of this article. Learn more about managing usage credits for paid Claude plans.

What should I do if I can't access the account I'm requesting a refund for?

If you're unable to log in to the account associated with your payment (for example, if you can't access the email account you used to sign up), you'll need to contact our Support team using another email and 'cc' the email address tied to the account you can't access. Write back to cancel your paid plan and request a refund so our team can assist.
​

I paid for my plan on Claude for iOS—what's the process for requesting a refund?

If you paid for your plan on Claude for iOS, this means your subscription was purchased through the Apple App Store. Apple processed this payment, so only Apple can review and issue a refund—our Support team can't access or refund App Store charges.

To request a refund from Apple:

  1. Sign in at reportaproblem.apple.com with the Apple Account you used to purchase your subscription.

  2. Tap or click "I'd like to," then choose "Request a refund."

  3. Choose the reason for your refund request, then click "Next."

  4. Select your Claude subscription, then click "Submit."

Apple will review your request and notify you of their decision. You can check the status of your request any time by returning to reportaproblem.apple.com. Refunds for App Store purchases are granted at Apple's discretion.

Note: Requesting a refund doesn't cancel your subscription. To avoid future charges, you'll also need to cancel. For instructions, see Cancel your Pro, Max, or Ultra subscription.

I paid for my plan on Claude for Android—what's the process for requesting a refund?

If you have an active subscription purchased on Claude for Android, our Support team will need to check your eligibility before assisting with a refund. When contacting us, provide any relevant details upfront so our team can help with your request.

If you're requesting a refund for an inactive subscription, you'll need to contact our Support team with the email address associated with your Google Play account or your GPA order number (found on your Google Play receipt, formatted GPA.xxxx-xxxx-xxxx-xxxxx) to further review the charge and refund eligibility.

I upgraded from Pro, Max, or Ultra to Team—when do I get my refund?

When you upgrade to a Team plan from a Pro, Max, or Ultra plan in place, if you bought it directly from us, your individual subscription is cancelled automatically and you receive a prorated refund for the unused portion of your billing period. You don't need to request it manually. The refund is issued about 24 hours after your Team payment goes through, and depending on your bank, it can take several more business days to appear on your statement. For Google Play purchases, we ask Google Play to cancel your subscription and refund your unused time. Refunds usually take one to two weeks. Check Google Play, and cancel there if your plan is still active. Any unused credits you bought directly from us are refunded.

If you claimed monthly API credits on your Max or Ultra plan, your Max/Ultra link ends. A Team Owner or Primary Owner can claim the team’s credits once the Team plan has been active for seven days.

If you signed up for Pro, Max, or Ultra through the Apple App Store, you can't upgrade to Team in place. Cancel your iOS subscription through your Apple ID settings first, then start the Team upgrade. App Store subscription refunds need to be requested through Apple directly, as described above.

For full upgrade details, see Get started with the Team plan.

How do I request a refund when I'm disputing the payment?

Our Support team cannot process refunds during pending disputes, as the disputed funds are pulled back immediately. You can choose to either continue working with your bank until the dispute is resolved, or to withdraw the bank dispute, which will allow us to process a refund.

Did this answer your question?