Skip to main content

Request a refund for a paid Claude plan

Important: Except as expressly provided in our Consumer Terms of Service or where required by law, all payments are non-refundable.

To request a refund for a payment defined as refundable in our Terms of Service, follow these instructions:

  1. Log in to your account and click on your initials or name in the lower left corner.

  2. Select "Get help" from the menu to open a messenger on the right side of the window.

  3. Click the "Send us a message" button.

  4. Click "Accept," then "Claude Refund Request" from the available options.

  5. Select your refund reason from the available options.

  6. Follow the prompts to check your refund eligibility.

  7. If eligible, continue in the support messenger to cancel and refund your plan.

Note: If you’ve claimed monthly API credits on a Max, Ultra, or Team plan, new credits stop when your plan is refunded. Credits you already have stay usable until they expire and can’t be refunded.


Refunds for customers in the European Economic Area (EEA) and the United Kingdom (UK)

In the European Economic Area and the United Kingdom, you may receive a refund within 14 days of purchase. You may find this option available in your Settings. Your refunds will be prorated according to your use.


What should I do if I can't access the account I'm requesting a refund for?

If you're unable to log in to the account associated with your payment (for example, if you can't access the email account you used to sign up), you'll need to contact our Support team using another email and 'cc' the email address tied to the account you can't access. Write back to cancel your paid plan and request a refund so our team can assist.
​

I paid for my plan on Claude for iOS—what's the process for requesting a refund?

If you paid for your plan on Claude for iOS, this means your subscription was purchased through the Apple App Store. Apple processed this payment, so only Apple can review and issue a refund—our Support team can't access or refund App Store charges.

To request a refund from Apple:

  1. Sign in at reportaproblem.apple.com with the Apple Account you used to purchase your subscription.

  2. Tap or click "I'd like to," then choose "Request a refund."

  3. Choose the reason for your refund request, then click "Next."

  4. Select your Claude subscription, then click "Submit."

Apple will review your request and notify you of their decision. You can check the status of your request any time by returning to reportaproblem.apple.com. Refunds for App Store purchases are granted at Apple's discretion.

Note: Requesting a refund doesn't cancel your subscription. To avoid future charges, you'll also need to cancel. For instructions, see Cancel your Pro, Max, or Ultra subscription.

I paid for my plan on Claude for Android—what's the process for requesting a refund?

If you have an active subscription purchased on Claude for Android, our Support team will need to check your eligibility before assisting with a refund. When contacting us, provide any relevant details upfront so our team can help with your request.

If you're requesting a refund for an inactive subscription, you'll need to contact our Support team with the email address associated with your Google Play account or your GPA order number (found on your Google Play receipt, formatted GPA.xxxx-xxxx-xxxx-xxxxx) to further review the charge and refund eligibility.

I upgraded from Pro, Max, or Ultra to Team—when do I get my refund?

When you upgrade to a Team plan from a Pro, Max, or Ultra plan, your individual subscription is cancelled automatically and you receive a prorated refund for the unused portion of your billing period. You don't need to request it manually. The refund is issued about 24 hours after your Team payment goes through, and depending on your bank, it can take several more business days to appear on your statement. Google Play purchases don't have this wait, but the refund can take a few days to appear. Any prepaid usage credits on your individual account are refunded.

If you claimed monthly API credits on your Max or Ultra plan, your Max/Ultra link ends. A Team Owner or Primary Owner can claim the team’s credits once the Team plan has been active for seven days.

If you signed up for Pro, Max, or Ultra through the Apple App Store, you can't upgrade to Team in place. Cancel your iOS subscription through your Apple ID settings first, then start the Team upgrade. App Store subscription refunds need to be requested through Apple directly, as described above.

For full upgrade details, see Get started with the Team plan.

How do I request a refund when I'm disputing the payment?

Our Support team cannot process refunds during pending disputes, as the disputed funds are pulled back immediately. You can choose to either continue working with your bank until the dispute is resolved, or to withdraw the bank dispute, which will allow us to process a refund.

Did this answer your question?