Skip to main content

Claude Code FAQ

This article is a compilation of commonly-asked questions about Claude Code related to authentication, integrations, configuration, and more. If you're interested in learning more about Claude Code, please refer to our Claude Docs here: Claude Code overview.

How do I set up single sign-on (SSO) for Claude Code?

We have detailed instructions for setting up single sign-on on a Team, Enterprise, or Console organization here: Set up single sign-on (SSO).

Is there a way to disable Opus model access across our entire organization in Claude Code?

If you are a Claude Console user, this can be configured through rate limiting in your Console organization. If you are using Bedrock or Vertex, set the Opus rate limit to 0 in your Vertex/Bedrock project settings. Note that even if disabled in Vertex, users may be able to switch models in Claude Code, so rate limiting is the most effective approach.

What are Claude Code dynamic workflows, and how do we control access?

Dynamic workflows (available for Claude Enterprise plans) let Claude run large engineering tasks—migrations, audits, codebase-wide bug hunts—from start to finish in a single Claude Code session. They become available and turn on by default for your whole Enterprise organization on June 8, 2026. Because a single run can last for hours and use more tokens than a typical session, admins should decide who has access before that date.

You have three ways to control access:

  1. At the role level (Enterprise plans with custom roles): Grant or restrict the Claude Code dynamic workflows capability per group. This only affects members whose role is set to "Custom." See Manage custom roles on Enterprise plans.

  2. Disable org-wide via managed-settings.json: Add "disableWorkflows": true to your managed settings. This holds before and after June 8.

  3. Organization-wide: After June 8, an owner can disable dynamic workflows for everyone by going to Organization settings > Claude Code and toggling Workflows off.

We apply the more restrictive of your managed settings and custom role permissions on a per-user basis. If either one disables workflows for a given user, that user won't have access.

Does Claude Code support Microsoft Visual Studio IDE integration (not VS Code)?

No current Visual Studio 2022 integration exists. Claude Code currently supports VS Code, Cursor (and other VS Code forks), Intellij, Pycharm (and other Jetbrains IDEs).

How can we implement PR review automation with Claude Code?

While there isn't a turnkey PR reviewer solution yet, you can use the Claude Code GitHub Actions integration for automated reviews. For now, you can use the security review action as a template and customize it for general PR reviews. This is also a good use case for the Claude Code SDK.

I’m getting an error message that Claude Max, Ultra, or Pro is required to connect to Claude Code but I should have access through my organization’s Team or Enterprise plan. How can I troubleshoot?

This indicates that you selected the wrong login method from the Claude Code setup screen. Try running /login again and selecting the account associated with your primary work email address. If you’re still unable to connect, see Having trouble using your Team or Enterprise account to access Claude Code?

What data is sent to Anthropic when using Claude Code with Bedrock/Vertex API keys?

When configured with Bedrock/Vertex and CLAUDE_CODE_DISABLE_NONESSENTIAL_TRAFFIC is set, only essential telemetry is sent. All model API requests go directly to your Bedrock/Vertex endpoints. Review the data flow documentation for complete details.

Is there a way to access Claude Code via Bedrock/Vertex without exposing a secret key/access key?

Yes. Our setup guides for Bedrock and Vertex show how you can enable this. For example, in the Bedrock case you can run `aws configure` to configure the AWS CLI before adding the necessary configs and running Claude Code with the Bedrock, or you can use Bedrock API keys, which is a new feature from AWS that enables API keys for Bedrock usage that don’t require full AWS credentials.

How can we deploy Claude Code with custom environment variables and permissions across our organization?

Create wrapper scripts that set environment variables before running Claude Code. For permissions, use .claude/settings.json files with allow/deny lists. Note that wildcard patterns (*) don't always match as expected - test permissions thoroughly. Enterprise teams often inject standardized Claude.md files for consistent configurations.

Does Claude Code have public code filtering or attribution capabilities on the roadmap?

No, public code filtering and attribution capabilities are not currently on the roadmap. Some customers use BlackDuck for code scanning, though feedback on cost and false positives has been mixed. We are aware that this is a blocker for scaling Claude Code to more users and are looking into solutions.

Are subagents available in Claude Code SDK and GitHub Actions?

Subagents are available via the Claude Code SDK. They're not yet integrated into GitHub Actions, but we are considering this. The UX collapses outputs when more than three subagents run in parallel to manage complexity.

Can subagents be configured to use specific MCP tools?

Yes, when creating a subagent, you can specify which tools it has access to using the `tools` field in the configuration. In the subagent configuration file, you can either omit the tools field to inherit all tools from the main thread, or you can specify individual tools as a comma-separated list for more granular control. Learn more about this in our Claude Docs: Subagents - Available tools.

How can we manage Claude Code costs, especially for automated workflows?

For automated workflows like security reviews, switch from Opus to Sonnet using the claude --model <alias|name> configuration option for cost savings. You can also monitor usage through your console dashboard and set appropriate rate limits. Note that you can use Workspaces to set more granular spend limits for different user groups. Read more about Workspaces here: Creating and managing Workspaces in the Claude Console. We also allow you to view spend per API key in the Console. Refer to this article for more information: Cost and Usage Reporting in the Claude Console.

Can Claude Code work through corporate proxies like LiteLLM?

Yes, Claude Code supports corporate proxy configurations as long as they support the Anthropic API spec. Follow the proxy setup instructions in our Claude Docs: Proxy configuration. Common issues arise from port restrictions in restricted environments.

How do we add users to Claude Code when using a Console account?

Add users directly to your Console organization with a Claude Code User or Developer role - that's all that's needed. Users then run /login from within Claude Code and select the intended Console account. Do not try to manually create API keys in the Claude Code workspace.

Is there team-based memory or knowledge sharing beyond Claude.md files?

Currently, Claude.md files are the primary mechanism. IT teams can inject standardized Claude.md files into every machine's .claude directory for org-wide configurations. More advanced team memory features are being explored but not yet available.

How do permissions work in Claude Code, and why aren’t my allow lists being respected?

Permissions use pattern matching in .claude/settings.json or settings.local.json. Wildcard syntax can be tricky - "Bash(atlassian-api:*)" should work but may need exact command matching. Use "Yes, and don't ask again for similar commands" to build up permissions incrementally. Check both global (~/.claude/settings.json) and local settings files.

Does Claude Code index my entire codebase or use a vector database to store information about my codebase?

No. Claude Code has access to a system prompt and a series of tools that it can use to navigate your codebase on command. For example, if Claude Code needs to understand something about your codebase, it will use a search tool to search through your codebase and read files on command. We find that this is more effective and flexible than full codebase indexing: Claude Code is really good at knowing how to sift through a codebase to gather context it needs on the fly!

Can Claude Code integrate with CI/CD, version control, and observability platforms?

Yes, Claude Code integrates with GitHub Actions for CI/CD, supports git operations, and can connect to various platforms via MCP servers. See our Claude Docs for more information:

Why am I seeing "Workflow validation failed" errors in GitHub Actions?

This typically occurs with reusable workflows. Check that your workflow syntax is correct and that all required parameters are passed. If the error persists, file an issue here with your workflow configuration: github.com/anthropics/claude-code-action.

Did this answer your question?