Skip to main content

Manage usage credits for paid Claude plans

This article explains how usage credits work on your paid Claude plan (Pro, Max, or Ultra), allowing you to continue working with Claude after reaching your plan's usage limits by switching to pay-as-you-go pricing.

What are usage credits?

Usage credits allow individuals subscribed to paid Claude plans (Pro, Max, and Ultra) to continue using Claude after reaching their included usage limits. Most paid plans have a session limit that resets every five hours and a weekly limit. The Ultra plan has a weekly limit, and verified Ultra accounts don't have a five-hour limit (learn more). Max and Ultra plans also have a separate weekly limit for Fable. Instead of being blocked when you reach one of your plan's limits, you can switch to consumption-based pricing at standard API rates and continue your work without interruption.

Usage credits are separate from the monthly API credits included with Max and Ultra plans. Monthly API credits don’t apply to usage credits in Claude, Claude Code, or Claude Cowork. Learn more about monthly API credits for Max, Ultra, and Team plans.

Note: You can buy usage credits and set a spend limit in the Claude mobile apps where in-app purchases are available. Auto-reload is only available on the web.


How usage credits work

When you fully use your plan’s included usage limits (any five-hour session limit, your weekly limit, or your Fable weekly limit on Max and Ultra plans) with usage credits enabled:

  • Your requests switch to pay-as-you-go pricing on usage credits and keep working.

  • You may briefly still see the notification that you’re approaching your usage limit. Once your next request goes through on usage credits, it changes to “Now using credits.” You haven’t been cut off; your work continues.

  • Your subsequent usage will be billed at standard API pricing rates.

  • Your usage continues until you reach your monthly spend limit, or your balance runs out with auto-reload off.

  • Any session limit resets every five hours and your weekly limits reset once a week, as usual.

Note: Usage credits are charged separately from your paid Claude subscription and appear as additional charges on your bill.


Enable usage credits

To enable usage credits on your paid Claude plan:

  1. Navigate to Settings > Usage in your Claude account.

  2. Locate the Usage credits section and click the toggle to enable them.

  3. Set up your payment method if not already configured.

  4. Configure your spending preferences.

  5. Click “Adjust limit” to control costs with a monthly spend limit. You can also select “Set to unlimited” if you prefer no spending restrictions.

  6. You’ll then need to purchase credits to cover usage beyond your plan's limits. Click "Buy usage credits," choose the amount you want to purchase, then click "Continue." The expiration date for your purchase is shown before you confirm.

  7. You can also enable auto-reload to automatically make a purchase when your balance falls below a threshold you set.


Set spend limits

Control your usage credit spending with:

  • Monthly spending cap: Set a maximum amount you're willing to spend on usage credits each month.

  • Auto-reload settings: Automatically purchase additional credits when your balance drops below a threshold.

  • Usage alerts: Receive notifications when approaching your usage credit limits.


Usage credit pricing

Usage credits are billed at standard API rates; see our pricing page for details.

Price and plans are subject to change at Anthropic's discretion.


Expiration and refunds

Expiration. Generally, usage credits purchased on or after December 7, 2026 expire 12 months after the purchase date. This applies to one-time purchases, usage bundles, and auto-reload purchases. Any unused credits are removed from your balance when they expire. Credits purchased before December 7, 2026 don't expire.

Expiration dates may vary in certain countries. For more information, see the Consumer Credit Terms.

Your expiration dates are shown on the Usage page in Settings, and we'll email you before your purchased credits expire.

Refunds. Usage credit purchases are non-refundable, including if you cancel your subscription or delete your account. Credits you bought directly from us are refunded when you upgrade to Team in place, when you move your personal account to an organization (for example, with Bring what you can) or close it with Start fresh, or when it closes at a domain claim deadline. Credits you've already used are never refunded. Exceptions apply where local law requires them, or in cases of fraud. Learn more about requesting a refund for a paid Claude plan.

Manage your usage credits

Monitor usage and costs

Track your usage credits through:

  • Usage dashboard: View real-time consumption in Settings > Usage.

  • Current spending: Monitor your month-to-date usage credit costs.

  • Usage history: Review past consumption patterns to optimize future usage.

Tips for cost-effective usage

To manage usage credit costs while maintaining productivity:

  • Choose efficient models: Use our most efficient Haiku model, or the most recent Sonnet model for most tasks. These provide excellent performance at lower token costs than Opus models.

  • Use your plan’s included usage first: If your plan has a session limit, plan intensive work sessions around your five-hour usage windows.

  • Start new conversations: Begin fresh chats for new topics to minimize the size of your context window.

  • Use projects effectively: Store frequently referenced documents in project knowledge instead of re-uploading.

  • Set appropriate limits: Start with conservative spending caps and adjust based on your needs.


How usage credits work with other features

Claude Code

Usage credits apply to both Claude conversations and Claude Code terminal usage. Your combined usage across both interfaces counts toward your limits.

Research mode

When using Research mode, usage credits apply once you exceed your plan's included limits. Research sessions may consume tokens more quickly due to multiple searches and comprehensive analysis.

Projects and files

Documents stored in project files count toward your context when used in conversations. Usage credits apply to all tokens processed, including project content.


Frequently asked questions

Can I disable usage credits after enabling them?

Yes, you can disable usage credits at any time through Settings > Usage. Once disabled, you'll only have access to your plan's included usage.

How quickly do my regular usage limits reset?

Most paid plans include two usage limits: a session limit that resets every five hours, and a weekly limit that resets once a week. Verified Ultra accounts don't have a five-hour limit (learn more). Max and Ultra plans also have a separate weekly limit for Fable that resets once a week. Usage credits don’t affect the reset timing of any of these limits.

Can I keep using Claude after I reach my weekly limit?

Yes. With usage credits enabled, once one of your included limits is fully used (any five-hour session limit or one of your weekly limits), your requests switch to pay-as-you-go pricing on usage credits and keep working. Your usage continues until you reach your monthly spend limit or your usage credit balance runs out with auto-reload off.

I subscribed to a paid Claude plan on the App or Play store; how can I access usage credits?

If you purchased your paid plan through one of the Claude mobile apps, you can buy usage credits and set a spend limit in the app where in-app purchases are available. Auto-reload is only available on the web.

Can I track usage credits separately from my included usage?

Yes, the usage dashboard clearly distinguishes between your included plan usage limits and any usage credit consumption.

Will I get a warning before switching to usage credits?

Yes. You’ll see a notification when you’re approaching your session limit or one of your weekly limits. That notification may still be showing at the moment your usage switches to usage credits, so it can look like you’ve been cut off. If usage credits are enabled and you have funds available, your next request goes through on usage credits and the notification changes to “Now using credits.”

Do usage credits expire?

Yes. Generally, usage credits purchased on or after December 7, 2026 expire 12 months after purchase. Credits purchased before that date don't expire. Expiration dates differ in certain jurisdictions. You can view expiration dates on the Usage page in Settings, and we'll email you before your purchased credits expire. Learn more in Expiration and refunds above.

What happens to my usage credits if I cancel my subscription?

Your credits aren't refunded when you cancel. Your balance stays on your account, but usage credits can only be used with an active paid plan.

What happens to my usage credits if I delete my account?

Any remaining usage credits are forfeited when you delete your account, and they aren't refunded. Credits you bought directly from us are refunded when you upgrade to Team in place, when you move your personal account to an organization (for example, with Bring what you can) or close it with Start fresh, or when it closes at a domain claim deadline. Use your balance before deleting your account.

Can I get a refund for usage credits?

Usage credit purchases are non-refundable except where local law requires it, or in cases of fraud. See Expiration and refunds above for details.

Did this answer your question?