# Manage usage credits for paid Claude plans

This article explains how usage credits work on your paid Claude plan (Pro, Max, or Ultra), allowing you to continue working with Claude after reaching your plan's usage limits by switching to pay-as-you-go pricing.

## What are usage credits?

Usage credits allow individuals subscribed to paid Claude plans (Pro, Max, and Ultra) to continue using Claude after reaching their included usage limits. Most paid plans have a session limit that resets every five hours and a weekly limit. The Ultra plan has a weekly limit, and verified Ultra accounts don't have a five-hour limit (**[learn more](https://support.claude.com/en/articles/17728952-what-is-the-ultra-plan#h_ff4fcea367)**). Max and Ultra plans also have a separate weekly limit for Fable. Instead of being blocked when you reach one of your plan's limits, you can switch to consumption-based pricing at standard API rates and continue your work without interruption.

Usage credits are separate from the monthly API credits included with Max and Ultra plans. Monthly API credits don’t apply to usage credits in Claude, Claude Code, or Claude Cowork. Learn more about **[monthly API credits for Max, Ultra, and Team plans](https://support.claude.com/en/articles/17154008)**.

**Note:** You can buy usage credits and set a spend limit in the Claude mobile apps where in-app purchases are available. Auto-reload is only available on the web.

---

## How usage credits work

When you fully use your plan’s included usage limits (any five-hour session limit, your weekly limit, or your Fable weekly limit on Max and Ultra plans) with usage credits enabled:

- Your requests switch to pay-as-you-go pricing on usage credits and keep working.

- You may briefly still see the notification that you’re approaching your usage limit. Once your next request goes through on usage credits, it changes to “Now using credits.” You haven’t been cut off; your work continues.

- Your subsequent usage will be billed at standard API pricing rates.

- Your usage continues until you reach your monthly spend limit, or your balance runs out with auto-reload off.

- Any session limit resets every five hours and your weekly limits reset once a week, as usual.

**Note:** Usage credits are charged separately from your paid Claude subscription and appear as additional charges on your bill.

---

## Enable usage credits

To enable usage credits on your paid Claude plan:

1. Navigate to[**Settings > Usage**](https://claude.ai/settings/usage) in your Claude account.

2. Locate the **Usage credits** section and click the toggle to enable them.

3. Set up your payment method if not already configured.

4. Configure your spending preferences.

5. Click “Adjust limit” to control costs with a monthly spend limit. You can also select “Set to unlimited” if you prefer no spending restrictions.

6. You’ll then need to purchase credits to cover usage beyond your plan's limits. Click "Buy usage credits," choose the amount you want to purchase, then click "Continue." The expiration date for your purchase is shown before you confirm.

7. You can also enable auto-reload to automatically make a purchase when your balance falls below a threshold you set.

---

## Set spend limits

Control your usage credit spending with:

- **Monthly spending cap:** Set a maximum amount you're willing to spend on usage credits each month.

- **Auto-reload settings:** Automatically purchase additional credits when your balance drops below a threshold.

- **Usage alerts:** Receive notifications when approaching your usage credit limits.

---

## Usage credit pricing

Usage credits are billed at standard API rates; see our **[pricing page](https://claude.com/pricing#api)** for details.

Price and plans are subject to change at Anthropic's discretion.

---

## Expiration and refunds

**Expiration.** Generally, usage credits purchased on or after December 7, 2026 expire 12 months after the purchase date. This applies to one-time purchases, usage bundles, and auto-reload purchases. Any unused credits are removed from your balance when they expire. Credits purchased before December 7, 2026 don't expire.

Expiration dates may vary in certain countries. For more information, see the **[Consumer Credit Terms](https://www.anthropic.com/legal/consumer-credit-terms)**.

Your expiration dates are shown on the **Usage** page in Settings, and we'll email you before your purchased credits expire.

**Refunds.** Usage credit purchases are non-refundable, including if you cancel your subscription or delete your account. Credits you bought directly from us are refunded when you upgrade to Team in place, move your personal account to an organization, close it using the **Start fresh** option, or when it closes at a domain claim deadline. Credits you've already used are never refunded. Exceptions apply where local law requires them, or in cases of fraud. Learn more about **[requesting a refund for a paid Claude plan](https://support.claude.com/en/articles/12386328)**.

## Manage your usage credits

### Monitor usage and costs

Track your usage credits through:

- **Usage dashboard:** View real-time consumption in **[Settings > Usage](https://claude.ai/settings/usage)**.

- **Current spending:** Monitor your month-to-date usage credit costs.

- **Usage history:** Review past consumption patterns to optimize future usage.

## Tips for cost-effective usage

To manage usage credit costs while maintaining productivity:

- **Choose efficient models:** Use our most efficient Haiku model, or the most recent Sonnet model for most tasks. These provide excellent performance at lower token costs than Opus models.

- **Use your plan’s included usage first:** If your plan has a session limit, plan intensive work sessions around your five-hour usage windows.

- **Start new conversations:** Begin fresh chats for new topics to minimize the size of your context window.

- **Use projects effectively:** Store frequently referenced documents in project knowledge instead of re-uploading.

- **Set appropriate limits:** Start with conservative spending caps and adjust based on your needs.

---

## How usage credits work with other features

### Claude Code

Usage credits apply to both Claude conversations and Claude Code terminal usage. Your combined usage across both interfaces counts toward your limits.

### Research mode

When using Research mode, usage credits apply once you exceed your plan's included limits. Research sessions may consume tokens more quickly due to multiple searches and comprehensive analysis.

### Projects and files

Documents stored in project files count toward your context when used in conversations. Usage credits apply to all tokens processed, including project content.

---

## Frequently asked questions

### Can I disable usage credits after enabling them?

Yes, you can disable usage credits at any time through **[Settings > Usage](https://claude.ai/settings/usage)**. Once disabled, you'll only have access to your plan's included usage.

### How quickly do my regular usage limits reset?

Most paid plans include two usage limits: a session limit that resets every five hours, and a weekly limit that resets once a week. Verified Ultra accounts don't have a five-hour limit (**[learn more](https://support.claude.com/en/articles/17728952-what-is-the-ultra-plan#h_ff4fcea367)**). Max and Ultra plans also have a separate weekly limit for Fable that resets once a week. Usage credits don’t affect the reset timing of any of these limits.

### Can I keep using Claude after I reach my weekly limit?

Yes. With usage credits enabled, once one of your included limits is fully used (any five-hour session limit or one of your weekly limits), your requests switch to pay-as-you-go pricing on usage credits and keep working. Your usage continues until you reach your monthly spend limit or your usage credit balance runs out with auto-reload off.

### I subscribed to a paid Claude plan on the App or Play store; how can I access usage credits?

If you purchased your paid plan through one of the Claude mobile apps, you can buy usage credits and set a spend limit in the app where in-app purchases are available. Auto-reload is only available on the web.

### Can I track usage credits separately from my included usage?

Yes, the usage dashboard clearly distinguishes between your included plan usage limits and any usage credit consumption.

### Will I get a warning before switching to usage credits?

Yes. You’ll see a notification when you’re approaching your session limit or one of your weekly limits. That notification may still be showing at the moment your usage switches to usage credits, so it can look like you’ve been cut off. If usage credits are enabled and you have funds available, your next request goes through on usage credits and the notification changes to “Now using credits.”

### Do usage credits expire?

Yes. Generally, usage credits purchased on or after December 7, 2026 expire 12 months after purchase. Credits purchased before that date don't expire. **[Expiration dates differ](https://www.anthropic.com/legal/consumer-credit-terms)** in certain jurisdictions. You can view expiration dates on the Usage page in Settings, and we'll email you before your purchased credits expire. Learn more in **[Expiration and refunds](#h_3499c80e6a)** above.

### What happens to my usage credits if I cancel my subscription?

Your credits aren't refunded when you cancel. Your balance stays on your account, but usage credits can only be used with an active paid plan.

### What happens to my usage credits if I delete my account?

Any remaining usage credits are forfeited when you delete your account, and they aren't refunded. Credits you bought directly from us are refunded when you upgrade to Team in place, move your personal account to an organization, close it with the **Start fresh** option, or when it closes at a domain claim deadline. Use your balance before deleting your account.

### Can I get a refund for usage credits?

Usage credit purchases are non-refundable except where local law requires it, or in cases of fraud. See **[Expiration and refunds](#h_3499c80e6a)** above for details.