Skip to main content

Troubleshoot Claude error messages

This article explains common error messages and warnings you may encounter when using Claude and provides guidance on how to address them.

Usage limit warnings and errors

Usage limit warnings appear when you're approaching your plan’s limit within a five-hour session: “Approaching 5-hour limit.”

If you hit your plan’s limit after the warning appears, you’ll see a blocking error message letting you know when you can use Claude again: “5-hour limit reached - resets [time].”

Looking for ways to maximize your Claude usage? Refer to Usage limit best practices.

Usage credits

Paid Claude users with usage credits enabled in Usage settings will see a slightly different usage limit error: "5-hour limit resets [time] - continuing with usage credits." Note that this will only appear for members with access to usage credits.

Refer to these articles for more information about this feature depending on your plan:

Length limit errors

You may encounter a length limit error when your message to Claude exceeds the maximum input length allowed: "Your message will exceed the length limit for this chat. Try attaching fewer or smaller files or starting a new conversation." This error indicates that your message is too long and needs to be shortened before sending it to Claude.

For users on paid plans with code execution enabled, Claude automatically manages long conversations by summarizing earlier messages when context limits are approached. This means most users will rarely encounter length limit errors during normal use. Your full chat history is preserved so Claude can reference it even after summarization. In rare cases where you still encounter this error (such as when sending a very large first message), you can:

  • Break your content into smaller chunks and process them separately

  • Summarize or extract key sections before sending to Claude

  • Use Claude to first identify the most relevant portions of your content

  • Start a new conversation

Login errors

If you see a generic error message when attempting to log in to your Claude account (e.g, "There was an error logging you in"), try the following troubleshooting steps:

  • Ensure you’re not using a VPN when accessing Claude.

  • Disable any browser extensions that you currently have active.

  • Clear your browser’s cache and cookies.

If you're still seeing an error, check our status page for active incidents.

Capacity constraints

Capacity issues occur when Claude’s infrastructure experiences high demand system-wide. When capacity is constrained, you may see this message when chatting with Claude: "Due to unexpected capacity constraints, Claude is unable to respond to your message. Please try again soon."

Important: Capacity constraints are not outages. The system is functioning normally but managing high demand across all users. These issues are temporary and typically resolve as demand patterns shift throughout the day. If you encounter this message, try again in a few minutes.

Capacity issues will not appear on our status page because they represent normal load management rather than technical problems.

Service incidents and outages

Service incidents are disruptions where Claude is unavailable or significantly degraded for all or most users. These represent actual technical problems with our systems. To check for confirmed incidents, visit status.claude.com, where you'll find real-time updates on scope, impact, and resolution progress for any active incidents.

Did this answer your question?