Skip to main content

Troubleshoot Claude error messages

This article explains common error messages and warnings you may encounter when using Claude and provides guidance on how to address them.

Usage limit warnings and errors

Your plan has a weekly limit and, except on verified Ultra accounts, a five-hour session limit. Some plans have an additional weekly limit that applies specifically to Fable. Usage limit warnings appear when you’re approaching any of your plan's limits: “Approaching session limit” or "Approaching weekly limit." When the percentage is available, the warning shows how much of your limit you've used instead, for example "You've used X% of your weekly limit."

If you reach a limit and don’t have usage credits enabled, you’ll see an error message letting you know when you can use Claude again: "5-hour limit reached - resets [time]" or "You've reached your weekly limit. It resets [day] at [time]."

If you see "You've reached your team's shared daily usage limit" or "You've reached your team's shared weekly usage limit," your Team plan has a limit on the whole team's total usage. It's separate from your own limits, so you can see this even if you have usage left. You'll continue on usage credits if they're turned on. Otherwise, you'll need to wait until the limit resets.

Looking for ways to maximize your Claude usage? Refer to Usage limit best practices.

Usage credits

If you’re on a paid Claude plan with usage credits enabled in Usage settings, reaching any five-hour session limit or any of your weekly limits doesn’t stop your work. Your requests switch to pay-as-you-go pricing on usage credits and keep working until you reach your monthly spend limit or your usage credit balance runs out with auto-reload off. Instead of the error above, you’ll see "5-hour limit resets [time] - continuing with usage credits" or "Now using credits. Your plan limit resets [day] at [time]".

Note: The warning that you’re approaching your limit may still be showing at the moment your usage switches to usage credits. It can look like you’ve been cut off, but your work continues, and the message changes to “Now using credits” once your next request goes through.

Refer to these articles for more information about this feature depending on your plan:

Length limit errors

You may encounter a length limit error when your message to Claude exceeds the maximum input length allowed: "Your message will exceed the length limit for this chat. Try attaching fewer or smaller files or starting a new conversation." This error indicates that your message is too long and needs to be shortened before sending it to Claude.

For users on paid plans with code execution enabled, Claude automatically manages long conversations by summarizing earlier messages when context limits are approached. This means most users will rarely encounter length limit errors during normal use. Your full chat history is preserved so Claude can reference it even after summarization. In rare cases where you still encounter this error (such as when sending a very large first message), you can:

  • Break your content into smaller chunks and process them separately

  • Summarize or extract key sections before sending to Claude

  • Use Claude to first identify the most relevant portions of your content

  • Start a new conversation

Login errors

If you see a generic error message when attempting to log in to your Claude account (e.g, "There was an error logging you in"), try the following troubleshooting steps:

  • Ensure you’re not using a VPN when accessing Claude.

  • Disable any browser extensions that you currently have active.

  • Clear your browser’s cache and cookies.

If you're still seeing an error, check our status page for active incidents.

Capacity constraints

Capacity issues occur when Claude’s infrastructure experiences high demand system-wide. When capacity is constrained, you may see this message when chatting with Claude: "Due to unexpected capacity constraints, Claude is unable to respond to your message. Please try again soon."

Important: Capacity constraints are not outages. The system is functioning normally but managing high demand across all users. These issues are temporary and typically resolve as demand patterns shift throughout the day. If you encounter this message, try again in a few minutes.

Capacity issues will not appear on our status page because they represent normal load management rather than technical problems.

Service incidents and outages

Service incidents are disruptions where Claude is unavailable or significantly degraded for all or most users. These represent actual technical problems with our systems. To check for confirmed incidents, visit status.claude.com, where you'll find real-time updates on scope, impact, and resolution progress for any active incidents.

Did this answer your question?