Skip to main content

Use enterprise search

Updated today

Enterprise search capabilities are available for users on Claude for Work (Team and Enterprise) plans.

Enterprise search adds a dedicated project for searching across your organization's knowledge sources with optimized instructions and seamless connector integrations.

What is enterprise search?

We’ve added a pre-configured “Ask Your Org” project that appears in your sidebar. This project is designed specifically for unified knowledge access across your company's tools and data sources. This dedicated workspace provides:

  • Guided setup: Easy onboarding flow for connecting your work apps.

  • Organization-wide availability: Available to all members of your organization after an Owner completes the initial setup process.

    • Owners can control which apps are connected to the project.

    • Users need to authenticate with the connected apps before they can start using them.

  • Optimized instructions: Specialized system prompts maintained by Anthropic for effective searches.

  • Unified access: Search across multiple data sources (Slack, Microsoft 365, and more) in one place.


Get started

For Owners

The enterprise search project is enabled by default for all Team and Enterprise plan organizations within Admin settings, but Owners will need to complete this initial setup process before other members can use it:

  1. Click “Ask Your Org” in the menu on the left of your screen.

  2. Click the “Set up for your org” button to continue or “Disable” to turn the project off for your team.

  3. If setting up the project, you’ll be prompted to connect some tools to the project.

    1. You are required to choose a connector for both Documents and Chat; Email is recommended but optional.

    2. Only enabled connectors will be available in the enterprise search project.

  4. Click “+ Add more” to set up any other tools your team needs.

    1. Choose between “Select another MCP” to open the Connectors directory, or “+ Add custom connector”

  5. Click “Next” when you’re finished.

  6. On the last screen, you can edit the name of your project. The format will be “Ask [Name field],” so whatever you enter here will impact what shows on the left panel.

  7. Enter a description, then click “Finish set up.”

If you decide to stop using the project after setting it up, an Owner will need to manually disable this feature organization-wide to remove it from users’ accounts:

  1. Locate "Ask Your Org"

  2. Click the “Disable” button to turn the feature off.

For users

The enterprise search project will be starred in your sidebar by default when the feature is enabled for your organization.

First-time setup:

  1. Click on the "Ask {org name}" project in your sidebar.

  2. Follow the guided onboarding flow to connect to recommended services.

  3. Authenticate with the services you want to search (Slack, Google, Microsoft 365).

    1. The more connectors you enable, the more comprehensive your search results will be.

  4. Start asking Claude questions about your organization’s knowledge.

Customize your enterprise search project

Connecting additional tools:

After initial setup, you can enable additional connectors in your search project by clicking “Connect” in the Instructions section and allowing access to the tools and connectors shown in the modal.

To unstar or hide the project:

  1. Click the “...” next to the project in your sidebar

  2. Select "Unstar"

To adjust connected tools:

  1. Open the search project.

  2. Click "Search and tools" in the lower left.

  3. Enable or disable specific connectors.

  4. Changes apply to new conversations in the project.


How does enterprise search work?

When you ask a question within your organization’s dedicated project, Claude searches across all your connected data sources to generate comprehensive, well-cited responses.

Example queries:

  • "What is our company's remote work policy?"

  • "Summarize discussions about the Q4 product roadmap."

  • "Find information about our customer onboarding process."

  • "What were the key decisions from last week's leadership meetings?"

Claude will search your connected tools—such as SharePoint documents, Slack conversations, Gmail threads, and Google Drive files—and synthesize information into a unified response with source citations.

Compare enterprise search to standard projects

Projects

Enterprise Search

System prompt

Customizable by users

Managed by Anthropic (optimized for search)

Purpose

General-purpose workspace

Specialized for organization knowledge search

Connector setup

Manual configuration each time

Guided onboarding with recommended connectors

Availability

User-created

Automatically provisioned for organization

Updates

Static unless manually changed

Automatic improvements from Anthropic

Use cases

Enterprise Search is particularly valuable for:

Executive briefings:

  • "What happened yesterday while I was out?"

  • "Summarize key updates across the business"

Project research:

  • "What are the main reasons customers cite for why they pick our competitors?"

  • "What are the current blockers on the Infrastructure project?"

Policy and process questions:

  • "What is our vacation policy?"

  • "How do I submit an expense report?"

Onboarding:

  • "How does our authentication system work?"

  • "Who should I talk to, to learn about X?"

Performance reviews:

  • "Find discussions and documents related to [employee]'s Q3 projects"

  • "Summarize team contributions to the Platform initiative"


Privacy and permissions

  • Permission-aware: You only see search results from data you have permission to access in the original systems.

  • User-level authentication for connectors: Each user authenticates with their own credentials to enable connectors.

  • No external indexing: Search results are generated by making MCP calls. No data from connected services are indexed in our systems for serving queries.

  • Data security: All data access follows your organization's existing security controls and policies.

Best practices

Be specific about sources: Instead of "Find information about the product launch,” try "Search Slack and Google Drive for discussions about the Q4 product launch."

Use date ranges: "Summarize emails from last week about the budget review."

Combine multiple sources: "Compile information from SharePoint documents, Slack discussions, and meeting notes about our hiring process."

Break complex queries into steps: For thorough research, ask Claude to search one source at a time, then synthesize findings.


Troubleshooting

The search project isn't appearing in my sidebar

  • Verify you’re using a Team or Enterprise plan..

  • Have an Owner check that the feature is enabled for your organization.

  • Try refreshing your browser or signing out and back in.

I can't connect a recommended connector

  • Check that an Owner has enabled the connector at the organization level.

  • Confirm that you have an active account with the service.

  • Ensure your organization's policies don't block third-party integrations.

  • Make sure you've completed the authentication flow properly.

  • Contact your administrator or IT department if problems persist.

My search results seem incomplete

  • Verify you've connected the relevant services through the onboarding flow.

  • Check that you've authenticated successfully with each connected service.

  • Confirm you have permissions to access the content in the original systems.

  • Try being more specific about which tools to search or what information you need.

  • Narrow your search with date ranges or specific keywords.

  • Break complex queries into smaller, focused sections.

Connected tools aren't working

  • Revisit Settings > Connectors to verify authentication status.

  • Try disconnecting and reconnecting the problematic connector.

  • Check if the connector was recently disabled at the organization level.

Claude is responding slowly in my search project – what should I do?

Possible causes:

  • Searching across many large data sources takes time

  • Network connectivity issues

  • High load on connected services

Try:

  • Narrowing your search scope

  • Searching one tool at a time

  • Being more specific about what you're looking for

What happens if a connector stops working?

If a connector fails:

  1. The dedicated project will search remaining connected tools.

  2. You'll see a notice about the failed connector.

  3. Try reconnecting the tool through Settings > Connectors.

  4. Contact an organization Owner if the issue persists.


Frequently asked questions

Can I add my own custom connectors to the search project?

Yes. You can add connectors available through Settings > Connectors, and you can also add custom connectors if permitted by your organization. The guided onboarding recommends a few connectors, but you're not limited to those.

Can I use enterprise search on mobile or desktop apps?

The search project mirrors the availability of regular projects and is fully functional on the Claude web app, Claude Desktop, and Claude Mobile (iOS/Android).

Will using the search project count against my usage limits?

Yes. Search queries within the project count toward your plan's standard usage limits, just like other projects and conversations.

How is this feature different from using Research?

Research:

  • Designed for deep, multi-step research on specific topics

  • Performs extensive web and internal data searches automatically

  • Takes longer and may use more messages

  • Best for complex research projects

Enterprise search:

  • Optimized for quick knowledge retrieval

  • Searches internal sources you've connected

  • Faster responses for finding specific information

  • Best for everyday knowledge access

What data can Claude access in my search project?

Claude can only access data within the project that:

  1. Comes from connectors you've individually added and authenticated to.

  2. You have permission to view within the original systems.

  3. Is potentially relevant based on your search queries.

Does everyone in my organization see the same search results?

No. Search results are permission-aware. You only see data that you have permission to access in each connected system.

Is my search history visible to others?

No. Conversations within your search project are private to you unless you choose to manually share them, just like other conversations with Claude. However, on Enterprise plans, conversations follow your organization's data retention policies.

How long are search results retained?

Search results are retained with their associated chats. You can delete search data by deleting the associated conversation. Enterprise organizations may have custom data retention policies that apply to all conversations, including those within the search project. Check with your organization Owner for details.

Did this answer your question?