Skip to main content

What are skills?

Skills are folders of instructions, scripts, and resources that Claude loads dynamically to improve performance on specialized tasks. Skills teach Claude how to complete specific tasks in a repeatable way, whether that's creating documents with your company's brand guidelines, analyzing data using your organization's specific workflows, or automating personal tasks.

Skills are available for users on Free, Pro, Max, Ultra, Team, and Enterprise plans. This feature requires code execution to be enabled. Skills are also available in Claude Code, and in beta for all API users using the code execution tool.


How do skills work?

Skills improve Claude’s consistency, speed, and performance on many tasks. Skills work through progressive disclosure—Claude determines which skills are relevant and loads the information it needs to complete that task, helping to prevent context window overload.

When you ask Claude to complete a task, it reviews available skills, loads relevant ones, and applies their instructions.


Types of skills

Anthropic skills

These are skills created and maintained by Anthropic, such as enhanced document creation for Excel, Word, PowerPoint, and PDF files. Anthropic skills are available to all users and Claude invokes them automatically when relevant.

Custom skills

These are skills you or your organization create for specialized workflows and domain-specific tasks. Here are some potential workflows you could enable using custom skills:

  • Apply brand style guidelines to documents and presentations.

  • Generate communications following company email templates.

  • Structure meeting notes with company-specific formats.

  • Create tasks in company tools (JIRA, Asana, Linear) following team conventions.

  • Execute company-specific data analysis workflows.

  • Automate personal workflows and customize Claude to match your work style.

Organization provisioned skills

For Team and Enterprise plans, organization Owners can provision skills for all users. Skills provisioned in this way appear automatically in every team member's skills list and can be set as enabled or disabled by default. This allows organizations to:

  • Distribute approved workflows consistently across all employees

  • Ensure teams use standardized procedures and best practices

  • Deploy new capabilities without requiring individual uploads

Learn more about provisioning skills in Provision and manage skills for your organization.

Partner skills

The Skills Directory features professionally-built skills from partners like Notion, Figma, Atlassian, and others. These skills are designed to work seamlessly with their respective MCP connectors, enabling powerful integrated workflows.


Key benefits

Improvement in Claude’s performance of specific tasks: Skills provide specialized capabilities for tasks like document creation, data analysis, and domain-specific work that requires supplementing Claude's general knowledge.

Organizational knowledge capture: Package your company's workflows, best practices, and institutional knowledge for Claude to use consistently across your team.

Easy customization: Anyone can create skills by writing instructions in Markdown—no coding required for simple skills, though you can attach executable scripts to custom skills for more advanced functionality.

Centralized management for organizations: Team and Enterprise plan Owners can provision skills organization-wide, ensuring consistent workflows across teams without requiring individual setup from each user.


Agent Skills open standard

The Agent Skills specification is published as an open standard at agentskills.io. This means skills you create aren't locked to Claude—the same skill format works across AI platforms and tools that adopt the standard. A reference Python SDK is also available for developers implementing skills support in their own platforms.


Skills compared to other Claude capabilities

Skills vs. projects

Projects provide static background knowledge that's always loaded when you start chats within them. Skills provide specialized procedures that activate dynamically when needed and work everywhere across Claude.

Skills vs. MCP (Model Context Protocol)

MCP connects Claude to external services and data sources. Skills provide procedural knowledge—instructions for how to complete specific tasks or workflows. You can use both together: MCP connections give Claude access to tools, while skills teach Claude how to use those tools effectively.

Skills vs. custom instructions

Custom instructions apply broadly to all your conversations. Skills are task-specific and only load when relevant, making them better for specialized workflows.


Learn more about skills

To discover available skills, go to the skills page. You can click "+" then "Browse skills" to open the directory. For more information, see Browse skills, connectors, and plugins in one directory.

On the Enterprise plan, organizations can turn on skill scanning to check uploaded skills and plugins for malicious content. Learn more about skill and plugin scanning.

For more details about how skills work, see Agent Skills in our Claude Docs.

Did this answer your question?