Skip to main content

Use skills in Claude

Skills extend Claude's capabilities by giving it access to specialized knowledge and workflows. This guide shows you how to enable, discover, and use skills in Claude.

Skills are available for users on Free, Pro, Max, Ultra, Team, and Enterprise plans. This feature requires code execution to be enabled. Skills are also available in Claude Code, and in beta for all API users using the code execution tool.

Prerequisites

For Enterprise plans: Owners must check that both Code execution and file creation and Skills are enabled in Organization settings > Plugins & skills in the “Policy” tab. Owners can also upload skills to provision them organization-wide—these skills automatically appear for all users. Once skills are enabled at the organization level, individual members can toggle on example skills, access provisioned skills, and upload their own personal skills from their skills list.

For Team plans: This feature is enabled by default at the organization level. Once enabled, individual members can toggle on example skills and upload their own from their skills list.

For Free, Pro, Max, and Ultra plans: You can enable example skills and upload your own from your skills list.


How to enable skills

  1. For Team / Enterprise plans: Navigate to Organization settings > Plugins & skills, click the “Policy” tab, and ensure that both Cloud code execution and file creation and Skills are enabled.

  2. For individual Free, Pro, Max, and Ultra plans: Navigate to Settings > Capabilities and ensure that Code execution and file creation (called Create and edit files in the updated Settings layout) is enabled.

  3. Toggle individual skills on or off as needed.

Provision skills organization-wide

Owners of Team and Enterprise organizations can provision skills for all users. These skills appear in your individual Skills list with a team indicator—you can toggle them on or off based on your preferences. For information on provisioning skills for your organization, see Provision and manage skills for your organization.

Use Anthropic skills

Anthropic provides several built-in skills that are available to all users, including:

  • Enhanced Excel spreadsheet creation and manipulation

  • Professional Word document creation

  • PowerPoint presentation generation

  • PDF creation and processing

With Code execution and file creation on, Claude will automatically use these tools when relevant. You don't need to explicitly invoke them—Claude determines when each skill is needed based on your request.

For example, if you ask Claude to "Create a PowerPoint presentation about Q3 results," Claude will automatically use the PowerPoint skill if the capability is enabled.

Add and use custom skills

You can also create and upload your own skills to teach Claude your specific workflows:

  1. Create a skill following the skill structure (see How to create custom skills for detailed instructions).

  2. Package your skill folder as a ZIP file.

  3. Click "Plugins" in the sidebar, or go to claude.ai/plugins.

  4. Click "Add," then select "Upload plugin."

  5. Upload the ZIP file containing your skill folder.

Your skill appears under Your plugins.

If you still see Customize in your sidebar, go to Customize > Skills, click the "+" button, click "+ Create skill," then select "Upload a skill."

Note: Custom skills you upload aren't visible to colleagues until you share them. Admins can see the skills' names and sharing status. On Enterprise plans, your organization can also download the skills' files with an Enterprise Admin API key. On Team and Enterprise plans, you can share skills (see Share a skill below), or provision skills for your organization. Learn more about provisioning skills for your organization.


Share a skill

On Team and Enterprise plans, you can share skills you've created with specific colleagues, groups. To make a skill available to your entire organization, publish it instead. Skill sharing works in both chat and Cowork.

Note: The Skill sharing toggle is on by default for Team plans and for Enterprise plans that haven't set a skills preference. For organizations with HIPAA readiness or other regulated configurations, skills and skill sharing are off by default and an admin can enable them. The toggle for sharing with groups (Enterprise plans only) is also off by default. An owner must navigate to Organization settings > Plugins & skills, click the “Policy” tab, and enable at least one of the toggles before the "Share" button appears. If your organization uses custom roles, your role must also have the Share skills with groups capability enabled. If you don't see the option to share, check with your organization owner.

To share a skill:

  1. Find the skill you created.

  2. Click the three-dot menu (...) next to it, then select "Share."

  3. Choose who to share with:

    • Specific people: Enter names or emails to share directly. Sharing creates a link that opens the item for anyone it's shared with. The skill appears in each recipient's skills list and shows your name as the owner. It's grayed out until they enable it, unless it arrives already turned on (Enterprise plans only).

    • A group (Enterprise plans only): Share with a group your organization has already set up. The skill appears in every group member's skills list, grayed out until they enable it. Requires the Share with groups toggle.

  4. Click "Share."

Shared skills are view-only. Recipients can enable and use the skill, but they can't edit the contents. If you update the skill later, recipients automatically get the updated version at next use. You can remove someone's access at any time, and access is removed automatically if they leave the organization.


Publish a skill to your organization

On Team and Enterprise plans, you can submit a skill you've created to your organization's library, so anyone in your organization can install it. Sharing gives a skill to specific people or groups, and you keep control of it. Publishing hands it to your organization.

To publish a skill:

  1. Open the skill you want to publish.

  2. Click "Publish to org."

  3. If your organization requires review, choose how you'd like the skill offered: Available to install, Installed by default, or Required. Add release notes for the reviewer if you'd like, then submit.

If your organization requires review, an owner (or someone with permission to review requests) checks the skill before it's published. Your choice of how it's offered is a proposal. The reviewer sees it preselected and can change it, and they also choose who gets the skill: everyone or specific groups. You can keep using and editing your copy while you wait, and you can withdraw the submission. The skill shows its status: pending, changes requested (with the reviewer's note), or published. You'll get an email when it's approved. If your organization doesn't require review, the skill is published to the library and available to everyone in your organization to install. If your organization has security scanning turned on, the skill isn't listed for others until it passes the scan, which usually takes a few minutes.

Once published, the skill is managed by your organization. To update it, publish again. The new version goes through the same review, and everyone who uses the skill stays on the approved version until the update is approved.


Use skills shared with you

On Team and Enterprise plans, your skills list is organized into three sections:

  • Personal skills: Skills you've created or uploaded yourself.

  • Shared with you: Skills colleagues have shared with you. These stay off until you turn them on, but on Enterprise plans, some arrive already turned on.

  • Organization skills: Skills published to your organization and skills your owner has provisioned. You install these from the directory rather than enabling them from the list.

Enable a skill shared with you directly

  1. Find the skill in the Shared with you section of your skills list.

  2. Toggle it on.

You can toggle the skill off again at any time, or delete it from your list entirely if you don't want it.

On Enterprise plans, a skill that a colleague shares directly with you can arrive already turned on if it passes our automated checks. You'll see a notice, where you can click "Turn off" or "View." If the skill changes later, it may turn off until you review it and turn it back on.

Install a skill from your organization's directory

  1. In Cowork, click "Customize" (or "Explore" if you have the new look) in the left sidebar, then click the "+" button to open the directory.

  2. Click the Skills tab.

  3. Find the skill you want and click "Install."

Skills you install from the directory can be toggled off, which removes them from your sidebar. They remain in the directory so you can re-enable them later. For more on browsing the directory, see Browse skills, connectors, and plugins in one directory.


Use skills in Microsoft 365 add-ins

Skills you've enabled in your Claude settings are also available in the Claude for Excel, PowerPoint, Word, and Outlook add-ins. Claude applies relevant skills automatically while you work—you don't need to invoke them separately.

How triggering works in the add-ins:

  • Type / in the sidebar to see available skills and select one (for example, /debug or /deck-check).

  • Or describe your task naturally—Claude recognizes when a skill applies and uses it.

Claude adapts skills to the surface it’s in. A research skill may produce a Word document in Cowork, but detailed data breakdowns in Excel. Some skills may work better on one surface than others. If you let Claude work across apps, Claude can orchestrate another app to apply the skill. If you build a skill with a specific Excel or PowerPoint template, Claude for Excel and Powerpoint can load that template exactly into the current open file.


Use skills in Claude Code

Skills you've enabled in your Claude settings also load in Claude Code in your terminal when you sign in with the same Claude account. This includes skills you created or turned on and skills an owner provisioned for your organization. It needs Claude Code v2.1.273 or later.

Run /skills in Claude Code to see them listed under claude.ai sync.

  • Skills sync when a Claude Code session starts, then check for changes about every 10 minutes.

  • The sync is one-way. It reads from your Claude account and never changes anything in it.

  • Skills don't sync when Claude Code is signed in with an API key or runs on a cloud provider such as Amazon Bedrock.

To stop skills from syncing, set syncClaudeAiSkills to false in your Claude Code settings. Learn more about how synced skills behave in the Claude Code docs.


Manage your skills

View your skills

All your skills are in your skills list. You can see:

  • Anthropic skills (created, tested, and maintained by Anthropic)

  • Custom skills you've uploaded

  • When each skill was enabled or uploaded

  • A brief description of what each skill does

Enable/disable your skills

Toggle any skill on or off using the switch next to it. Disabled skills won't be available to Claude.

Download custom skills

To save a copy of a custom skill you've created or uploaded:

  1. Find the skill in your skills list and click on it to view the details.

  2. Click the "..." button next to the toggle, then select "Download."

Custom skills don't move when you migrate a personal account to a Team or Enterprise organization, so download any you want to keep before you migrate. For more information, see What moves when you migrate.

Delete custom skills

To remove a custom skill you've uploaded:

  1. Find the skill in your skills list and click on it to view the details.

  2. Use the toggle in the upper right corner to disable the skill.

  3. To delete the custom skill entirely, click the "..." button next to the toggle, then select "Delete":

  4. Click "Delete" in the confirmation prompt.

If you change your mind, you can add the skill again by re-uploading the file.


Privacy and security details

For Team and Enterprise plans, organization owners can provision skills for all users through organization settings. Individuals can share skills with colleagues if an owner has enabled sharing, or publish them to the organization if an owner has turned on publishing. On all other plans, each person uploads skills to their own account.

Note that skills may include, or instruct Claude to install, third-party packages and software for Claude to use when completing a task. See our guidance on Claude's container environment for details on Claude's container environment and the API documentation for API's container environment.

Note: If you're on the Enterprise plan and your organization has skill scanning turned on, each third-party skill you upload or edit is checked for malicious content before it can run. Most scans finish in about one to two minutes. If a skill is blocked, you can't use it until you fix what was flagged and upload it again. Learn more about skill and plugin scanning.

What are the primary risks of using skills?

The most significant risks are prompt injection, which allows Claude to be manipulated to execute unintended actions, and data exfiltration, caused by malicious package code or prompt-injected data leaks. We’ve implemented several mitigations to these risks. Refer to our security considerations for code execution for more information.

Important: Only install skills only from trusted sources.

When installing a skill from a less-trusted source—including one shared by a colleague—review it before enabling. Start by reading the contents of the files bundled in the skill to understand what it does, paying particular attention to code dependencies and bundled resources like images or scripts. Similarly, pay attention to instructions or code within the skill that instruct Claude to connect to potentially untrusted external network sources.


Troubleshooting

Skills section not visible

Ensure code execution is enabled in Settings > Capabilities (Free, Pro, Max, Ultra) or Organization settings > Plugins & skills in the “Policy” tab (Team, Enterprise). Then go to your skills. Skills require the code execution environment to function.

Claude isn’t using a skill

  • Verify the skill is toggled on in your skills list.

  • Check that the skill's description field clearly explains when it should be used.

  • Ensure the skill's instructions are clear and well-structured.

  • Try being more explicit in your request (e.g., "Use my brand guidelines skill to create a presentation").

Can't create or upload a skill

On Team and Enterprise plans, an organization owner can turn off skill creation for users. If the option to create or upload a skill is missing, your organization may have User-created skills turned off, or—on Enterprise plans with custom roles—your role may not include the Create skills capability. You can still enable and use skills your owner has provisioned. Contact your organization owner if you need to create your own.

Skills greyed out

If skills appear greyed out, code execution may be disabled at the organization level (for Team and Enterprise plans) or individually. Check with your organization's Owner (Team, Enterprise) or make sure to enable code execution in Settings > Capabilities (Free, Pro, Max, Ultra).

Upload errors

Common reasons for upload failures:

  • ZIP file exceeds size limits

  • Skill folder name doesn't match the skill name

  • Missing required skill.md file

  • Invalid characters in skill name or description

Group doesn't appear when I try to share a skill

The group needs the Share resources with this group visibility setting turned on by an organization owner. Contact your organization owner if a group you expect to see is missing.

Share button not visible

The Skill sharing toggle is on by default for Team plans and for Enterprise plans that haven't set a skills preference. For organizations with HIPAA readiness or other regulated configurations, skills and skill sharing are off by default and an admin can enable them. The toggle for sharing with groups (Enterprise plans only) is also off by default. An owner must navigate to Organization settings > Skills and enable at least one of the toggles before the "Share" button appears. If your organization uses custom roles, your role must also have the Share skills with groups capability enabled. If you don't see the option to share, check with your organization owner.

"Publish to org" button not visible

Your organization's Publishing setting may be turned off, or the skill may not be one you created. You can't publish skills that were shared with you, Anthropic's built-in skills, or skills you installed from your organization's library. If it's your own skill and you don't see the button, check with your organization owner.


Best practices

Start simple. Begin with Anthropic's pre-built skills to understand how they work before creating custom skills.

Be specific. Write clear descriptions when writing custom skills. A specific description tells Claude when to invoke your skill.

Test your skills. After uploading a custom skill, test it with a few different prompts to ensure it works as expected.

Organize by purpose. Create separate skills for different purposes rather than a single skill that’s meant to do everything.


Learn more about using skills

For more information and video demonstrations, refer to Teach Claude your way of working using skills.

Did this answer your question?