Skip to main content

Use skills in Claude

Skills extend Claude's capabilities by giving it access to specialized knowledge and workflows. This guide shows you how to enable, discover, and use skills in Claude.

Skills are available for users on Free, Pro, Max, Ultra, Team, and Enterprise plans. This feature requires code execution to be enabled. Skills are also available in Claude Code, and in beta for all API users using the code execution tool.

Prerequisites

For Enterprise plans: Owners must check that both Code execution and file creation and Skills are enabled in Organization settings > Plugins & skills in the “Policy” tab. Owners can also upload skills to provision them organization-wide—these skills automatically appear for all users. Once skills are enabled at the organization level, individual members can toggle on example skills, access provisioned skills, and upload their own personal skills in Customize > Skills.

For Team plans: This feature is enabled by default at the organization level. Once enabled, individual members can toggle on example skills and upload their own in Customize > Skills.

For Free, Pro, Max, and Ultra plans: You can enable example skills and upload your own in Customize > Skills.


How to enable skills

  1. For Team / Enterprise plans: Navigate to Organization settings > Plugins & skills, click the “Policy” tab, and ensure that both Cloud code execution and file creation and Skills are enabled.

  2. For individual Free, Pro, Max, and Ultra plans: Navigate to Settings > Capabilities and ensure that Code execution and file creation (called Create and edit files in the updated Settings layout) is enabled.

  3. Toggle individual skills on or off as needed.

Provision skills organization-wide

Owners of Team and Enterprise organizations can provision skills for all users. These skills appear in your individual Skills list with a team indicator—you can toggle them on or off based on your preferences. For information on provisioning skills for your organization, see Provision and manage skills for your organization.

Use Anthropic skills

Anthropic provides several built-in skills that are available to all users, including:

  • Enhanced Excel spreadsheet creation and manipulation

  • Professional Word document creation

  • PowerPoint presentation generation

  • PDF creation and processing

With Code execution and file creation on, Claude will automatically use these tools when relevant. You don't need to explicitly invoke them—Claude determines when each skill is needed based on your request.

For example, if you ask Claude to "Create a PowerPoint presentation about Q3 results," Claude will automatically use the PowerPoint skill if the capability is enabled.

Add and use custom skills

You can also create and upload your own skills to teach Claude your specific workflows:

  1. Create a skill following the skill structure (see How to create custom skills for detailed instructions).

  2. Package your skill folder as a ZIP file.

  3. Navigate to Customize > Skills.

  4. To add custom skills, click the "+" button, then “+ Create skill.”

  5. Select "Upload a skill.”

  6. Upload a ZIP file containing your skill folder.

  7. Your skill will appear in your skills list and can be toggled on or off.

Note: Custom skills you upload aren't visible to colleagues until you share them. Admins can see their names and sharing status, but not their files On Team and Enterprise plans, you can share skills (see Share a skill below), or provision skills for your organization. Learn more about provisioning skills for your organization.


Share a skill

On Team and Enterprise plans, you can share skills you've created with specific colleagues, groups. To make a skill available to your entire organization, publish it instead. Skill sharing works in both chat and Cowork.

Note: The Skill sharing toggle is on by default for Team plans and for Enterprise plans that haven't set a skills preference. For organizations with HIPAA readiness or other regulated configurations, skills and skill sharing are off by default and an admin can enable them. The Share with organization and Share with groups toggles are also off by default. An owner must navigate to Organization settings > Plugins & skills, click the “Policy” tab, and enable at least one of the toggles before the "Share" button appears. If your organization uses custom roles, your role must also have the Share skills with groups capability enabled. If you don't see the option to share, check with your organization owner.

To share a skill:

  1. Navigate to Customize > Skills.

  2. Find the skill you created.

  3. Click the three-dot menu (...) next to it, then select "Share."

  4. Choose who to share with:

    • Specific people: Enter names or emails to share directly. Sharing creates a link that opens the item for anyone it's shared with. The skill appears in each recipient's skills list, grayed out until they enable it, and shows your name as the owner.

    • A group (Enterprise plans only): Share with a group your organization has already set up. The skill appears in every group member's skills list, grayed out until they enable it. Requires the Share with groups toggle.

  5. Click "Share."

Shared skills are view-only. Recipients can enable and use the skill, but they can't edit the contents. If you update the skill later, recipients automatically get the updated version at next use. You can remove someone's access at any time, and access is removed automatically if they leave the organization.


Publish a skill to your organization

On Team and Enterprise plans, you can submit a skill you've created to your organization's library, so anyone in your organization can install it. Sharing gives a skill to specific people or groups, and you keep control of it. Publishing hands it to your organization.

To publish a skill:

  1. Navigate to Customize > Skills.

  2. Open the skill you want to publish.

  3. Click "Publish to org."

  4. If your organization requires review, choose how you'd like the skill offered: Available to install, Installed by default, or Required. Add release notes for the reviewer if you'd like, then submit.

If your organization requires review, an owner (or someone with permission to review requests) checks the skill before it's published. Your choice of how it's offered is a proposal. The reviewer sees it preselected and can change it, and they also choose who gets the skill: everyone or specific groups. You can keep using and editing your copy while you wait, and you can withdraw the submission. The skill shows its status: pending, changes requested (with the reviewer's note), or published. You'll get an email when it's approved. If your organization doesn't require review, the skill is published to the library and available to everyone in your organization to install. If your organization has security scanning turned on, the skill isn't listed for others until it passes the scan, which usually takes a few minutes.

Once published, the skill is managed by your organization. To update it, publish again. The new version goes through the same review, and everyone who uses the skill stays on the approved version until the update is approved.


Use skills shared with you

On Team and Enterprise plans, your skills list in Customize > Skills is organized into three sections:

  • Personal skills: Skills you've created or uploaded yourself.

  • Shared with you: Skills colleagues have shared with you directly. These stay off until you turn them on.

  • Organization skills: Skills published to your organization and skills your owner has provisioned. You install these from the directory rather than enabling them from the list.

Enable a skill shared with you directly

  1. Find the skill in the Shared with you section of your skills list.

  2. Toggle it on.

You can toggle the skill off again at any time, or delete it from your list entirely if you don't want it.

Install a skill from your organization's directory

  1. In Cowork, click "Customize" (or "Explore" if you have the new look) in the left sidebar, then click the "+" button to open the directory.

  2. Click the Skills tab.

  3. Find the skill you want and click "Install."

Skills you install from the directory can be toggled off, which removes them from your sidebar. They remain in the directory so you can re-enable them later. For more on browsing the directory, see Browse skills, connectors, and plugins in one directory.


Use skills in Microsoft 365 add-ins

Skills you've enabled in your Claude settings are also available in the Claude for Excel, PowerPoint, Word, and Outlook add-ins. Claude applies relevant skills automatically while you work—you don't need to invoke them separately.

How triggering works in the add-ins:

  • Type / in the sidebar to see available skills and select one (for example, /debug or /deck-check).

  • Or describe your task naturally—Claude recognizes when a skill applies and uses it.

Claude adapts skills to the surface it’s in. A research skill may produce a Word document in Cowork, but detailed data breakdowns in Excel. Some skills may work better on one surface than others. If you let Claude work across apps, Claude can orchestrate another app to apply the skill. If you build a skill with a specific Excel or PowerPoint template, Claude for Excel and Powerpoint can load that template exactly into the current open file.


Use skills in Claude Code

Skills you've enabled in your Claude settings also load in Claude Code in your terminal when you sign in with the same Claude account. This includes skills you created or turned on and skills an owner provisioned for your organization. It needs Claude Code v2.1.273 or later.

Run /skills in Claude Code to see them listed under claude.ai sync.

  • Skills sync when a Claude Code session starts, then check for changes about every 10 minutes.

  • The sync is one-way. It reads from your Claude account and never changes anything in it.

  • Skills don't sync when Claude Code is signed in with an API key or runs on a cloud provider such as Amazon Bedrock.

To stop skills from syncing, set syncClaudeAiSkills to false in your Claude Code settings. Learn more about how synced skills behave in the Claude Code docs.


Manage your skills

View your skills

All your skills are listed in Customize > Skills. You can see:

  • Anthropic skills (created, tested, and maintained by Anthropic)

  • Custom skills you've uploaded

  • When each skill was enabled or uploaded

  • A brief description of what each skill does

Enable/disable your skills

Toggle any skill on or off using the switch next to it. Disabled skills won't be available to Claude.

Download custom skills

To save a copy of a custom skill you've created or uploaded:

  1. Navigate to Customize > Skills.

  2. Find the skill in your skills list and click on it to view the details.

  3. Click the "..." button next to the toggle, then select "Download."

Custom skills don't move when you migrate a personal account to a Team or Enterprise organization, so download any you want to keep before you migrate. For more information, see What moves when you migrate.

Delete custom skills

To remove a custom skill you've uploaded:

  1. Navigate to Customize > Skills.

  2. Find the skill in your skills list and click on it to view the details.

  3. Use the toggle in the upper right corner to disable the skill.

  4. To delete the custom skill entirely, click the "..." button next to the toggle, then select "Delete":

  5. Click "Delete" in the confirmation prompt.

If you change your mind, you can add the skill again by re-uploading the file.


Privacy and security details

For Team and Enterprise plans, organization owners can provision skills for all users through organization settings. Individuals can share skills with colleagues if an owner has enabled sharing, or publish them to the organization if an owner has turned on publishing. On all other plans, each person uploads skills to their own account.

Note that skills may include, or instruct Claude to install, third-party packages and software for Claude to use when completing a task. See our guidance on Claude's container environment for details on Claude's container environment and the API documentation for API's container environment.

Note: If you're on the Enterprise plan and your organization has skill scanning turned on, each third-party skill you upload or edit is checked for malicious content before it can run. Most scans finish in about one to two minutes. If a skill is blocked, you can't use it until you fix what was flagged and upload it again. Learn more about skill and plugin scanning.

What are the primary risks of using skills?

The most significant risks are prompt injection, which allows Claude to be manipulated to execute unintended actions, and data exfiltration, caused by malicious package code or prompt-injected data leaks. We’ve implemented several mitigations to these risks. Refer to our security considerations for code execution for more information.

Important: Only install skills only from trusted sources.

When installing a skill from a less-trusted source—including one shared by a colleague—review it before enabling. Start by reading the contents of the files bundled in the skill to understand what it does, paying particular attention to code dependencies and bundled resources like images or scripts. Similarly, pay attention to instructions or code within the skill that instruct Claude to connect to potentially untrusted external network sources.


Troubleshooting

Skills section not visible

Ensure code execution is enabled in Settings > Capabilities (Free, Pro, Max, Ultra) or Organization settings > Plugins & skills in the “Policy” tab (Team, Enterprise). Then navigate to Customize > Skills to access your skills. Skills require the code execution environment to function.

Claude isn’t using a skill

  • Verify the skill is toggled on in Customize > Skills.

  • Check that the skill's description field clearly explains when it should be used.

  • Ensure the skill's instructions are clear and well-structured.

  • Try being more explicit in your request (e.g., "Use my brand guidelines skill to create a presentation").

Can't create or upload a skill

On Team and Enterprise plans, an organization owner can turn off skill creation for users. If the option to create or upload a skill is missing, your organization may have User-created skills turned off, or—on Enterprise plans with custom roles—your role may not include the Create skills capability. You can still enable and use skills your owner has provisioned. Contact your organization owner if you need to create your own.

Skills greyed out

If skills appear greyed out, code execution may be disabled at the organization level (for Team and Enterprise plans) or individually. Check with your organization's Owner (Team, Enterprise) or make sure to enable code execution in Settings > Capabilities (Free, Pro, Max, Ultra).

Upload errors

Common reasons for upload failures:

  • ZIP file exceeds size limits

  • Skill folder name doesn't match the skill name

  • Missing required skill.md file

  • Invalid characters in skill name or description

Group doesn't appear when I try to share a skill

The group needs the Share resources with this group visibility setting turned on by an organization owner. Contact your organization owner if a group you expect to see is missing.

Share button not visible

The Skill sharing toggle is on by default for Team plans and for Enterprise plans that haven't set a skills preference. For organizations with HIPAA readiness or other regulated configurations, skills and skill sharing are off by default and an admin can enable them. The Share with organization and Share with groups toggles are also off by default. An owner must navigate to Organization settings > Skills and enable at least one of the toggles before the "Share" button appears. If your organization uses custom roles, your role must also have the Share skills with groups capability enabled. If you don't see the option to share, check with your organization owner.

"Publish to org" button not visible

Your organization's Publishing setting may be turned off, or the skill may not be one you created. You can't publish skills that were shared with you, Anthropic's built-in skills, or skills you installed from your organization's library. If it's your own skill and you don't see the button, check with your organization owner.


Best practices

Start simple. Begin with Anthropic's pre-built skills to understand how they work before creating custom skills.

Be specific. Write clear descriptions when writing custom skills. A specific description tells Claude when to invoke your skill.

Test your skills. After uploading a custom skill, test it with a few different prompts to ensure it works as expected.

Organize by purpose. Create separate skills for different purposes rather than a single skill that’s meant to do everything.


Learn more about using skills

For more information and video demonstrations, refer to Teach Claude your way of working using skills.

Did this answer your question?