Skip to main content

How to create custom skills

Skills are available for users on Free, Pro, Max, Ultra, Team, and Enterprise plans. This feature requires code execution to be enabled. Skills are also available in beta for Claude Code users and for all API users using the code execution tool.

Custom skills let you enhance Claude with specialized knowledge and workflows specific to your organization or personal work style. This article explains how to create, structure, and test your own skills.

Skills can be as simple as a few lines of instructions or as complex as multi-file packages with executable code. The best skills:

  • Solve a specific, repeatable task

  • Have clear instructions that Claude can follow

  • Include examples when helpful

  • Define when they should be used

  • Are focused on one workflow rather than trying to do everything


Record a skill

Recording a skill is available on Pro, Max, Ultra, and Team plans, in Cowork in Claude for Mac. It isn't available in chat, on Windows, or on Free and Enterprise plans.

Instead of writing a skill by hand, you can record yourself doing a task and let Claude build the skill from what it observes. You send Claude a video of your screen, clicks, typing, and voice, and Claude proposes a skill for you to review before you save it.

Before you record

  1. Update to the latest version of Claude for Mac.

  2. Grant the macOS permissions Claude asks for the first time you record: Accessibility for mouse and keyboard tracking, and Screen recording for screen visibility. macOS may ask you to restart Claude.

  3. Close any files, apps, or conversations you don't want captured.

Warning: Don't type passwords or secrets, or display sensitive information or private conversations while recording. Everything on your screen is captured for the length of the session, along with anything you say.

Record your workflow

  1. Open Cowork in Claude for Mac.

  2. Start a recording one of two ways:

    1. Click the "+" button in the composer, then select "Record a skill."

    2. Go to your skills, click "Add," then select "Record your screen."

  3. Click "Start recording." To narrate as you work, leave the microphone on. Use the microphone control to mute it or choose a different input.

  4. Do the task the way you normally would. The capture bar shows that recording is in progress and counts the steps it's captured.

  5. Click "Done" when you're finished, or "Discard" to throw the recording away without creating anything.

A recording can run for about 10 minutes. A countdown appears in the capture bar when you have about a minute left. When it reaches zero, recording stops and everything you've captured up to that point is sent to Claude, the same as if you'd clicked "Done."

Tip: Talk through what you're doing while you record. Narration gives Claude context it can't get from your screen alone, like why you skip a step or how you choose between two options.

What happens after you click Done

Claude starts a Cowork task and reviews the recording, then proposes a skill. Depending on what it finds, you'll see one of two things:

  • A new skill, marked NEW on the proposal card. Click "Save" to keep it, or "Dismiss" to discard the proposal.

  • An update to an existing skill. If the recording overlaps a skill you already have, Claude proposes changes to that skill instead. The card shows which skill the proposal is based on. Click "Update" to apply the changes, or "Dismiss" to discard them.

Expand Content on the proposal card to read the skill before you decide.

Skills you save from a recording appear in your skills list and work like any other skill. You can edit them, share them, and delete them on the same terms.

What's kept from a recording

The video and audio from your recording aren't retained. After you send your recording to Claude, Claude reviews the recording to build the skill. What's saved afterward is a set of screenshots from the session, which you can view by expanding the Recorded demonstration step in the task.

Because those screenshots live in the Cowork task, deleting the task removes them. See Get started with Claude Cowork for how task deletion and retention work.


Create a skill.md file

Every skill consists of a directory containing at minimum a skill.md file, which is the core of the skill. This file must start with a YAML frontmatter to hold name and description fields, which are required metadata. It can also contain additional metadata, instructions for Claude or reference files, executable scripts, or tools.

Required metadata fields

name: A human-friendly name for your skill (64 characters maximum)

  • Example: Brand Guidelines

description: A clear description of what the skill does and when to use it.

  • This is critical—Claude uses this to determine when to invoke your skill (1,024 characters maximum).

  • Example: Apply Acme Corp brand guidelines to presentations and documents, including official colors, fonts, and logo usage.

Optional metadata fields

dependencies: Software packages required by your skill.

  • Example: python>=3.8, pandas>=1.5.0

The metadata in the skill.md file serves as the first level of a progressive disclosure system, providing just enough information for Claude to know when the skill should be used without having to load all of the content.

Markdown body

The markdown body is the second level of detail after the metadata, so Claude will access this if needed after reading the metadata. Depending on your task, Claude can access the skill.md file and use the skill.

Example skill.md

Brand guidelines skill

## Metadata
name: Brand Guidelines
description: Apply Acme Corp brand guidelines to all presentations and documents

## Overview
This skill provides Acme Corp's official brand guidelines for creating consistent, professional materials. When creating presentations, documents, or marketing materials, apply these standards to ensure all outputs match Acme's visual identity. Claude should reference these guidelines whenever creating external-facing materials or documents that represent Acme Corp.

## Brand Colors

Our official brand colors are:
- Primary: #FF6B35 (Coral)
- Secondary: #004E89 (Navy Blue)
- Accent: #F7B801 (Gold)
- Neutral: #2E2E2E (Charcoal)

## Typography

Headers: Montserrat Bold
Body text: Open Sans Regular
Size guidelines:
- H1: 32pt
- H2: 24pt
- Body: 11pt

## Logo Usage

Always use the full-color logo on light backgrounds. Use the white logo on dark backgrounds. Maintain minimum spacing of 0.5 inches around the logo.

## When to Apply

Apply these guidelines whenever creating:
- PowerPoint presentations
- Word documents for external sharing
- Marketing materials
- Reports for clients

## Resources

See the resources folder for logo files and font downloads.

Add resources

If you have too much information to add to a single skill.md file (e.g., sections that only apply to specific scenarios), you can add more content by adding files within your skill directory. For example, add a REFERENCE.md file containing supplemental and reference information to your skill directory. Referencing it in skill.md will help Claude decide if it needs to access that resource when executing the skill.

Add scripts

For more advanced skills, attach executable code files to skill.md, allowing Claude to run code. For example, our document skills use the following programming languages and packages:

  • Python (pandas, numpy, matplotlib)

  • JavaScript/Node.js

  • Packages to help with file editing

  • Visualization tools

Note: Claude and Claude Code can install packages from standard repositories (Python PyPI, JavaScript npm) when loading skills. It’s not possible to install additional packages at runtime with API Skills—all dependencies must be pre-installed in the container.


Package your skill

Once your skill folder is complete:

  1. Ensure the folder name matches your skill's name.

  2. Create a ZIP file of the folder.

  3. The ZIP should contain the skill folder as its root (not a subfolder).

Correct structure:

my-skill.zip

└── my-skill/

├── skill.md

└── resources/

Incorrect structure:

my-skill.zip

└── (files directly in ZIP root)


Test your skill

Before uploading

  1. Review your skill.md for clarity.

  2. Check that the description accurately reflects when Claude should use the skill.

  3. Verify all referenced files exist in the correct locations.

  4. Test with example prompts to ensure Claude invokes it appropriately.

After uploading to Claude

  1. Enable the skill in your skills list.

  2. Try several different prompts that should trigger it.

  3. Review Claude's thinking to confirm it's loading the skill.

  4. Iterate on the description if Claude isn't using it when expected.

When you're iterating on a skill with Claude in chat, you can edit the skill files directly where they open beside the conversation. Highlight the text you want changed, click "Edit with Claude," and type your request. For skills with multiple files, leave edit requests across the files and send them together, and Claude applies them in one pass. Learn more about editing artifacts.

Note for Team and Enterprise plans: To make a skill available to all users in your organization, see Provision and manage skills for your organization.


Best practices

Keep it focused: Create separate skills for different workflows. Multiple focused skills compose better than one large skill.

Write clear descriptions: Claude uses descriptions to decide when to invoke your skill. Be specific about when it applies.

Start simple: Begin with basic instructions in Markdown before adding complex scripts. You can always expand on the skill later.

Use examples: Include example inputs and outputs in your skill.md file to help Claude understand what success looks like.

Test incrementally: Test after each significant change rather than building a complex skill all at once.

Skills can build on each other: While skills can't explicitly reference other skills, Claude can use multiple skills together automatically. This composability is one of the most powerful parts of the skills feature.

Review the open Agent Skills specification: Follow the guidelines at agentskills.io, so skills you create can work across platforms that adopt the standard.

For a more in-depth guide to skill creation, refer to Skill authoring best practices in our Claude Docs.


Security considerations

  • Exercise caution when adding scripts to your skill.md file.

  • Don't hardcode sensitive information (API keys, passwords).

  • Review any skills you download before enabling them.

  • Use appropriate MCP connections for external service access.


Example skills to reference

Visit our repository on GitHub for example skills you can use as templates: https://github.com/anthropics/skills/tree/main/skills.

Did this answer your question?