Skip to main content

Set up the Microsoft 365 connector

This article walks admins through enabling the Microsoft 365 connector for their organization in Claude—including granting Microsoft Entra consent, restricting access, and managing permissions. Once setup is complete, people in your tenant can connect Microsoft 365 to their own Claude accounts to search across SharePoint, OneDrive, Outlook, and Teams from Claude. You can also enable write tools, which let Claude send email, manage calendar events, create and update files, and send Teams messages on a member's behalf.

The Microsoft 365 connector is available on all Claude plans: Free, Pro, Max, Ultra, Team, and Enterprise.

For end-user instructions on connecting and using Microsoft 365 once setup is complete, see Connect to Microsoft 365.

Important: This article covers work and school accounts, which require a Microsoft Entra tenant. Personal Microsoft accounts need no admin setup and aren't shown on Team and Enterprise plans. Learn more in Connect to Microsoft 365.


Setup overview

Two things need to happen before anyone in your organization can connect Microsoft 365, plus an optional third step if you want to enable write tools:

  1. On Team and Enterprise plans: A Claude organization owner enables the Microsoft 365 connector for the organization.

  2. In every tenant: A Microsoft Entra Global Administrator grants a one-time consent that authorizes the integration for your tenant.

  3. To enable write tools: A Microsoft Entra administrator consents to the updated permission set, and you enable write tools for your organization. See Enable write tools below.

After completing these steps, members can connect Microsoft 365 to their own Claude accounts following the steps in Connect to Microsoft 365.

Enable the connector for your organization

This step applies to Team and Enterprise plans only. On Free, Pro, Max, and Ultra plans, skip to the next section.

  1. Sign in to Claude.

  2. Click “+ Add” at the top of the page, then “All available.”

  3. Find Microsoft 365 and click “Add to your team.”

Grant Microsoft Entra admin consent

A Microsoft Entra Global Administrator in your tenant needs to authorize the integration before anyone can connect. There are two ways to do this.

Option 1: Consent through Claude

If your Microsoft Entra Global Administrator has a Claude account, they can grant consent during the standard connection flow:

  1. Find Microsoft 365 and click “Connect.”

  2. Choose “Work or school account,” if you're asked.

  3. Authenticate with Microsoft 365 credentials.

  4. Review and accept the requested permissions, checking the box to grant access on behalf of the whole organization.

After this, other people in the same Entra tenant can connect by following the standard end-user steps. They won't see the consent prompt—they'll just authenticate and start using the integration.

Option 2: Manual setup in Microsoft Entra ID

Use this path if your Microsoft Entra Global Administrator doesn't have a Claude account, or if you need to troubleshoot the app install and permissions setup. You can add the connector apps and grant admin consent directly in Microsoft Entra ID.

This process adds two service principals to your tenant. Each principal establishes a service-level identity for one of the two M365 MCP for Claude app registrations, allowing them to access and interact with your organization's data and resources via the Microsoft Graph API.

1. Add the service principals

Using Microsoft Graph Explorer, add both required service principals:

M365 MCP Client for Claude:

POST https://graph.microsoft.com/v1.0/servicePrincipals
{"appId":"08ad6f98-a4f8-4635-bb8d-f1a3044760f0"}

M365 MCP Server for Claude:

POST https://graph.microsoft.com/v1.0/servicePrincipals
{"appId":"07c030f6-5743-41b7-ba00-0a6e85f37c17"}

2. Grant admin consent

Construct and visit the following URLs in your browser, replacing {your-tenant-id} with your organization's tenant ID.

M365 MCP Client for Claude:

https://login.microsoftonline.com/{your-tenant-id}/adminconsent?client_id=08ad6f98-a4f8-4635-bb8d-f1a3044760f0

M365 MCP Server for Claude:

https://login.microsoftonline.com/{your-tenant-id}/adminconsent?client_id=07c030f6-5743-41b7-ba00-0a6e85f37c17

When you visit each URL, you'll be prompted to consent to the delegated permissions required by the integration on behalf of your organization.

3. Finish setup

  • Team and Enterprise plans: A Claude organization Owner needs to enable the connector in Organization settings > Connectors. Then members can connect individually.

  • Free, Pro, Max, and Ultra plans: Members can connect by navigating to Customize > Connectors, finding Microsoft 365, and clicking “Connect.” They choose “Work or school account,” if they're asked.

Restrict who can use the connector

To limit which people in your tenant can authenticate to Microsoft 365 through Claude:

  1. Go to the Microsoft Entra admin center at entra.microsoft.com.

  2. Navigate to the M365 MCP Server for Claude enterprise application.

  3. Go to Properties and set Assignment required? to “Yes.”

  4. Under Users and groups, add the specific users or groups who should have access.

  5. Repeat the same steps for the M365 MCP Client for Claude enterprise application.

Both components need to be restricted to the same set of authorized people.

Restrict which permissions the connector can use

To limit which types of resources the integration can access, selectively revoke permissions from the default set of authorized scopes. This requires Microsoft Entra admin access.

  1. As a Microsoft Entra admin, go to entra.microsoft.com.

  2. Select “Enterprise Applications.”

  3. Next to the search box, remove the application type filter.

  4. Search for and click “M365 MCP Server for Claude.”

  5. Go to Permissions.

  6. Under the Admin consent tab and in the Microsoft Graph list of permissions, select the permission you would like to revoke and click the “…” button.

  7. Select “Revoke permission” and confirm with “Yes, revoke.”

Once revoked, attempts to access a resource with that permission will return a "Failed to call tool" error.

Note: Some Microsoft Graph permissions overlap, so revoking one doesn’t always remove the access. For example, Files.Read.All also covers files stored in SharePoint. For which permissions to revoke, see Granular permission revocation under Restrict access in the Microsoft 365 connector security guide.

Members can also individually turn off specific tools in their own Microsoft 365 settings to prevent Claude from trying to access a tool for which the permission has been revoked.

To restore a revoked permission, follow the steps to grant admin consent described in Option 2: Manual setup in Microsoft Entra ID. This adds back every permission the connector requests, including the write permissions, so revoke again any you still want removed.


Enable write tools

Write tools let Claude send email, manage drafts and calendar events, update mailbox settings, and create and update files in OneDrive and SharePoint, and send messages in Microsoft Teams. Read and search tools work the same whether or not write tools are enabled.

1. Re-consent to the updated permissions

The connector's permission set now includes additional Microsoft Graph scopes to support write tools. If your tenant consented before write tools or the Teams write tools launched, a Microsoft Entra Global Administrator needs to review and approve the updated permission set before write tools activate. Review and approve the updated permissions for the connector in your tenant's Enterprise Applications consent flow.

2. Enable write tools for your organization

Go to Organization settings > Connectors, find “Microsoft 365,” and choose a setting for each write tool: Always allow, Needs approval, or Blocked. Your changes apply as soon as you save. Enterprise plans can enable write tools for a subset of users through custom roles.

For Microsoft Teams specifically, set each Teams write tool individually: the send, post, and reply tools can be set to Needs approval or Blocked (members confirm each send), and starting a new chat can also be set to Always allow. If your organization added the Microsoft 365 connector for the first time after November 9, 2026, the send, post, and reply tools can also be set to Always allow, and members can then choose Always allow for them. Removing the connector and adding it again usually keeps your organization's original install date.

If you see a notice about these tools, you can set them to Always allow now in Review write tools, in Review tool restrictions, or on the Tools tab. The limit ends right away for each tool you set to Always allow, and members can then choose Always allow for it. Some members may have chosen Always allow for that tool in the past. That earlier choice can take effect right away, so Claude can stop asking them. Outside "Automatically approve" mode, Claude asks everyone else by default until they choose it.

If you have more than one Microsoft 365 connector, save the tool on each one. An Always allow saved before November 9, 2026 doesn't end the limit until you save it again. For the rest of these tools, members must still approve each use until the limit is removed on or after December 9, 2026. Any of these tools you haven't set by then will change to Needs approval, unless the whole connector is set to Blocked.

Changes you save apply right away. A tool set to Always allow turns on right away if it was blocked by default. With Always allow, Claude may use a tool without asking anyone first, including in "Automatically approve" mode and in some scheduled tasks, such as a cloud scheduled task set to "Automatically approve" or a Claude Code routine. Scheduled tasks can lose access to tools on Needs approval. In Cowork, members can choose Always allow for write tools only when the organization setting Allow “Always allow” for connector tools is on.

Setting a connector's default restriction to No restriction doesn't turn on a tool that is blocked by default.

Organizations that have enabled HIPAA aren't part of these changes to default blocks and limits: they don't get a notice, and neither setting Always allow nor adding the connector for the first time ends this limit.

If your Team or Enterprise organization added the connector before November 9, 2026, two limits apply until at least December 9, 2026:

  • If your organization was using the connector before write tools or the Teams write tools launched, some write tools are blocked by default until at least December 9, 2026. To turn them on sooner, go to Organization settings > Connectors, find "Microsoft 365," and choose a setting for each tool. On or after December 9, 2026, any tool that is still blocked by default will be set to Needs approval, unless the whole connector is set to Blocked. If one of these tools is among the 11 Outlook, Calendar, and Teams tools with a limit that Anthropic will remove on or after that date, you can set it to Always allow now. It turns on right away. Once it's saved on each of your Microsoft 365 connectors, the limit ends for that tool, and members can choose Always allow for it. Claude may then use it without asking anyone first, including in “Automatically approve” mode and in some scheduled tasks, such as a cloud scheduled task set to “Automatically approve” or a Claude Code routine. Scheduled tasks can lose access to tools on Needs approval. Organizations that have enabled HIPAA aren't part of these changes to default blocks and limits. Enterprise plans can enable write tools for a subset of users through custom roles.

  • Users can't choose Always allow for 11 tools, so in chat and Cowork, they confirm each use. These are the tools that send email or Teams messages, create, change, delete, or respond to calendar events, or set automatic replies. Starting a new Teams chat is not one of them and can be set to Always allow.

Both limits end on or after December 9, 2026. See Coming on or after December 9, 2026: changes to write tools below.

3. Verify

Once enabled, ask Claude to perform a low-risk write action, such as "Draft an email to myself, but don't send it," to confirm write tools are active.

Note: Emails Claude sends include an attribution header identifying them as agent-initiated. File writes, calendar writes, and Teams messages aren't currently tagged. When Claude creates or updates a calendar event, Microsoft 365 automatically sends attendees an invitation or update notice. Attachments aren’t supported in write tools, so sending, forwarding, and drafting all reject messages with attachments. Write tools are also subject to per-user limits on writes, sends, and recipients.

Coming on or after December 9, 2026: changes to write tools

This applies to Team and Enterprise organizations that added the Microsoft 365 connector before November 9, 2026.

On or after December 9, 2026, Anthropic will remove a limit on 11 tools. Until then, in chat and Cowork, Claude asks users before every use of these tools.

The 11 tools:

  • Outlook: send an email, forward an email, send a draft, set automatic replies

  • Calendar: create, change, delete, or respond to an event

  • Teams: send a chat message, post in a channel, reply in a channel

What you can do now:

  • Choose a setting for any write tool. Your changes apply as soon as you save.

  • If you see a notice about these tools, you can set them to Always allow now. Users must still approve each use until the limit is removed.

  • A blocked tool turns on right away when you set it to Always allow or Needs approval.

  • A cloud scheduled task set to Automatically approve, or a Claude Code routine, can use a tool set to Always allow without asking anyone. Scheduled tasks can lose access to tools on Needs approval.

When the limit is removed:

  • Any of the 11 tools you have not set individually will be set to Needs approval, even if the connector's default restriction is No restriction.

  • Settings you have saved are kept. A tool you set to Blocked stays Blocked.

  • Users can choose Always allow for one of these tools only if you set that tool to Always allow. In Cowork, Allow "Always allow" for connector tools must also be on. It is off by default.

  • Write tools that are still blocked by default, and that you have not changed, will be turned on and set to Needs approval. To keep a tool off, set it to Blocked.

  • If you have set the whole connector to Blocked, its tools stay blocked.

Removing the connector and adding it again doesn't remove the limit. Organizations that add the connector for the first time after November 9, 2026 don't have it.


Permissions reference

The Microsoft 365 connector uses delegated permissions, meaning Claude acts on behalf of each individual user and can only access data that user already has permission to view in Microsoft 365. Permissions are read-only by default. Claude can only send, create, or update content if you enable write tools.

During authentication, the integration requests the following permissions:

Basic access

  • User.Read: Sign in and read user profile

  • openid: Sign in with organizational account

  • offline_access: Maintain access to data

  • email: View email address

  • profile: View basic profile information

Email (Outlook)

  • Mail.Read: Read email messages

  • Mail.ReadBasic: Read email metadata (sender, subject, date)

  • Mail.Read.Shared: Read emails in mailboxes the user has access to

    • Note: Shared mailbox access is included through the Mail.Read.Shared permission. Users can search shared mailboxes they have delegate access to in Microsoft 365, including full access and folder-level delegation. No setup is needed beyond standard admin consent and the delegate permissions already configured in Microsoft 365.

  • MailboxFolder.Read: Read mailbox folder structure

  • MailboxItem.Read: Read items in mailbox

  • MailboxSettings.Read: Read mailbox settings, like the user's timezone

Note: Email search covers each user's primary mailbox, including its Archive folder, and any shared mailboxes they can access. It doesn't cover the separate Online Archive mailbox (also called the In-Place Archive), so messages that a retention policy has moved there won't appear in results.

Calendar

  • Calendars.Read: Read calendar events

  • Calendars.Read.Shared: Read calendars shared with the user

Teams chat

  • Chat.Read: Read Teams chat messages

  • Chat.ReadBasic: Read Teams chat metadata

  • ChatMember.Read: Read information about chat participants

  • ChatMessage.Read: Read Teams chat messages

Teams channels

  • Team.ReadBasic.All: Read the names and descriptions of teams

  • Channel.ReadBasic.All: Read channel names and descriptions

  • ChannelMessage.Read.All: Read channel messages

Meetings

  • OnlineMeetings.Read: Read online meetings

  • OnlineMeetingTranscript.Read.All: Read meeting transcripts

Note: By default, Microsoft doesn't let apps access Teams meeting transcripts, whatever permissions they've been granted. To let Claude read transcripts, have a Teams admin go to Meetings > Meeting settings in the Teams admin center and turn on Microsoft Graph access under Transcript API access. To include speaker attribution, select “Configure” and turn on Include speaker attribution, which is also off by default. Learn more in Microsoft's guide to transcript API access.

Files (OneDrive and SharePoint)

  • Files.Read: Read user files

  • Files.Read.All: Read all files the user can access

  • Sites.Read.All: Read items in SharePoint sites

Write permissions

The following permissions support write tools and are included in the updated consent set:

  • Mail.Send: Send and forward email

  • Mail.ReadWrite: Create, update, and delete drafts; move and label messages

  • Calendars.ReadWrite: Create, update, delete, and respond to calendar events

  • Files.ReadWrite.All: Create, update, and delete files and folders in OneDrive and SharePoint. Deleted items go to the recycle bin.

  • MailboxSettings.ReadWrite: Manage categories, inbox rules, and automatic replies

  • ChatMessage.Send: Send a Teams chat message on the user's behalf

  • ChannelMessage.Send: Post or reply in a Teams channel

  • Chat.Create: Start a new chat on the user’s behalf

User directory

  • User.ReadBasic.All: Read basic profile information for all users in the organization

  • People.Read: Find people in the organization, for example to start a chat with them

The Microsoft 365 connector searches SharePoint across the entire tenant using the permissions of the user. Site-specific search restriction isn't supported.

Privacy and security

  • Permission inheritance: Claude mirrors each user's existing Microsoft 365 permissions. Members can't access anything through Claude that they couldn't already see directly in Microsoft 365.

  • Sensitivity labels (Enterprise plans): Owners and Primary Owners can choose Microsoft Purview sensitivity labels to block. Learn more in Block files and email from Claude by sensitivity label.

  • On your request. Claude accesses Microsoft 365 when you ask, or when a scheduled task you set up needs it.

  • Revocable access: Members can disconnect their own integration through Customize > Connectors. Team and Enterprise plan Owners can also remove the connector for the entire organization in Organization settings > Connectors.

For more detail, see the Microsoft 365 connector security guide.


Troubleshooting

A member can't authenticate

  1. Confirm their account is tied to a Microsoft Entra tenant, not a personal Microsoft account.

  2. Confirm their Microsoft 365 license is active.

  3. Confirm admin consent has been granted using Option 1 or Option 2 above.

  4. Check whether a Conditional Access policy in your tenant is blocking the connection. See below: Conditional Access is blocking the connection.

Members are seeing "Failed to call tool" errors

A permission may have been selectively revoked in Microsoft Entra. Members can turn off the corresponding tool in their Microsoft 365 settings to suppress the error, or you can restore the permission by repeating the admin consent steps in Option 2: Manual setup in Microsoft Entra ID.

A Teams tool returns a 403 “Missing scope” error

The connector’s permission set now includes Team.ReadBasic.All, which Claude needs to list the teams a user belongs to. If your tenant consented before this permission was added, Teams tools that rely on it return a 403 “Missing scope” error. To fix it, have a Microsoft Entra Global Administrator repeat the admin consent steps in Option 2: Manual setup in Microsoft Entra ID. Connecting again through Claude doesn’t show the consent screen once your tenant has approved the connector, so it doesn’t add the permission.

Note: Repeating admin consent grants the connector’s full current permission set, including the write permissions. If you revoked any write permissions on purpose, revoke them again afterward.

Write tools aren't appearing for members

  1. Confirm a Microsoft Entra administrator has consented to the updated permission set that includes write scopes.

  2. Confirm write tools are enabled in the Microsoft 365 connector configuration, or that the member is covered by a role-based access policy that grants them.

  3. Have the member disconnect and reconnect Microsoft 365 in Customize > Connectors.

Claude doesn’t find files that SharePoint search finds

This only applies when SharePoint’s own search finds a file and Claude doesn’t. When Claude searches SharePoint and OneDrive files, it adds isDocument=true to every query, so it only finds files that your tenant’s search index marks as documents. If the index doesn’t mark some files, Claude won’t find them, and no error is shown.

To check whether this is the cause:

  1. Sign in to Graph Explorer as a user who can open a missing file. Consent to Files.Read.All, if you’re asked.

  2. Run this search, replacing budget with a word from the missing file. Choose a word that few other files contain:

    1. POST https://graph.microsoft.com/v1.0/search/query 
      {"requests":[{"entityTypes":["driveItem"],"query":{"queryString":"
      (budget)"},"size":100,"sortProperties":
      [{"name":"LastModifiedTime","isDescending":true}]}]}
  3. Run it again with the document filter added, using the same word:

    1. POST https://graph.microsoft.com/v1.0/search/query 
      {"requests":[{"entityTypes":["driveItem"],"query":{"queryString":"(budget) AND
      isDocument=true"},"size":100,"sortProperties":
      [{"name":"LastModifiedTime","isDescending":true}]}]}
  4. Compare the results:

    1. If a Word, Excel, PowerPoint, or PDF file you expected appears only in the first search, your search index isn’t marking it as a document. Open a case with Microsoft Support and share both searches.

    2. If the file doesn’t appear in either search, this isn’t the cause.

Claude can't open a file or email, or leaves email out of a list

If your organization blocks sensitivity labels (Enterprise plans), the connector refuses content with a blocked label, and content whose label it can't determine, such as a password-protected file. Mail folder lists leave these emails out. Members can still open the content in Microsoft 365. An Owner or Primary Owner can check which labels are blocked in Organization settings > Data and privacy under Blocked sensitivity labels.

Conditional Access is blocking the connection

This section covers the Microsoft 365 connector. An ofid_ code from another connector doesn't by itself mean Conditional Access is blocking it.

A Conditional Access block shows up in one of three ways:

  • A user sees "Authorization with the MCP server failed" and a reference code starting with ofid_ when they try to connect. Our Support team can look up that code.

  • A member who is already connected gets an error when Claude uses a Microsoft 365 tool. The error includes an AADSTS code, a note that the request was blocked by a Conditional Access policy, and the Trace ID and Correlation ID you can search for in Entra.

  • Members are asked to reconnect Microsoft 365 on a regular cycle, much more often than the normal 90-day expiry. This usually means a sign-in frequency policy.

Connecting Microsoft 365 involves more than the sign-in the member sees. After the member signs in to Microsoft in their browser, Claude's servers exchange that sign-in for access tokens, and later exchange those tokens for Microsoft 365 access on the member's behalf. In our testing, Entra evaluates your Conditional Access policies against these server-side requests as coming from Anthropic’s outbound IP addresses. They identify the member and carry the device recorded when the member connected, not the member's current device or network. So a policy can pass the member's own sign-in and still block the connection a moment later, or block it days later. Learn more about Anthropic’s outbound IP addresses

Find the policy that's blocking the connection

  1. In the Microsoft Entra admin center, go to Sign-in logs and open the User sign-ins (non-interactive) tab. The member's own sign-in appears on the interactive tab and usually shows as successful, so the block is rarely there.

  2. Filter by the affected member. The blocked requests can appear under either M365 MCP Server for Claude or M365 MCP Client for Claude, so filtering by member is more reliable than filtering by application. Don't filter by resource, which hides some of the rows.

  3. Open the failed entry and select the Conditional Access tab. It names the policy that blocked the request.

The error code tells you what kind of policy it is:

  • AADSTS70043: a sign-in frequency policy. See the next section.

  • AADSTS53003: a policy set to block access. The Conditional Access tab tells you which one. If it's based on location, see the next section.

  • AADSTS50076: a policy required multi-factor authentication on a server-side request. Disconnecting and reconnecting Microsoft 365 clears it. If it keeps happening, see the Microsoft 365 connector security guide.

  • AADSTS50158: a policy required an external security check, such as a third-party MFA provider or terms of use. The Conditional Access tab can show which policy required it.

  • AADSTS53000: a policy requires a compliant device. The similar code AADSTS530003 means a policy requires a managed device. In both cases the member needs to reconnect from a device that meets the policy. Learn more in the Microsoft 365 connector security guide.

Exclude Anthropic’s IP ranges from sign-in frequency and location policies

Because the server-side requests come from Anthropic’s IP ranges, a policy that limits sign-ins to your own network, or that enforces a sign-in frequency, blocks them for every member. Excluding the two Claude applications from the policy isn’t enough on its own. We recommend excluding Anthropic’s IP ranges from the policy as well.

Note: Don't use this exclusion for a device compliance policy. The server-side requests carry the device recorded when the member connected, so a device policy still applies to them, and excluding Anthropic’s IP ranges would turn the device check off for the connector. Members blocked by a device policy need to reconnect from a device that meets it. Learn more in the Microsoft 365 connector security guide.

If the policy that blocked the request is a sign-in frequency or location policy:

  1. In the Microsoft Entra admin center, go to Conditional Access > Named locations and create an IP range location. Add every current IPv4 range, in full, from Anthropic’s Outbound IP addresses list. Leave Mark as trusted location unchecked so the exclusion doesn’t affect other policies that use trusted locations. If Anthropic adds a range to that list, add it to this location too.

  2. Open the policy that blocked the request and go to Conditions > Locations > Exclude.

  3. Add the named location you created. Keep any existing exclusions for the Claude applications in place.

  4. Save the policy and wait a few minutes for the change to apply.

  5. Have an affected member disconnect and reconnect Microsoft 365 in Customize > Connectors.

Note: Excluding the ranges lifts the policy for every request that comes from Anthropic's addresses, which means all Microsoft 365 connector activity for all of your members. For a sign-in frequency policy, this also means the connector's background requests are no longer subject to it, so a connection stays signed in until it expires after 90 days of inactivity. If you'd rather keep the periodic reconnects, leave the policy as it is. Members who are asked to reconnect can sign out of Microsoft in their browser, or use a private browsing window, before reconnecting. If you want to check the effect of a change before making it, clone the policy in report-only mode first.


Frequently asked questions

What happens if a member tries to connect before consent is granted?

They'll see an error message indicating that an administrator must grant app permissions before they can use the integration. The connection will fail until a Microsoft Entra Global Administrator approves the necessary permissions.

Can the Microsoft 365 connector be used with enterprise search?

Yes. When enterprise search is enabled, it can query Microsoft 365 alongside other connected services for unified search across Slack, Google Workspace, Microsoft 365, and more.

What file types can the connector read?

Claude reads Word, Excel, PowerPoint (including older .doc, .xls, and .ppt files), PDF, and plain-text formats such as .txt, .md, and .csv from SharePoint and OneDrive. Other formats, including OneNote, can't be read. For the full list, see Connect to Microsoft 365.

Can the integration modify Microsoft 365 data?

Only after an Entra admin grants write scopes. With write tools on, Claude can send email, manage drafts and calendar events, update mailbox settings, create and update files in OneDrive and SharePoint, and send messages in Microsoft Teams (post/reply in a channel, send a chat message, or start a new chat on the user's behalf), always within each member's existing Microsoft 365 permissions. Without them, the integration is read-only. Claude still can't change Teams settings or permissions, only send messages.

Did this answer your question?