Skip to main content

Enabling and using the desktop extension allowlist

The desktop extension allowlist is available for Owners and Primary Owners of Team and Enterprise plans.

This article introduces a desktop extension allowlist that Team and Enterprise plan Owners can use to manage their organization’s access to extensions.

How to enable the allowlist

Important: If you’ve previously configured Enterprise policy controls at the user-machine level, these will override the in-app allowlist. Ensure both isDesktopExtensionDirectoryEnabled and isDesktopExtensionEnabled are not set to "false" so the allowlist can populate the available registry. Refer to our desktop enterprise configuration documentation for more information.

The desktop extension allowlist is disabled by default, so an organization Owner will need to switch it on manually. Note that users will be able to access all desktop extensions in the registry until you enable the allowlist. To prevent this, ensure you activate the allowlist to block all desktop extensions by default, then add only the extensions your team needs access to.

To turn on the allowlist:

  1. Open Claude Desktop.

  2. Click your initials or name in the lower left corner.

  3. Navigate to Organization settings > Connectors.

  4. Switch to the "Desktop" tab.

  5. Toggle Allowlist on.

On the Enterprise plan, you can also choose "Block all desktop extensions" under the allowlist switch, which turns off installed extensions, even those on your list, and stops new installs. Learn more in Enterprise configuration for Claude Desktop.

What happens after enabling the allowlist?

Once the allowlist is enabled:

  • The Claude desktop app turns off any installed desktop extensions that aren't on the allowlist. The extensions stay installed, and users see a message that lists the ones that were turned off.

  • Users will no longer be able to install new desktop extensions that are not included within the allowlist.

  • Users can only download extensions from the sanctioned in-app registry; they can no longer drag or click to install MCPBs.

Note that the allowlist does not guard against individuals tampering with local MCP file contents after installation.

Consider completing the allowlist setup during off-hours to minimize disruption to existing users. If a user's installed extension is turned off while the allowlist is being configured, it turns back on after you add it to the allowlist. This happens the next time the Claude desktop app checks the allowlist, and the user doesn't need to reinstall it.

Only extensions installed from the in-app registry turn back on this way. An extension that a user installed from a file stays turned off, even if you upload the same file as a custom extension. In that case, the user needs to install the allowlisted copy from the registry.

Managing allowed extensions

After enabling the allowlist, you can choose which extensions to allow:

  1. Navigate to Organization settings > Connectors and select the “Desktop” tab.

  2. Click “Browse extensions” to view the list of available extensions.

  3. Select the extension you want to add.

  4. Click the “Add to your team” button.

  5. The extension will appear in your allowlist.

If you want to remove an extension from the allowlist, click the “...” button and “Remove from allowlist.”

Uploading custom extensions

You can also upload custom extensions to deploy across your organization via Organization settings > Connectors > Desktop.

Note: Ensure the name field in the manifest.json does not overlap with any existing MCPBs. All names for unique MCPBs / desktop extensions must be unique.

  1. Click “Add custom extension”

  2. This will open a filepicker; select the .mcpb file.

  3. The extension will appear under Custom team extensions.

  4. Click "...” then “Add to team” to add it to your allowlist and enable it for your team.

When you allowlist a custom extension, it's scoped to your specific organization and can't be used across other organizations. For more in-depth information about creating custom extensions with MCP Bundles (.mcpb), please refer to our desktop extension developer documentation.

Updating custom extensions

We’ve also introduced the ability to update previously-installed custom extensions to new versions without having to remove and reinstall them.

You can update a new MCPB version by making changes to manifest.json, ensuring the version field for the update candidate is incremented from the current uploaded version, and that you leave the name value unchanged. Changing the name will create a new custom desktop extension rather than uploading a new version. Then navigate to the custom upload pane, select "Upload new version" via the kebab menu, and upload the new file.

Did this answer your question?