Skip to main content

Deploy Claude Desktop for macOS

Updated over a month ago

Administrators on Team or Enterprise plans can deploy Claude Desktop automatically to manage installations and updates centrally. Claude Desktop installs to `/Applications` and updates automatically when new versions are released, unless disabled via enterprise policies.

Available installation formats

  • `.pkg` - Standard macOS installer package (recommended for enterprise)

  • `.dmg` - Drag-and-drop installation

Cowork requirements

Cowork will be installed automatically when you download and install Claude Desktop for macOS.

Download

The Universal build is compatible with both Intel and Apple Silicon machines and supports all Mac hardware.

Deploy via MDM

Upload the PKG to your MDM solution (Jamf, Kandji, Microsoft Intune) and deploy to target machines.

Configuration

To configure Claude Desktop settings such as auto-updates, extensions, and MCP servers, see the Enterprise Configuration article.

Troubleshooting

Users cannot update Claude Desktop

Claude Desktop can be installed to either the user's Applications folder or the system Applications folder, which affects update permissions.

  • `~/Applications` (user folder): Users can update without administrator privileges

  • `/Applications` (system folder): Users need administrator access and write permissions to `/Applications`, `Claude.app`, and all contained files

For shared machines, disable auto-updates via enterprise policies and manage updates centrally through your MDM solution.

Did this answer your question?