# Use Claude Code in the cloud

A cloud session is a Claude Code session that runs on cloud infrastructure instead of on your machine, working with code from your GitHub repositories. You can start one from Claude Desktop, from Claude Code on the web at claude.ai/code, from Claude Mobile, or from your terminal with `claude --cloud`. This article explains how cloud sessions work, when to use them instead of a local session in Claude Desktop, your terminal, or your IDE, and what workflows they enable.

## What cloud sessions provide

Cloud sessions let you delegate tasks to Claude that run without your active supervision. You select a GitHub repository, describe what you want done, and Claude works on the task in the cloud. Once Claude Code has started working on a task, you can leave the page completely; Claude will continue its work. When finished, Claude will automatically create a pull request with changes for you to review.

This feature works with repositories you may not have on your local machine. You can kick off tasks on any GitHub repository you have access to without needing to clone it locally or set up a development environment. This makes it useful for projects you contribute to occasionally or for exploring codebases you're still learning about.

Cloud sessions enable asynchronous development workflows. In a local session in your terminal or editor, you typically work synchronously: you make a request, wait for Claude to respond, review the changes, then make another request. Synchronous work like this gives you fine-grained control but requires your attention throughout the process. A cloud session handles this differently: you can assign a larger task, let Claude work independently, and return later to review the completed work.

![](https://downloads.intercomcdn.com/i/o/lupk8zyo/1786446157/07ec74cd46317f8278083a317841/6448f3ee-c6df-4417-8a13-90d8c2ca3d55?expires=1795626000&amp;signature=1c032d6e0d76e3174bbb7364525121f47d75cd668de27b3b6136962762b85354&amp;req=dScvEM16m4BaXvMW1HO4zR8%2BAVaGQJt27XrRA1YwWGtExnJEHNDa7t9PlX7X%0AUq8ye12QkvCarX9tghY%3D%0A)

You can also run multiple tasks in parallel. Since each task runs in its own isolated environment, you can have Claude working on several different issues or repositories simultaneously. Each task proceeds independently and creates its own pull request when complete. More than one task can work on the same repository at the same time.

---

## How it works

When you start a cloud session, Claude Code creates an isolated virtual machine for your work. Your GitHub repository is cloned into this environment, which comes pre-configured with common development tools and language ecosystems.

![](https://downloads.intercomcdn.com/i/o/lupk8zyo/1786446158/c092f1383826cb871493f74169d4/97b7cb98-5da2-438e-a920-e170b8b9790e?expires=1795626000&amp;signature=19e0a89f3a86aab60a62447f703b4ac365faf99166216732ac33b14837f331ba&amp;req=dScvEM16m4BaUfMW1HO4zcR0rJMyje%2FA7DtpMiX%2FBYkw%2BqECFuOnCeLCzfuq%0AUrjFciNNw3o7zbF04X8%3D%0A)

Claude prepares the environment by running any setup commands you've defined in your repository's configuration. This includes installing dependencies, setting up databases, or running other initialization steps your project needs. If your task requires network access, maybe to install packages or fetch data, you can configure the level of internet access the environment has.

Once the environment is ready, Claude begins working on your task. Claude reads your code, makes changes, writes tests, and runs commands to verify the work. You can monitor progress and provide guidance through the web interface if needed.

![](https://downloads.intercomcdn.com/i/o/lupk8zyo/1786446156/83ecf0a5b98eddc9ffc9694c50f7/353589ce-b678-441d-8909-71b45fa2d065?expires=1795626000&amp;signature=ccdec58846e8c8f82168f650a89478365b2b5bec6fde5aea20e917529388827f&amp;req=dScvEM16m4BaX%2FMW1HO4zVbcTWaF4cLOUQl3YqgIJdbZyVkaDhpLgnWPbd0U%0AS2fVty2PgctZHB3GBWY%3D%0A)

When Claude completes the task, it pushes the changes to a new branch in your GitHub repository. You receive a notification and can review the changes, then create a pull request directly from the interface. The pull request includes all of Claude's work, ready for your review and any additional changes you want to make.

Each task runs in complete isolation. The virtual machine exists only for that specific task and includes security controls like restricted network access and protected credential handling. Your GitHub authentication is managed through a secure proxy, so credentials never exist directly in the environment where Claude is working.

---

## When to use cloud sessions vs. local sessions

Some tasks are well suited to running asynchronously in the cloud, while others are best run locally in Claude Desktop, your terminal, or your IDE.

### Use cloud sessions for:

- **Well-defined tasks with clear requirements:** When you can describe exactly what needs to be done and don't expect to need to steer Claude mid-task, a cloud session lets you start the work and return when it's complete.

- **Background work on bug backlogs:** You can assign Claude multiple issues from your backlog and let them run in parallel. Each task proceeds independently, allowing you to tackle several fixes at once without monitoring each one individually.

- **Repositories you don't have locally:** If you need to make changes to a repository you haven't cloned or don't want to set up on your machine, a cloud session handles the environment setup for you.

- **Tasks you want to queue up:** When you have a list of changes to make but don't want to work on them right now, you can start them in the cloud and review the results later. This lets you batch similar work or delegate tasks during times when you're focused on something else.

### Use local sessions in Claude Desktop, your terminal, or your IDE for:

- **Tasks needing frequent course correction:** When you're not sure exactly what the right approach is or expect you'll need to redirect Claude based on what you see, a local session gives you immediate feedback. You can adjust direction as Claude works rather than waiting for a complete result.

- **Exploratory work with unclear requirements:** If you're figuring out how to solve a problem or investigating different approaches, a local session lets you refine your request as you learn. The back-and-forth helps clarify requirements that weren't obvious at the start.

- **Local development with uncommitted changes:** When you're actively developing and have uncommitted work in your local repository, using Claude Code locally keeps everything in one place. You can iterate quickly on changes without needing to commit or push work that isn't ready yet.

- **Tasks requiring immediate feedback:** If you need to see results quickly and want to iterate rapidly, a local session provides lower latency. You can watch Claude work in real-time and stop or redirect if something goes wrong early in the process.

---

## Example use cases

### Backend changes with test-driven development

Let Claude write tests that define the expected behavior, then implement the code to make those tests pass. This works particularly well for backend changes where behavior can be validated through automated testing.

**Example prompt:**

```
Add rate limiting to the /api/search endpoint.

The rate limiter should:
- Allow 100 requests per minute per API key
- Return 429 status when limit exceeded
- Reset limits after 60 seconds
- Track different API keys independently

Use a TDD approach: write comprehensive tests first, then implement the rate limiting logic to pass them.
```

**When to use this approach:** This works well in a cloud session because the tests give Claude clear validation criteria to work towards. You don't need to monitor Claude's progress since the tests will catch issues and guide iteration toward a working solution. The self-contained nature of the task, where Claude writes tests then makes them pass, doesn't require your input once started.

**What makes this effective:** Claude can iterate on the implementation without your supervision, using test failures to identify and fix problems. The task runs longer than a simple code change, but you can let it complete in the background. When you review the pull request, both the tests and implementation are ready, and you have confidence the solution works because the tests pass.

### Documentation updates

Generate or update technical documentation such as README files, API documentation, code comments, or user guides.

**Example prompt:**

```
Update CHANGELOG.md with all changes since the v2.3.0 release:
  - Review commits on main branch since that tag.
  - Categorize changes into "Added, "Changed, "Fixed", and "Removed" sections.
  - Include the commit hash for each entry.
```

**When to use this approach:** Changelog updates are well suited to a cloud session because Claude can review commit history independently and format entries without guidance. The task is tedious to do manually but straightforward enough that Claude can complete it without questions about which commits to include or how to categorize them.

**What makes this effective:** You can delegate the entire changelog update and review the result when complete. Claude reads through commits, extracts meaningful changes, and follows your existing changelog format.

### Refactoring with clear scope

Restructure code to improve organization or readability when you can define clear boundaries for the change. This includes extracting code, splitting up large files, or organizing module structure.

**Example prompt:**

```
The UserService class in /src/services/user.go has 800 lines long.
Split it into three focused services:
  - UserAuthService (login/logout/sessions)
  - UserProfileService (profile CRUD operations)
  - UserPreferencesService (settings/preferences)

Ensure all tests still pass.
```

**When to use this approach:** Refactoring with clear constraints works well in a cloud session because you can set clear boundaries for Claude to follow. Test suites can provide validation, allowing Claude to verify the refactor didn't break any existing functionality.

**What makes this effective:** The task takes time, but doesn't need your active input once the structure is defined. You can start the refactor and review the organized result later, rather than monitoring Claude as it works through the task. The clear scope means Claude is unlikely to need guidance mid-task.

---

## Tips for effective use

- Consider adding a test suite to your repository so Claude more easily verify that it has successfully completed a task

- Specify success criteria rather than vague goals like "improve" or "fix"

- Define what should change and what should stay the same in your prompt

- Scope tasks with clear boundaries so Claude doesn't need guidance mid-task

- f you’re thinking “I’ll need to see how this goes first,” consider a local session instead

- Use "Open in CLI" if you realize mid-task that you need to provide guidance