Skip to main content

Enterprise configuration for Claude Desktop

Administrators on Team or Enterprise plans can control Claude Desktop through system policies.

On the Enterprise plan, owners can set several of these controls in Organization settings (beta), with no MDM tool. See Manage Claude Desktop from Organization settings.

Note: Enterprise policy controls at the user-machine level will override the in-app allowlist. If you want to use the allowlist, ensure isDesktopExtensionEnabled and isDesktopExtensionDirectoryEnabled are not set to "false" so the allowlist can populate the available registry.


macOS enterprise configuration

Deploy configuration settings through your MDM solution using configuration profiles. Claude Desktop reads preferences from the domain `com.anthropic.claudefordesktop`. Use your MDM tool (Jamf Pro, Kandji, Microsoft Intune) to deploy configuration profiles to target machines or user groups. Configuration profiles allow you to manage Claude Desktop settings centrally without user intervention.

Configuration profile tools:


Windows enterprise configuration

Deploy configuration settings through your enterprise management solution using Group Policy or Intune policies. Settings can be configured at machine-wide (HKLM) or per-user (HKCU) level. Machine-level settings take priority over user-level settings when both are configured.

# Set machine-wide settings (recommended)
New-Item -Path "HKLM:\SOFTWARE\Policies\Claude" -Force
Set-ItemProperty -Path "HKLM:\SOFTWARE\Policies\Claude" -Name "disableAutoUpdates" -Value 0 -Type DWord
Set-ItemProperty -Path "HKLM:\SOFTWARE\Policies\Claude" -Name "autoUpdaterEnforcementHours" -Value 72 -Type DWord
Set-ItemProperty -Path "HKLM:\SOFTWARE\Policies\Claude" -Name "isDesktopExtensionEnabled" -Value 1 -Type DWord
Set-ItemProperty -Path "HKLM:\SOFTWARE\Policies\Claude" -Name "isDesktopExtensionDirectoryEnabled" -Value 1 -Type DWord
Set-ItemProperty -Path "HKLM:\SOFTWARE\Policies\Claude" -Name "isLocalDevMcpEnabled" -Value 1 -Type DWord
Set-ItemProperty -Path "HKLM:\SOFTWARE\Policies\Claude" -Name "isClaudeCodeForDesktopEnabled" -Value 1 -Type DWord

Enterprise policy options

Key

Type

Default

Description

allowedWorkspaceFolders

string[] (JSON)

Unrestricted

Filepath or filepaths the user can mount to Cowork

Enterprise plan: also available in Organization settings.

autoUpdaterEnforcementHours

Integer (1-72)

72

Hours before forcefully restarting Claude to apply a prepared update

Enterprise plan: also available in Organization settings.

disableAutoUpdates

Boolean

false

Disable automatic updates. Set this when your MDM manages Claude Desktop versions; leave unset to let the app self-update after a one-time provisioned install. See Deploy Claude Desktop for Windows.

Enterprise plan: also available in Organization settings.

disableConnectorSignInInApp

Boolean

false

When true, a connector sign-in started in Claude Desktop finishes in the browser. When false, Claude Desktop can finish it in the app. This setting does not cover a sign-in that a local Code session or Cowork task runs for its own MCP server. A misspelled value counts as true. Quit and reopen Claude Desktop after a change. Requires Claude Desktop 2.26454.0 or later.

effortLevel

string

null

Sets the default effort level (low, medium, high, xhigh, or max) for Claude Code sessions in Claude Desktop. The managed value applies fresh at the start of every session, even if someone changed the effort level from the picker in an earlier session. Requires Claude Desktop version 1.25927.0 or later. Doesn't apply to Cowork sessions in Claude Desktop.

forceLoginOrgUUID

string / array

null

Require login to belong to a specific organization. Accepts a single UUID string, which also pre-selects that organization during login, or an array of UUIDs where any listed organization is accepted without pre-selection. Login fails if the authenticated account does not belong to a listed organization. To list more than one organization, see Set forceLoginOrgUUID for multiple organizations below.

isClaudeCodeForDesktopEnabled

Boolean

true

Enable Claude Code access in desktop

isDesktopExtensionEnabled

Boolean

true

Enable/disable extensions

Enterprise plan: also available in Organization settings.

isDesktopExtensionDirectoryEnabled

Boolean

true

Enable extension directory access

Enterprise plan: also available in Organization settings.

isLocalDevMcpEnabled

Boolean

true

Enable local MCP servers

Enterprise plan: also available in Organization settings.

secureVmFeaturesEnabled

Boolean

true

Enable Cowork access in desktop

coworkEDRIntegration

string

Not set

Full path of your EDR vendor's signed sensor package on the user's computer (beta). If it isn't set, no package is installed. On Windows, set this under HKEY_LOCAL_MACHINE\SOFTWARE\Policies\Claude.

coworkEDRIntegrationVendor

string

Not set

Your EDR vendor's ID, in lowercase. On Windows, set this under HKEY_LOCAL_MACHINE\SOFTWARE\Policies\Claude. Learn more about running your EDR sensor in Claude Cowork.

computerUseEnabled

Boolean

Not set

Set to false to turn off computer use on this computer, for every account. True doesn't turn it on. Requires Claude Desktop version 5.1231.0 or later. On Windows, set it as a DWORD value of 0 under HKEY_LOCAL_MACHINE\SOFTWARE\Policies\Claude. While HKEY_LOCAL_MACHINE\SOFTWARE\Policies\Claude holds any value, Claude Desktop doesn't read HKEY_CURRENT_USER\SOFTWARE\Policies\Claude. Before you deploy it, see Keep computer use off on a computer in Set up computer use for Team and Enterprise plans.

Setting any Claude Desktop policy key hides the Release channel setting, and that device follows Stable. A device already on Latest keeps its version until a newer Stable version comes out. Learn more about choosing a release channel.

Note: If your policy template doesn't list disableConnectorSignInInApp, add the key by hand. If your MDM profile holds only app-behavior keys like this one, a user's or bootstrap server's value for another one (such as disableAutoUpdates) is ignored. Put all the keys you use in the profile.


Manage Claude Desktop from Organization settings (beta)

On the Enterprise plan, owners can set these Claude Desktop controls in Organization settings (beta), with no MDM tool needed, unless you need what an MDM key adds.

  • Turn on “Limit Claude Desktop to allowed organizations (shadow IT)” under “Security” in Organization settings > Organization and access: After a member signs in to your organization in Claude Desktop on a computer, the app on that computer blocks personal accounts and other organizations you haven't allowed, starting the next time it opens. To block them before anyone signs in, set forceLoginOrgUUID through MDM.

    • Limitations: This block isn’t permanent. It ends if a member doesn’t use your organization on that computer for 30 days, and anyone using the computer can remove it. If you allow more than one organization, set the same list of allowed organizations in each organization.

  • Turn off “Auto-updates” in Organization settings > Capabilities: Claude Desktop stops checking for and downloading updates. Users can still update from the app menu, and a downloaded update still installs.

  • Allow workspace folders in Organization settings > Capabilities: Choose “Allow only the folders on the list,” or turn it off to allow none. Mark a folder “Read only” and Claude’s file tools can’t change files there.

    • Limitations: “Read only” covers Claude’s file tools only. In the Code tab, commands, MCP servers, and hooks can still change those folders and reach others, and it’s ignored on folders holding Claude Desktop’s own data, such as a home folder. It doesn’t apply over SSH to Windows. Each computer uses its own OS list, and SSH sessions use the list of the computer they start from. WSL and localhost SSH are blocked when folders are limited. Missing folders aren’t created.

  • Turn off “Allow local MCP servers” (Organization settings > Plugins > Connectors): Local MCP servers that users add don’t start. Desktop extensions can still run local servers, so also choose “Block all desktop extensions” to stop those.

  • Choose “Block all desktop extensions” (Organization settings > Plugins > Connectors): Installed extensions stop working and none can be installed.

If a policy on the computer sets the matching key, the policy wins on that computer, even if it’s less strict. For Auto-updates, autoUpdaterEnforcementHours counts too. These settings follow the account, so they don’t apply to a personal account. These settings need Claude Desktop 4.29.0 or later.


Set forceLoginOrgUUID for multiple organizations

To accept more than one organization, set forceLoginOrgUUID to a JSON array of organization UUIDs, saved as a single string value.

Windows

Use a string value (REG_SZ) whose data is the JSON text. Don’t use a multi-string value (REG_MULTI_SZ).

New-ItemProperty -Path 'HKLM:\SOFTWARE\Policies\Claude' -Name forceLoginOrgUUID 
-PropertyType String -Value '["<uuid-1>","<uuid-2>"]' -Force

macOS

In your configuration profile for the com.anthropic.claudefordesktop domain, set the key as a string that contains the JSON text:

<key>forceLoginOrgUUID</key> 
<string>["<uuid-1>","<uuid-2>"]</string>

Claude Desktop reads this setting when it launches. After you change it, quit and reopen Claude Desktop. To check the value the app read, go to Help > Troubleshooting > Generate Diagnostic Report.

Did this answer your question?