# Use quick entry with Claude Desktop on Mac

Quick entry is a redesigned experience for Claude Desktop on Mac that lets you access Claude instantly from anywhere on your computer. With quick entry, you can start chats, capture screenshots, share application windows, and use voice dictation to interact with Claude without navigating away from your current task.

Quick entry is available to all Claude users (Free, Pro, Max, Ultra, Team, and Enterprise plans) using Claude Desktop on macOS.

## Key features

Quick entry includes three main capabilities:

- **Instant access**: Double-tap the Option key to open Claude from any app.

- **Visual context**: Capture screenshots or click application windows to share what you're working on.

- **Voice input**: Press Caps Lock to dictate your message to Claude with real-time transcription.

## System requirements

To use quick entry, you need:

- macOS 12 or later for quick entry features

- macOS 14 or later for voice dictation

- Claude Desktop installed and running (can be in the background)

## Setting up quick entry

When you first open the updated version of Claude Desktop, you'll see a prompt to enable quick entry shortcuts.

### Enable the chat shortcut

1. Check the box for **Turn on shortcut** in the quick entry prompt.

2. Click "Continue."

3. Double-tap the Option key to test the shortcut.

4. Moving forward, manage this in **Settings > Desktop app** (or **Settings > System**, under **This computer**, in the older Settings layout).

Once enabled, double-tapping Option will open a text box where you can type your message and start a new chat. You can also click "New chat" to see your five most recent conversations.

![](https://downloads.intercomcdn.com/i/o/lupk8zyo/1893088365/2ca4b782dda90abea1fe5f4150af/CleanShot+2025-12-18+at+13_14_30%402x.png?expires=1795530600&amp;signature=5d67c978d875f57a6d1890b7e82c5eba81544c8ee6f96611a30983941152e148&amp;req=dSguFcl2lYJZXPMW1HO4zWggDttUpZycRC8c%2FcM5c2ISY4TbQmnTudlhke3g%0AISRLORWCwZoXO1l5xjo%3D%0A)

### Enable the voice shortcut (optional)

The voice dictation shortcut is disabled by default because it takes over your Caps Lock key.

To enable voice dictation:

1. Check the box for **Turn on shortcut** in the voice dictation prompt.

2. Click "Continue."

3. Press Caps Lock once to start dictating.

4. Press Caps Lock again when you're finished speaking.

5. Click the arrow to send your transcribed message to Claude.

6. Moving forward, manage this in Settings > Desktop app (or Settings > System, under This computer, in the older Settings layout).

## Using quick entry

### Start a quick conversation

1. Double-tap the Option key from any application.

2. Type your message in the text box that appears.

3. Click the arrow icon or press Enter to send your message to Claude.

### Capture a screenshot

1. Open quick entry by double-tapping the Option key.

2. A "Drag to take a screenshot" prompt will appear by your cursor.

3. Click and drag to select the area of your screen you want to screenshot.

4. The screenshot will be attached to your message to Claude.

### Share an application window

1. Open quick entry by double-tapping the Option key.

2. Click an application window to attach its contents to your message.

3. Add any additional context or questions.

4. Send your message to Claude.

### Use voice dictation

1. Press Caps Lock to start dictating (if enabled).

2. Speak your message—you'll see your words transcribed in real-time.

3. Press Caps Lock again to stop dictating.

4. Review your transcribed message.

5. Click the arrow to send it to Claude.

## Customizing shortcuts

You can customize quick entry shortcuts in your Claude Desktop settings.

1. Open Claude Desktop.

2. Go to **Settings > Desktop app** (or **Settings > System**, under **This computer**, in the older Settings layout).

3. Choose from the following next to **Quick access shortcut**:

  - Double-tap Option (default)

  - Option + Space

  - Custom keyboard shortcut

4. Click the dropdown next to **Voice shortcut** to:

  - Enable Caps Lock for voice input

  - Set a custom keyboard shortcut

  - Disable the shortcut entirely

## Permissions

Quick entry requires certain macOS permissions to function:

- **Screen recording**: Required to capture screenshots and share application windows.

- **Accessibility**: Required for quick entry functionality.

- **Speech recognition**: Required for voice dictation (macOS 14+ only).

You can review or change these permissions in System Settings > Privacy & Security.

## Common use cases

Quick entry is designed for moments when you need Claude's help without breaking your flow:

- **Code review**: Share error messages or application windows directly with Claude for debugging assistance.

- **Quick answers**: Get instant assistance from Claude without switching away from your current task.

- **Research and writing**: Capture screenshots while browsing and ask contextual questions.

- **Brainstorming**: Use voice dictation for hands-free ideation while thinking or moving around.

## FAQ

### Do I need to keep Claude Desktop open to use quick entry?

Yes. Claude Desktop needs to be running on your Mac, but it can run in the background. You don't need to have the Claude window visible.

### Can I use quick entry on Windows?

No. Quick entry is currently only available for macOS users. Windows users can still access Claude Desktop, but without the quick entry features.

### Is my voice recorded when I use dictation?

Voice dictation transcribes your speech to text in real-time. The transcribed text is sent to Claude as part of your message, just like any other text input.

### Can I disable quick entry after enabling it?

Yes. You can disable quick entry shortcuts at any time in **Settings > Desktop app** (or **Settings > System**, under **This computer**, in the older Settings layout). You can turn off the quick access shortcut, voice shortcut, or both.

### What if the shortcuts conflict with other apps?

You can customize the quick access shortcut to use Option + Space or create a custom keyboard shortcut that doesn't conflict with your other applications. The voice shortcut can use Caps Lock or a custom keyboard shortcut, or be disabled.