Skip to main content

Microsoft 365 connector security guide

The Microsoft 365 connector is an Anthropic-hosted integration that enables Claude to securely access Microsoft 365 services (Outlook, SharePoint, OneDrive, Teams) through user-delegated permissions. Anthropic has completed Microsoft's publisher verification process, associating our verified Microsoft Partner Network account with these applications to confirm our organizational identity.

The Microsoft 365 connector is available on all Claude plans: Free, Pro, Max, Ultra, Team, and Enterprise.

This guide has a section for each account type:

Work or school accounts

The connector operates as a secure proxy, and your original Microsoft 365 documents, emails, and files remain in your tenant. The connector only retrieves data on-demand during active queries and doesn’t cache file content. For some files and email attachments, Claude can request the original through the connector and save a copy outside Microsoft 365, in the cloud environment or on the computer where Claude is running. This is rolling out gradually and isn't available to every organization. Credentials are encrypted and managed by Anthropic's backend infrastructure. The MCP server itself doesn’t store or manage these credentials. Microsoft's Azure SDK handles the On-Behalf-Of token exchange and caching on a per-user basis for accessing the Graph API.

Restrict access

The connector provides multiple layers of access control to address your security requirements. For detailed information on administration of the Microsoft 365 connector, see Set up the Microsoft 365 connector.

1. Microsoft Entra tenant requirement

People connecting a work or school account must authenticate with a Microsoft 365 account tied to a Microsoft Entra tenant, on every Claude plan. A Microsoft Entra Global Administrator must complete a one-time consent process before anyone in the tenant can connect. To keep people from approving other apps' access to your Microsoft 365 data themselves, a Global Administrator can choose “Do not allow user consent” under Entra ID > Enterprise apps > Consent and permissions > User consent settings.

2. Organization-level gating (Team and Enterprise plans)

On Team and Enterprise plans, access to the connector requires a two-step approval process. First, Owners must explicitly enable the Microsoft 365 connector in Claude organization settings by navigating to Organization settings > Connectors > Browse connectors > Add "Microsoft 365." Until this approval is granted, team members have no access.

Second, after the Owner enables the connector, a Microsoft Entra Global Administrator must complete individual authentication and grant consent on behalf of the whole organization before any team members can connect.

3. Granular permission revocation

You can selectively disable specific capabilities via Microsoft Entra Admin Center. For example:

To restrict

Action

Effect

All access

Disable connector in Claude organization settings

Complete shutdown

Read email

Revoke Mail.Read, Mail.ReadBasic, Mail.Read.Shared, Mail.ReadWrite, MailboxFolder.Read, and MailboxItem.Read in Entra

Blocks reading email. Because Mail.ReadWrite also allows reading, this also blocks working with drafts and moving or labeling messages.

Send and organize email

Revoke Mail.Send, Mail.ReadWrite, and MailboxSettings.ReadWrite in Entra

Blocks sending and forwarding email, working with drafts, moving or labeling messages, and changing categories, inbox rules, and automatic replies.

Read Teams chats

Revoke Chat.Read, Chat.ReadBasic, ChatMember.Read, and ChatMessage.Read in Entra

Blocks reading Teams chats. Channel messages stay readable unless you also revoke ChannelMessage.Read.All.

Send Teams messages

Revoke ChatMessage.Send, ChannelMessage.Send, and Chat.Create in Entra

Blocks Claude from sending Teams messages

OneDrive and SharePoint files

Revoke Files.Read, Files.Read.All, Files.ReadWrite.All, and Sites.Read.All in Entra, and any other Files or Sites permission in your grant

Blocks file search, folder search, file reads, and file write tools. Revoking Sites.Read.All alone isn't enough, because Files.Read.All also covers files stored in SharePoint. Email keeps working, and email attachments stay readable with Mail.Read.

The connector has no separate setting for OneDrive files or SharePoint files, and file search needs permissions that cover both (Files.Read.All, Files.ReadWrite.All, or Sites.Read.All). Running admin consent again adds back every permission the connector requests, so revoke again any you still want removed. Permissions granted to one user stay after a tenant-wide revoke: they're on the app's User consent tab, and removing them takes Microsoft Graph or PowerShell.

Some Microsoft Graph permissions overlap, so each row lists the permissions the connector now requests for that access. Your grant may include others, so check it too. If your tenant allows user consent, require assignment on both Claude applications so that only an administrator can approve their permissions. Only the people you assign can then use the connector. See Restrict who can use the connector in Set up the Microsoft 365 connector. Tenant-wide changes apply to everyone in your organization, except people with permissions granted to them individually. People can also choose to disable capabilities during a chat by selectively toggling off the connector's tools.

4. Microsoft Conditional Access

Your Conditional Access policies apply to the connector, but not always in the way they apply to a user working directly in Microsoft 365. When a user connects, Entra evaluates your policies against their sign-in. Every later request is made by Claude's servers. In our testing, Entra evaluates those requests as coming from Anthropic’s outbound IP addresses, identifying the member and carrying the device recorded when they connected, rather than the member’s current device or network. What that means for each kind of policy:

  • Group-based access: Supported. Scope your policy to specific security groups, or set Assignment required on both Claude applications as described in Set up the Microsoft 365 connector.

  • Multi-factor authentication (MFA): Supported. MFA is enforced when the member signs in to connect. If your MFA policy doesn't apply to the connector sign-in, for example because it targets specific applications, or has conditions that can skip MFA there, create a separate policy with no conditions that requires MFA for the two Claude applications.

  • Device compliance: Supported, with a difference in when it's checked. In our testing, the policy is evaluated against the device the member connects from. A device that doesn't meet the policy isn't stopped at the connect screen; its requests fail from the first tool call afterwards. The connection then carries that device record, and ongoing access is checked against the record rather than the device currently in use, until the member next reconnects. Each member's most recent connection is the one that counts. The record is only created if the member's browser can prove the device to Entra, so a compliant device used with a browser profile that isn't signed in to your organization is treated as not compliant. Members who are blocked (AADSTS53000) fix it by reconnecting from a device that meets the policy, in a browser signed in to your organization. Keep the policy assigned to the Claude applications; excluding them removes the check.

  • Location and network restrictions: Not supported. In our testing, the server-side requests always appear to come from Anthropic's IP ranges, wherever the member is, so a policy that limits sign-ins to your network or VPN blocks the connector for every member. The same applies to sign-in frequency policies. Learn how to exclude Anthropic's IP ranges in Set up the Microsoft 365 connector.

Warning: Don't change a device policy to require a compliant device or multi-factor authentication as a workaround. In our testing the MFA proof carries through the stored connection in the same way, so the policy can end up satisfied for every member and the device requirement stops doing anything reliable.

To stop members from connecting a work Microsoft 365 account to a Claude account outside your organization, turn on Restrict verified-domain connectors to your enterprise.

5. User-level permissions

  • The Microsoft 365 Connector uses delegated permissions.

  • Users can only access Microsoft 365 data they already have permission for

  • SharePoint search uses the Sites.Read.All and Files.Read.All permissions. Site-specific permissioning (using *.Selected permissions) is not supported because the underlying search is tenant-wide.

  • Users cannot bypass SharePoint sharing settings or folder permissions.

  • Users can't access other users' private files or emails. Users can search shared mailboxes they've been granted delegate access to in Microsoft 365, including full access and folder-level delegation. Shared mailbox access remains read-only, via the Mail.Read.Shared permission. Email search doesn't reach a user's separate Online Archive (In-Place Archive) mailbox.

  • Delegated permissions mean Claude acts with the user's own access. The connector doesn't evaluate your Microsoft Purview data loss prevention (DLP) policies itself.

6. Token management

  • Refresh tokens expire after 90 days of inactivity by default, requiring re-authentication. This can be customized in Microsoft Entra ID using a token lifetime policy.

  • Access tokens typically expire within 60-90 minutes per Microsoft Entra ID defaults and are automatically refreshed.

  • Admins or users can revoke access anytime via Microsoft Entra ID.

  • The Microsoft 365 Connector doesn’t see or store passwords.

7. Sensitivity labels (Enterprise plans)

Owners and Primary Owners can connect a Microsoft Entra tenant and choose Microsoft Purview sensitivity labels to block. The connector then checks SharePoint and OneDrive files, email, and email attachments before it gives Claude the content:

  • Read and change: the connector refuses a file or email with a blocked label, and one whose label it can't determine. It refuses to replace the content of a file when Microsoft reports any label.

  • Search: results leave out blocked items only when Microsoft's search index holds the label. Until then, a search can return a blocked file's name, or a blocked email's subject, sender, recipients, and date.

  • Lists: mail folder lists leave out blocked email, and email whose label the connector can't determine. SharePoint and OneDrive folder lists still show a blocked file's name, size, modified time, and link.

  • Where the check runs: for a SharePoint or OneDrive file, the connector reads the label before it downloads the file. Microsoft's search results can include a short excerpt of a file. The connector removes it before Claude sees it. For an email or an attachment, the connector's server retrieves the item to read its label, then withholds it from Claude if it's blocked or its label can't be determined.

  • Scope: labels are blocked for everyone who connects with a work or school account from the tenant. They aren't blocked for people who connect from another tenant or with a personal account.

  • Not checked and not blocked: file types other than Office, PDF, and MP4 (such as text files, images, and archives), image and text attachments on email that isn't blocked, calendar events, Teams messages, meeting transcripts, SharePoint pages and lists, files inside a folder that Claude moves, copies, or deletes, quoted text in replies, and content Claude creates.

Security architecture summary

Authentication flow

  • OAuth 2.0 On-Behalf-Of (OBO): Industry-standard delegated authentication

  • PKCE protection: Public client uses Proof Key for Code Exchange to prevent authorization code interception

  • Two-stage token exchange: User authenticates to obtain access token for MCP server, then MCP server exchanges it for Graph API access using OBO flow with confidential client credentials. In this flow, not even the user or their Claude client has access to the OBO tokens. Only the MCP server can access and use tokens with access to the user’s data via the Microsoft Graph API.

  • No credential storage: Users never share Microsoft passwords with Anthropic

  • Encrypted token storage: Access and refresh tokens are encrypted while cached by the Claude backend

Data flow

  • Documents and other content are retrieved only during active queries

  • Tool call results from the connector that are part of stored chats are retained

  • The user who requested the Claude chat can see the tool call results and Claude’s response incorporating the data

  • Other users shared on the chat can only see Claude’s response incorporating the result of the tool call. Members of your organization may also be able to open Microsoft 365 files that Claude gave you in the chat.

  • Each request creates a fresh data flow which is cleaned up after the response is returned. This doesn't remove a copy of a file that Claude has saved.

  • A saved copy is outside Microsoft 365. Changing a DLP policy, a retention policy, or someone's access in Microsoft 365, or deleting the file there, doesn't change the copy.

  • If your organization uses inference hooks, a hook sees a saved file's name and path, not its contents. It can then see text Claude reads from the file.

  • Claude can save a copy even when the "File downloads from connectors" setting is off.

  • Cowork in the cloud is off by default on Enterprise plans. With it off, Claude can still save a copy in another cloud environment or on the computer where Claude is running.

Multi-tenant isolation

  • Microsoft Entra tenants are cryptographically separated from each other using a common-scoped multi-tenant configuration

  • Multi-tenant isolation is cryptographically enforced through digitally signed access tokens that bind each user to their organization’s tenant

Available capabilities

Read and search tools

The Required permission columns in the tables below show the main permissions each tool uses. Tools that work with dates or times also use MailboxSettings.Read, when granted, for the user's time zone. Admin consent grants every permission in the Permissions list below, so use that list for a permissions request.

The connector provides read-only access to:

Tool

Description

Required permission

sharepoint_search

Search SharePoint documents and pages

Files.Read.All, Sites.Read.All

sharepoint_folder_search

Find SharePoint folders by name

Files.Read.All, Sites.Read.All

outlook_email_search

Search email with sender/date filters

Mail.Read (Mail.Read.Shared for shared mailboxes)

outlook_calendar_search

Search calendar events

Calendars.Read (Calendars.Read.Shared for shared calendars)

find_meeting_availability

Find available meeting times

Calendars.Read.Shared

outlook_find_available_time

Find open times for a meeting with other people

Calendars.Read.Shared

chat_message_search

Search Teams chat and channel messages

Chat.Read, ChannelMessage.Read.All

teams_list_chats

List the user's Teams chats

Chat.Read

teams_list_teams

List the teams the user belongs to

Team.ReadBasic.All

teams_list_channels

List the channels in a team

Channel.ReadBasic.All

teams_list_channel_messages

Read messages in a Teams channel

ChannelMessage.Read.All

search_people

Find people by name or email address

People.Read

get_me

Read the signed-in user's own profile

User.Read

get_granted_scopes

List the Microsoft Graph permissions the connector has for the signed-in user

None

read_resource

Read files, SharePoint pages, emails, calendar events, Teams messages, or meeting transcripts by URI

Depends on what it reads:

  • Files: Files.Read.All

  • SharePoint pages: Sites.Read.All

  • Email: Mail.Read (Mail.Read.Shared for shared mailboxes)

  • Calendar events: Calendars.Read (Calendars.Read.Shared for shared calendars)

  • Teams chats: Chat.Read

  • Teams channels: ChannelMessage.Read.All

  • Meeting transcripts: OnlineMeetings.Read and OnlineMeetingTranscript.Read.All

Write tools

Tool

Description

Required permission

outlook_send_mail

Send an email as the user

Mail.Send

outlook_forward_mail

Forward an existing message

Mail.Send

outlook_send_draft

Send an existing draft

Mail.Send

outlook_trash_thread

Move a conversation to Deleted Items

Mail.ReadWrite

outlook_untrash_thread

Restore a conversation from Deleted Items

Mail.ReadWrite

outlook_batch_delete_messages

Move multiple messages to Deleted Items

Mail.ReadWrite

outlook_create_draft

Create a draft email

Mail.ReadWrite

outlook_create_reply_draft

Create a reply draft on a message

Mail.ReadWrite

outlook_create_reply_all_draft

Create a reply-all draft on a message

Mail.ReadWrite

outlook_update_draft

Update an existing draft

Mail.ReadWrite

outlook_delete_draft

Move a draft to Deleted Items

Mail.ReadWrite

outlook_create_label

Create a category in the master list

MailboxSettings.ReadWrite

outlook_update_label

Rename or recolor a category

MailboxSettings.ReadWrite

outlook_delete_label

Remove a category from the master list

MailboxSettings.ReadWrite

outlook_modify_labels

Add/remove categories on one message

Mail.ReadWrite

outlook_modify_thread_labels

Add/remove categories across a thread

Mail.ReadWrite

outlook_batch_modify_labels

Add/remove categories on multiple messages

Mail.ReadWrite

outlook_create_event

Create a calendar event

Calendars.ReadWrite

outlook_update_event

Update an existing event

Calendars.ReadWrite

outlook_delete_event

Delete a calendar event

Calendars.ReadWrite

outlook_respond_to_event

Accept, decline, or tentatively accept an invitation

Calendars.ReadWrite

outlook_set_vacation

Set the automatic-reply (out-of-office) message

MailboxSettings.ReadWrite

outlook_create_filter

Create an inbox rule

MailboxSettings.ReadWrite

outlook_delete_filter

Delete an inbox rule

MailboxSettings.ReadWrite

sharepoint_upload_file

Create a new file in a library or folder

Files.ReadWrite.All

sharepoint_update_file

Replace an existing file's content

Files.ReadWrite.All

sharepoint_create_folder

Create a new folder

Files.ReadWrite.All

sharepoint_rename_item

Rename a file or folder

Files.ReadWrite.All

sharepoint_move_item

Move a file or folder

Files.ReadWrite.All

sharepoint_copy_item

Copy a file or folder

Files.ReadWrite.All

sharepoint_delete_item

Delete a file or folder (to recycle bin)

Files.ReadWrite.All

teams_send_chat_message

Send a message in an existing Teams chat

ChatMessage.Send

teams_send_channel_message

Post or reply in a Teams channel

ChannelMessage.Send

teams_reply_channel_message

Reply in a Teams channel thread

ChannelMessage.Send

teams_create_chat

Start a new Teams chat

Chat.Create

Note: The sharepoint_* file tools also work in OneDrive, wherever the user already has edit access. OneDrive for Business stores files in a SharePoint library, so the same tools cover both. sharepoint_delete_item moves the file or folder, including its contents, to the recycle bin. It doesn’t delete it permanently.

Note: On Team and Enterprise plans, users can't choose Always allow for the following tools, unless an admin has set that tool to Always allow on or after November 9, 2026:

  • outlook_send_mail

  • outlook_forward_mail

  • outlook_send_draft

  • outlook_create_event

  • outlook_update_event

  • outlook_delete_event

  • outlook_respond_to_event

  • outlook_set_vacation

  • teams_send_chat_message

  • teams_send_channel_message

  • teams_reply_channel_message

This limit doesn't apply to organizations that added the Microsoft 365 connector for the first time after November 9, 2026. There, admins can set each of these tools to Always allow, Always ask (previously Needs approval), or Blocked, as for any other write tool. Removing the connector and adding it again usually keeps the organization's original install date, so it usually doesn't change whether the limit applies. Admins in other organizations who see a notice about these tools can set them to Always allow now in Review write tools, in Review tool restrictions, or on the Tools tab. The limit ends right away for each tool an admin sets to Always allow, and users can then choose Always allow for it. Some users may have chosen Always allow for that tool in the past. That earlier choice can take effect right away, so Claude can stop asking them. Claude asks everyone else by default until they choose it.

If the organization has more than one Microsoft 365 connector, the tool must be saved on each one. An Always allow saved before November 9, 2026 doesn't end the limit until an admin saves it again. For the rest of these tools, users must still approve each use until the limit is removed on or after December 9, 2026. Any of these tools an admin hasn't set by then will change to Always ask, unless the whole connector is set to Blocked.

Organizations that have enabled HIPAA aren't part of these changes to default blocks and limits: they don't get a notice, and neither setting Always allow nor adding the connector for the first time ends this limit.

In Cowork, users can choose Always allow only when the organization setting Allow “Always allow” for connector tools is on. Changes an admin saves apply right away. A tool set to Always allow turns on right away if it was blocked by default. With Always allow, Claude may use a tool without asking anyone first, including in “Automatically approve” mode and in some scheduled tasks, such as a cloud scheduled task set to “Automatically approve” or a Claude Code routine. Scheduled tasks in the cloud may wait for approval or finish without tools on Always ask. On Free, Pro, Max, and Ultra plans, users can choose Always allow for these tools.

When an organization enables write tools, the connector also exposes write tools for sending and organizing email, managing drafts and calendar events, updating mailbox settings, creating and updating files in OneDrive and SharePoint, and sending Teams messages. In organizations that added the connector before the Teams write tools launched in September 2026, Admins can set each Teams write tool individually in Organization settings > Connectors within “Microsoft 365”. If a Teams write tool is blocked by default, setting the connector's default restriction to No restriction doesn't turn it on. Claude can send messages in Teams but can't change Teams settings, memberships, or permissions.

Write tools include the following built-in safeguards:

Attribution. Emails Claude sends include an attribution header identifying them as agent-initiated. File writes, calendar writes, and Teams messages aren't currently tagged.

Rate limits. Per-user limits apply to writes, sends, and recipients.

Attachment restriction. Attachments aren't supported in any write tool—sending, forwarding, and drafting all reject messages with attachments.

Blocked by default until at least December 9, 2026. Organizations that used the connector before write tools or the Teams write tools launched have some write tools blocked by default. Admins can choose a setting for each of these tools now in Organization settings > Connectors.

On or after December 9, 2026, any of these tools that an admin hasn't changed will be set to Always ask, unless the whole connector is set to Blocked. If one of these tools is among the 11 Outlook, Calendar, and Teams tools with a limit that Anthropic will remove on or after that date, admins can set it to Always allow now. It turns on right away.

Once it's saved on each of the organization's Microsoft 365 connectors, the limit ends for that tool, and members can choose Always allow for it. Claude may then use it without asking anyone first, including in “Automatically approve” mode and in some scheduled tasks, such as a cloud scheduled task set to “Automatically approve” or a Claude Code routine. Scheduled tasks in the cloud may wait for approval or finish without tools on Always ask. Organizations that have enabled HIPAA aren't part of these changes to default blocks and limits.

Confirmation required. Outside "Automatically approve" and "Skip all approvals" modes, in chat and Cowork, Claude asks the user to confirm before it sends or forwards an email, sends a Teams message, creates, changes, deletes, or responds to a calendar event, or sets an automatic reply. In "Automatically approve" mode, these actions can run without asking the user, unless an automated check flags them as risky or the user’s organization requires approval. The check can miss risky actions. To approve them, the user can use Manual or set the tool's permission to "Always ask" if that option is available. On Team and Enterprise plans, users can't choose Always allow for these tools, unless an admin has set that tool to Always allow on or after November 9, 2026. Otherwise the user confirms each use. The exception is organizations that added the Microsoft 365 connector for the first time after November 9, 2026. There, admins can set each of these tools to Always allow, Always ask, or Blocked, and when an admin sets a tool to Always allow, each user can choose Always allow for it.

In Cowork, users can choose Always allow for these tools only when the organization setting Allow “Always allow” for connector tools is on. Removing the connector and adding it again usually keeps the organization's original install date, so it usually doesn't change whether the limit applies. In other organizations, admins who see a notice about these tools can set them to Always allow now. The limit ends right away for each tool an admin sets to Always allow, and each user can then choose Always allow for it.

Some users may have chosen Always allow for that tool in the past. That earlier choice can take effect right away, so Claude can stop asking them. If the organization has more than one Microsoft 365 connector, the tool must be saved on each one. For the rest of these tools, users must still confirm each use until the limit is removed on or after December 9, 2026.

With Always allow, Claude may use a tool without asking anyone first, including in “Automatically approve” mode and in some scheduled tasks, such as a cloud scheduled task set to “Automatically approve” or a Claude Code routine. On Free, Pro, Max, and Ultra plans, outside "Automatically approve" mode, Claude asks by default, and each user can choose Always allow for any of these tools. Claude then uses that tool without asking them.

Organizations that have enabled HIPAA aren't part of these changes to default blocks and limits.

Permissions list

Basic permissions

  • User.Read - Sign in and read user profile (basic requirement)

  • openid - Sign in with organizational account

  • offline_access - Maintain access to data

  • email - View email address

  • profile - View basic profile information

Mail permissions

Calendar permissions

User directory

Chat permissions

Channel permissions

Meeting permissions

Files permissions

Sites permissions

Write permissions

Requested as part of the updated consent set; used only when write tools are enabled:

Sensitivity label setup

Connecting a tenant for sensitivity labels is a separate sign-in for a Microsoft Entra administrator. It uses openid, profile, User.Read, and SensitivityLabel.Read, to check the administrator's role and read the tenant's list of labels. It doesn't read files or email. The connector's own label checks need no permissions beyond the ones in this list.

Current limitations

  • Teams write access is limited to messaging: Claude can send a chat message, post or reply in a channel, or start a new chat, but can't modify Teams settings, memberships, or permissions. All write tools require an admin to enable them.

  • User-level access only: Access with service principal authentication is not supported.

  • Online Archive mailboxes aren't searched: email search covers each user's primary mailbox, including its Archive folder, and any shared mailboxes they can access. It doesn't cover the separate Online Archive mailbox (also called the In-Place Archive), so messages that a retention policy has moved there won't appear in results.

Frequently asked questions

Can we test with a small pilot group before enterprise-wide rollout?

Yes. The recommended approach is to use app assignment to restrict who can use the connector:

  • Enable the connector (Team and Enterprise Owners enable it in organization settings; individual plan users can connect directly).

  • Microsoft Entra Admin completes pre-consent setup

  • Use Microsoft Entra Enterprise App assignment to restrict access to specific users or groups (e.g., assign only "IT Security Test Group" to the app).

  • Expand groups progressively for gradual deployment

How do we ensure no data leakage occurs between our organization and others in the multi-tenant environment?

Multi-tenant isolation ensures complete separation:

  • Server uses the common tenant configuration to accept tokens from any Microsoft Entra ID tenant

  • Each user's token contains their organization's tenant ID (tid claim) which is validated

  • Graph API tokens obtained through OBO are automatically scoped to the user and their tenant

  • Cross-tenant token access is prevented cryptographically by the design of Microsoft Graph’s OAuth 2.0 implementation.

What happens if someone tries to connect with a personal Microsoft account?

It depends on which option they choose:

  • Work or school option: Signing in with a personal account gives an authentication error.

  • Personal account option: On Free, Pro, Max, and Ultra plans, people can connect a personal account here. This option isn't shown on Team and Enterprise plans.

Learn more about personal Microsoft accounts.

Do you have audit logging for compliance?

Yes. All Graph API calls made by the connector are logged in your organization's Microsoft 365 audit log, which you can access through the M365 Compliance Center. These logs show the timestamp, user, operation performed, and resource accessed, with retention periods matching your Microsoft 365 audit policy. Additionally, Anthropic logs authentication and tool execution events. Content that label blocking refuses isn't recorded as a separate event in Claude's audit logs. For Enterprise organizations, connecting or disconnecting a Microsoft Entra tenant and changing blocked labels are recorded in your organization's audit logs.

Can we revoke access if we discover unauthorized usage?

There are multiple revocation methods:

  • Individual: Users disconnect via Customize > Connectors

  • Admin-level: On Team and Enterprise plans, Owners disable the connector in Claude organization settings (all team members affected).

  • Permission-level: Revoke specific permissions in Microsoft Entra Admin Center

  • Tenant-level: Revoke all permissions in Microsoft Entra Admin Center


Personal Microsoft accounts

On Free, Pro, Max, and Ultra plans, people can connect a personal Microsoft account, such as an Outlook.com, Hotmail, Live, or MSN account. This option isn't shown on Team and Enterprise plans. Learn more in Connect to Microsoft 365.

  • Separate applications: Personal accounts use their own Microsoft applications, which accept only personal accounts. Your tenant's applications and consent aren't involved.

  • Consent: Each person consents for their own account. There's no admin step, and Microsoft Entra controls such as Conditional Access and app assignment don't apply.

  • Tools: Personal accounts get the tools in Available capabilities, except the Teams tools, chat_message_search, find_meeting_availability, outlook_find_available_time, outlook_create_filter, outlook_delete_filter, and outlook_set_vacation. read_resource can't read Teams content, SharePoint sites or pages, or meeting transcripts. The sharepoint_* tools work on the person's own OneDrive, including shared items they've added to it, and don't use Sites.Read.All.

  • Write tools: There's no admin setting, so write tools are available once connected. Attribution, rate limits, and the attachment restriction still apply. The "Always allow" limits in Available capabilities don't apply to personal accounts.

  • Permissions: Personal accounts request these Microsoft Graph permissions: User.Read, offline_access, Mail.Read, Mail.ReadWrite, Mail.Send, MailboxSettings.Read, MailboxSettings.ReadWrite, Calendars.Read, Calendars.ReadWrite, Files.Read.All, Files.ReadWrite.All, and People.Read. Sign-in also requests openid and email, so Claude receives the account's email address.

  • Terms: On Free, Pro, Max, and Ultra plans, this connection falls under Anthropic's Consumer Terms of Service and Privacy Policy.

  • Access removal: People disconnect in Customize > Connectors and can remove the permission in their Microsoft account.

  • Data handling: The connector retrieves data on demand and doesn't cache file content. For some files and email attachments, Claude can request the original through the connector and save a copy outside Microsoft 365, in the cloud environment or on the computer where Claude is running. This is rolling out gradually and isn't available to everyone. Your original email and files stay in your Microsoft account, but content Claude retrieves becomes part of your chat. Credentials are encrypted and managed by Anthropic's backend infrastructure, and the connector doesn’t see or store passwords. Tool call results in stored chats are retained.


Certifications

Anthropic has the following certifications:

  • SOC 2 Type II (annual audit)

  • ISO 27001 certified

  • DPA available on Team and Enterprise plans


Additional resources

Did this answer your question?