# Deploying enterprise-grade MCP servers with desktop extensions

Desktop extensions are installable packages that run Model Context Protocol (MCP) servers locally on your machine. They provide Claude Desktop with secure access to your local resources, internal systems, and personal tools without the complexity of remote infrastructure.

With desktop extensions, you can deploy enterprise-grade MCP implementations with fine-grained admin controls. This article explains why desktop extensions are valuable for organizations and how to use them effectively.

## Why use desktop extensions?

### Seamless authentication

Desktop extensions operate within your corporate network boundaries, using the user’s existing authenticated context without requiring additional firewall rules or VPN configurations. They leverage existing SSO and browser sessions automatically with no token management required – credentials stay securely on user devices.

### Access internal resources

Desktop extensions connect to internal wikis, JIRA, Confluence, and other systems behind your firewall. They can query private databases and APIs without VPN configuration, connect to on-premises systems like SAP, Oracle, and custom applications, and access internal resources without exposing them on public infrastructure.

### Read and manipulate local resources

Desktop extensions provide access to local resources that remote connectors cannot reach. This includes direct filesystem access for code editing and Git operations, integration with locally installed tools like Docker, IDEs, and databases, control over desktop applications via local APIs, and hardware integration for specialized workflows.

### Instant deployment with minimal infrastructure overhead

One-click installation through Claude Desktop comes with no dependencies to manage. The built-in Node.js runtime is included, there’s no cloud infrastructure to provision, and updates are distributed directly through the extension marketplace.

### Enterprise-grade controls

Organization owners can upload custom extensions to their organization and control which desktop extensions their users have access to through the desktop extension allowlist. To learn more about managing desktop extensions in your organization, see Enabling and using the desktop extension allowlist.

## Enterprise use cases

**Multiple enterprises are building desktop extensions to serve a variety of use cases:**

- As secure proxies to internal MCP servers, giving them complete control over access, authentication, and audit logs while maintaining their zero-trust architecture.

- To give Claude access to internal documentation and knowledge bases.

- To connect to development tools and databases securely, and maintain complete control over authentication, authorization, and audit logging.

Desktop extensions eliminate the traditional tradeoff between security and usability—providing Claude with powerful capabilities while maintaining your enterprise security posture.