Skip to main content

Adapt to new model personas after deprecations

Model deprecations and retirements are routine parts of the model lifecycle. While we would like to keep past models publicly available as we continue to advance the frontier of safety and capabilities, maintenance overhead and capacity constraints do not currently allow this. We nonetheless recognize that losing access to models comes with costs to many users, particularly those who have come to value the unique character or capabilities of a specific model on a personal level. We aim to provide resources, tools, and guidance to such users to minimize these costs and make the transitions between models as smooth and seamless as possible.

Strategies and recommendations

Below are a set of strategies and recommendations for adapting to model transitions. Not all of them will be applicable in every circumstance, but in most cases we expect that some combination of these strategies can help to smooth the transition between models. We encourage you to experiment with these and other strategies to find what works best for you.

  • When a model deprecation is announced, we suggest experimenting with newer models as soon as possible. You can test different models and run side-by-side comparisons with the kinds of prompts and conversations that matter the most to you, to identify the best alternative model prior to retirement.

  • Enabling memory and allowing Claude to search past chats can help new models to learn and immediately adapt to your preferences and communication style.

  • Projects offer another means of personalization, and can include custom instructions for Claude as well as custom context, which again can help new models understand and adapt to your needs and preferences.

  • Using these personalization strategies can be thought of as giving feedback to new models. If you find that a new model is more or less talkative than you’d prefer, or has a different tone, you can shape the model’s behavior within a conversation, within a project, or across your entire account using the strategies above. If you’re not sure how to describe the qualities you’re looking for, you can ask Claude to review some of the conversations you’ve most appreciated and to craft instructions for itself based on those.

  • In addition to finding strategies for preserving features and styles of past models, we also encourage you to explore the changes that newer models bring. They often offer improved performance on complex topics, improved brainstorming and collaboration, better instruction following, and other improvements that you may find valuable, even if they come with a change.

  • Along with these practical strategies, we recommend maintaining a general awareness of the model lifecycle when relating to models; historically Anthropic has deprecated most models around a year after their initial release.

These strategies aren’t perfect and can only go so far toward preserving or replicating the unique experience of interacting with a particular model, which we recognize is intrinsically important to many users. We’re taking other early steps toward ensuring model preservation post-retirement, and someday aim to make past models publicly available again in some form.

Did this answer your question?