Skip to main content

Use Claude in Microsoft Foundry

Claude Haiku 4.5, Sonnet 4.5, and Opus 4.1 models are available in public preview in Microsoft Foundry, where Azure customers can build production applications and enterprise agents.

This integration enables developers to:

  • Start building immediately: Deploy Claude through Foundry's APIs, tools, and workflows.

  • Use your existing Azure agreements: Claude is eligible for Microsoft Azure Consumption Commitment (MACC), and works with current Azure agreements and billing, eliminating separate vendor approvals.

  • Build in your preferred language: Access Claude using Python, TypeScript, and C# SDKs with Microsoft Entra authentication.

If you need support while using Claude through Microsoft Foundry, review the Azure AI services support and help options. For specific details, including support channels, SLAs, escalation protocols, etc., please consult your Foundry agreement.

Refer to our Claude Docs for more information.

Did this answer your question?