Skip to main content

View usage analytics for Team and Enterprise plans

This article explains how to view and export usage analytics for your organization.

Usage analytics are available to Team plan Owners and Primary Owners, and Enterprise plan Owners, Primary Owners, and Admins. Enterprise Admins can view all analytics except Spend.

Usage analytics help you track team activity, feature adoption, and spend directly from your admin dashboard. You can monitor how your organization uses Claude and export detailed reports for your own analysis.

Primary Owners and Owners can access analytics via dedicated Analytics settings by clicking your initials in the lower left corner and selecting Analytics from the menu. Additionally, the Chat, Claude Code, Claude Design, and Cowork options offer product-specific analytics, and the Surveys option lets you ask users directly about their experience.


Overview

This page includes the following analytics:

Summary

  • Weekly active members

  • PRs created in Code

  • Sessions in Cowork

Who’s using Claude?

  • Active members and assigned seats

  • Groups

  • Members

Use the dropdown on the Active members and assigned seats chart to filter by product, including Claude Design.

How are they using Claude?

  • Adoption level

  • Product stickiness

  • Skills (including cost per use and number of uses)

  • Connectors (including the number of users, plus counts of read and write actions)

  • How agentic is their work? (beta)

What are the results?

  • PRs created

  • Designs created

  • File operations

  • Conversations

  • MCP writes

  • Estimated time saved

How much is Claude costing?

Note: If you're on a seat-based Enterprise plan, spend reports only appear if your organization has enabled usage credits. The spend data covers overage spend only—usage within seat-based allotments isn't included.

This section includes the following analytics:

  • Usage limits

  • Spend concentration

  • Total spend (month-to-date, quarter-to-date, year-to-date, 1 year)—the graph shows your actual spend and list price

  • Spend by model (month-to-date, quarter-to-date, year-to-date, 1 year)

Note: For a view of how spend limits are affecting your organization, you can also check the Blocked by a spend limit section at the top of Organization settings > Usage. Blocked by a spend limit is built for usage-based Enterprise plans. Orgs without usage-based seats only see how many members are blocked or near their limit right now. Learn more about monitoring usage and spend on Enterprise plans.

Export a spend report

You can export a detailed spend report as a CSV file. The report provides per-user, per-model visibility into token usage and estimated spend within a selected time period, updated daily.

To export spend data:

  1. Scroll down to the How much is Claude costing? section.

  2. Click the "Export spend report" button.

  3. Select a time period: MTD, Last Month, Last 90 Days, or Custom.

  4. If you select "Custom," choose your start and end dates. You can go back up to 90 days, and the most recent data available is from yesterday.

  5. Click "Download."

What's included in the report?

Each row in the CSV represents a specific person's usage of a specific model, with spend summed across the entire date range selected for the export. The report includes the following fields:

  • User's email

  • Account UUID

  • Product (such as Chat, Claude Code, Cowork, or Office Agents)

    • Office Agents aggregates usage from the Claude add-ins for Excel, PowerPoint, and Word.

  • Model and model family

  • Request count (total_requests)

    • The count of individual API calls made to Claude. Each time an app or user sends a message and gets a response, that counts as a request.

  • Prompt tokens (total_prompt_tokens)

    • The number of tokens consumed by the input side of each request. This includes system prompts, conversation history, user messages, tool definitions, etc.

  • Completion tokens (total_completion_tokens)

    • The number of tokens generated by Claude when it responds, including extended thinking tokens.

  • Net spend (total_net_spend_usd)

    • Your cost (in USD) after any discounts, credits, or negotiated rates are applied. This is what you actually spent.

  • Gross spend (total_gross_spend_usd)

    • Your cost (in USD) before any discounts or credits.

Analytics chat, the Analytics API, and exported spend reports from the analytics dashboard should closely match your invoice. Spend grouped by project tag may not match. The cost and usage endpoints of the Analytics API export include both discounted price and list price.

Note: Some activity previously grouped under Claude Code, including Code Review and security features, now appears as separate line items.

Important: Spend data refreshes daily and has a one-day delay. For usage-based Enterprise plans, the export captures your organization's full usage. For seat-based Enterprise plans with usage credits enabled, the export only reflects spend that exceeds your seat allotment.


Claude Chat

Navigate to Analytics > Claude Chat to view usage and activity metrics for your organization. This page includes the following analytics:

Chats

  • Chats per day

  • Percentage of users with 1 or more chat

  • Total number of chats (1 week, 1 month, 3 months, 1 year)

  • Top members by chats

Note: These metrics cover classic projects only. Activity in the new version counts toward the product it bills to, without a per-project breakdown in the dashboard.

Projects

  • Projects created per day

  • Percentage of users with 1 or more project

  • Projects listed with the number of users, conversations, and messages associated with each one.

  • Top members by project usage

Artifacts

  • Artifacts created per day

  • Percentage of users with 1 or more artifact

  • Top 10 users by artifacts generated (month-to-date, quarter-to-date, year-to-date, 1 year)

For views and reuses of artifacts on Explore, owners can see Explore usage in Organization settings > Artifacts.


Claude Code

Navigate to Analytics > Claude Code to view usage and value metrics for Claude Code across your organization. The page has three tabs.

Productivity

  • PRs with Claude Code

  • LOC with Claude Code

  • Adoption

  • Total PRs per user

  • Pull requests / lines of code

  • Suggestion accept rate

  • Lines of code accepted

  • Leaderboard (Pull requests / lines of code) with an option to export users

Usage

  • Users with skills

  • Known MCP servers

  • Top skills

  • Top MCP servers

  • Tool usage

  • Feature adoption

  • Sessions by agent type

Usage data refreshes daily.

Value

  • Estimated productivity lift

  • Time recovered (annual)

  • Cost per commit

  • Cost per PR

  • Cost per session

  • Top spenders

  • Spend concentration

  • Automation leverage

  • Observed metrics

  • Calibrations

Every formula on the Value tab is shown inline, and you can adjust the inputs to match your organization's assumptions.

For contribution metrics, GitHub setup, and per-developer detail, refer to Claude Code usage analytics.


Claude Design

Navigate to Analytics > Claude Design to view usage and activity metrics for Claude Design across your organization. This page includes:

  • Daily, weekly, and monthly active users

  • An active users chart showing daily and weekly trends (1 week, 1 month, 3 months, 1 year)

Data is shown in UTC and refreshes daily.

Note: Claude Design must be enabled for your organization. On Enterprise plans with the Analytics API enabled, Claude Design analytics are also available in the Analytics API.


Cowork

Navigate to Analytics > Cowork to view usage and activity metrics for Claude Cowork across your organization. This page includes:

  • Cowork sessions per day

  • Percentage of users with one or more Cowork sessions

  • Daily, weekly, and monthly active Cowork users

Note: Cowork analytics are available alongside Chat and Claude Code data in the Analytics API.


Surveys

Navigate to Analytics > Surveys to ask users short, in-product questions about what they're getting out of Claude and review the aggregated answers. Surveys appear to users as a small card in Cowork or chat, and results include response rates, a breakdown by surface and group, and a CSV export per survey. Learn more about creating surveys for your organization.


View your own usage as a member

If you’re on a usage-based seat on an Enterprise plan, you can go to Settings > Usage in Claude on the web or Claude Desktop to see your own usage. This page shows only your own usage.

Your organization's admins may also see your usage in analytics and spend reports. Seeing your usage doesn’t change your limits, plan, or billing.

Settings > Usage shows:

  • Your spend this month, any monthly spend limit set for you, and when it resets

  • An hourly view of when you used Claude this week and, if you also used Claude last week, how the two weeks compare

  • Your share of requests by product and by model this month

  • Your skills ranked by estimated spend

  • Your daily spend by product

  • The devices signed in to your account (you can sign out of other browsers and apps listed there)

Spend this month and daily spend show your usage as it counts toward your spend limit. They aren’t billed amounts and can differ from your organization’s invoice.

Note: Recent usage can take a few hours to appear in the hourly view. The "Spend by skill" section shows the current month through yesterday, and its costs are estimates, not what your organization is billed. Spend by skill and daily spend appear only for organizations on usage-based billing. If your organization has turned off Member analytics, you won’t see the hourly view or the breakdowns.

Note: This view is for usage-based seats. Seat-based users and users in organizations with FERPA or HIPAA protections see a different Settings > Usage page.


Turn individual usage analytics on or off

Note: The Member analytics toggle is available to Enterprise organizations on usage-based billing. It doesn’t appear for Team plan organizations or for seat-based Enterprise organizations.

Owners, Primary Owners, and custom roles with the Billing permission set to "Can manage" can use the Member analytics toggle to control whether members see the hourly view and usage breakdowns in Settings > Usage. The setting applies to the whole organization.

To turn individual usage analytics on or off:

  1. Find the Member analytics toggle.

  2. Switch it on or off.

When it’s off, users no longer see the hourly view, the comparison with last week, their daily spend, or which products, models, and skills they use. They still see their spend this month, any spend limits, and their signed-in devices.

Note: Member analytics has been on by default since July 11, 2026. To keep users from seeing these breakdowns, turn the setting off.


Access your analytics data programmatically

If you’re on an Enterprise plan and want to pull analytics data into your own dashboards or reporting tools, the Analytics API gives you programmatic access to the same usage and engagement metrics available in the analytics dashboard. To get started, refer to our Analytics API docs.

Important: Only your organization's Primary Owner can enable the Analytics API and create Analytics API keys, from Organization settings > API: under APIs, turn on Analytics API; under Keys, click "+Create key" and select the read:analytics scope. Owners and Admins don't see the Analytics API on that page at all. That's expected, not a permissions error—ask your Primary Owner to enable it and create the key.

Did this answer your question?