Skip to main content

Claude in Chrome troubleshooting

This article helps you resolve common issues with Claude in Chrome and explains how to provide feedback.

Availability

Claude in Chrome is available on paid plans (Pro, Max, Ultra, Team, and Enterprise), in the Chrome side panel, Claude Cowork, and Claude Code. The side panel runs as a Claude Cowork session. On Enterprise plans, this requires an owner to enable Claude in Chrome and Cowork in the cloud; until then, the side panel uses the classic experience.

The side panel looks different than it used to

On Pro, Max, Ultra, and Team plans, and on Enterprise plans where an admin has enabled it, the side panel now runs as a Claude Cowork session, so it uses the same interface as Cowork on the web and desktop. Your conversations are saved to your history and can be reopened on your other devices. The Cowork side panel also defaults to "Automatically approve" mode, so Claude works continuously and pauses only when an action needs your approval.

I don't see the Cowork side panel

If you're on an Enterprise plan, the Cowork side panel requires your admin to enable Cowork in the cloud and Claude in Chrome for your organization. Contact your admin, or see Claude in Chrome admin controls.

Claude can't see the webpage

  • Refresh the page and ensure the extension is enabled.

  • Check that you've granted permission for the current site.

  • Some sites with heavy JavaScript may require a moment to fully load.

Actions aren't working correctly

  • Ensure you're using the latest version of Chrome.

  • Disable other extensions that might interfere with webpage interaction.

  • Try refreshing the page and starting the task again.

Extension won't install or sign in

  • Verify you have an active paid plan subscription (Pro, Max, Ultra, Team, or Enterprise).

  • If you're on a Team or Enterprise plan, confirm with your admin that the extension is enabled for your organization.

  • Clear your browser cache and cookies for claude.ai (see Delete cookies from a site).

  • Try signing out and back into your Claude account.

Performance issues

  • Close unnecessary tabs to free up browser resources.

  • Consider breaking complex tasks into smaller steps.

Claude can't access a website

  • Check that you've granted permission for the site (see Claude in Chrome permissions guide).

  • The site may be in Claude's default blocked categories (financial services, banking, investment platforms, cryptocurrency exchanges, adult content, pirated content).

  • If you're on a Team or Enterprise plan, your admin may have restricted access to this site. Contact your admin for more information.

The extension won’t connect to Claude Desktop or Claude Code

  • Start by restarting or updating the Chrome extension if it isn’t connecting to Claude Code or Claude Desktop.

  • If the Claude in Chrome toggle isn’t active in your desktop app Connector settings, restart or update Claude Desktop.

  • Restart or update Claude Code if the extension won’t connect to it.


Usage limits

Usage limits apply across different interfaces, so using Claude in Chrome will count against the same plan limits that apply to Claude or Claude Code. Browser interactions are more compute-intensive than regular chats with Claude, so you can expect the extension to use more of your limit. With the long-running workflow capabilities, tasks can continue for extended periods, which may use more of your usage allocation.


Give feedback

Your feedback directly shapes how we improve Claude's browser capabilities and safety measures.

How to report issues

  • Thumbs up/down on Claude's responses in the side panel.

  • Report suspected prompt injection if Claude behaves unexpectedly.

  • Contact Support for technical issues or account problems.

What we're learning

  • Which websites work best with Claude

  • Common failure modes and how to prevent them

  • Most valuable use cases for browser use

  • Effective safety measures that don't disrupt workflow

  • Types of attempted malicious attacks

Note: Features and functionality may change as we develop this feature based on user feedback and safety considerations.

Did this answer your question?