Skip to main content

Claude in Chrome troubleshooting

This article helps you resolve common issues with Claude in Chrome and explains how to provide feedback.

Availability

Claude in Chrome is available on paid plans (Pro, Max, Ultra, Team, and Enterprise), in the Chrome side panel, Claude Cowork, and Claude Code. The side panel runs as a Claude Cowork session. On Enterprise plans, this requires an owner to enable Claude in Chrome and Cowork in the cloud; until then, the side panel uses the classic experience.

The side panel looks different than it used to

On Pro, Max, Ultra, and Team plans, and on Enterprise plans where an admin has enabled it, the side panel now runs as a Claude Cowork session, so it uses the same interface as Cowork on the web and desktop. Your conversations are saved to your history and can be reopened on your other devices. The Cowork side panel also defaults to "Automatically approve" mode, so Claude works continuously and pauses only when an action needs your approval.

I don't see the Cowork side panel

If you're on an Enterprise plan, the Cowork side panel requires your admin to enable Cowork in the cloud and Claude in Chrome for your organization. Contact your admin, or see Claude in Chrome admin controls.

Claude can't see the webpage

  • Refresh the page and ensure the extension is enabled.

  • Check that you've granted permission for the current site.

  • Some sites with heavy JavaScript may require a moment to fully load.

Actions aren't working correctly

  • Ensure you're using the latest version of Chrome.

  • Disable other extensions that might interfere with webpage interaction.

  • Try refreshing the page and starting the task again.

Extension won't install or sign in

  • Verify you have an active paid plan subscription (Pro, Max, Ultra, Team, or Enterprise).

  • If you're on a Team or Enterprise plan, confirm with your admin that the extension is enabled for your organization.

  • Clear your browser cache and cookies for claude.ai (see Delete cookies from a site).

  • Try signing out and back into your Claude account.

Performance issues

  • Close unnecessary tabs to free up browser resources.

  • Consider breaking complex tasks into smaller steps.

Claude can't access a website

  • Check that you've granted permission for the site (see Claude in Chrome permissions guide).

  • The site may be in Claude's default blocked categories, such as adult content or pirated content.

  • If you're on a Team or Enterprise plan, your admin may have restricted access to this site. Contact your admin for more information.

The extension won’t connect to Claude Desktop or Claude Code

  • Start by restarting or updating the Chrome extension if it isn’t connecting to Claude Code or Claude Desktop.

  • If the Claude in Chrome toggle isn’t active in your desktop app Connector settings, restart or update Claude Desktop.

  • Restart or update Claude Code if the extension won’t connect to it.


Usage limits

Usage limits apply across different interfaces, so using Claude in Chrome will count against the same plan limits that apply to Claude or Claude Code. Browser interactions are more compute-intensive than regular chats with Claude, so you can expect the extension to use more of your limit. With the long-running workflow capabilities, tasks can continue for extended periods, which may use more of your usage allocation.


Give feedback

Your feedback directly shapes how we improve Claude's browser capabilities and safety measures.

How to report issues

  • Thumbs up/down on Claude's responses in the side panel.

  • Report suspected prompt injection if Claude behaves unexpectedly.

  • Contact Support for technical issues or account problems.

What we're learning

  • Which websites work best with Claude

  • Common failure modes and how to prevent them

  • Most valuable use cases for browser use

  • Effective safety measures that don't disrupt workflow

  • Types of attempted malicious attacks

Note: Features and functionality may change as we develop this feature based on user feedback and safety considerations.

Did this answer your question?