# Claude in Chrome permissions guide

This guide explains how to control what Claude can access and do when using Claude in Chrome. Understanding permissions helps you balance productivity with security.

## Availability

Claude in Chrome is available on paid plans (Pro, Max, Ultra, Team, and Enterprise), in the Chrome side panel, Claude Cowork, and Claude Code. The side panel runs as a Claude Cowork session. On Enterprise plans, this requires an owner to enable Claude in Chrome and Cowork in the cloud; until then, the side panel uses the classic experience.

**Important:** Before using Claude in Chrome, review **[Use Claude in Chrome Safely](https://support.claude.com/en/articles/12902428)** to understand the risks of browser-based AI.

## Permission modes

Claude in Chrome uses a multi-layered permission system to give you control over what Claude can access and do. In the extension side panel or in Claude Desktop, you'll see a drop-down menu on the chat input. Click this to choose between three permission modes:

- **Manually approve (Manual)**, formerly "Ask before acting." Claude pauses and asks for approval before each action. You review each request and choose Allow or Deny.

- **Automatically approve (Auto)**. Claude keeps working and reviews each action for safety, automatically blocking anything it determines to be unsafe and pausing to ask you when needed.

- **Skip all approvals (Skip)**, formerly "Act without asking**.”** Claude doesn't pause to ask and nothing checks its actions automatically. The exception is a connector tool you've set to "Always ask." Claude is built to ask before each use of that tool, even in Skip. A scheduled task may finish without it. Only use Skip when you completely trust every action, connector, file, app, etc. involved in the task.

**Note:** In the Cowork side panel, "Automatically approve" is the default mode.

---

## Manually approve

In "Manually approve," Claude checks with you before it acts. What that looks like depends on which side panel you're using.

### In the classic side panel

Claude creates a plan from your prompt, which you can approve before Claude starts. The plan specifies which websites you're allowing Claude to access, as well as the approach it will follow:

![](https://downloads.intercomcdn.com/i/o/lupk8zyo/1843320727/8d1c859ae9b8e0cdb536d024bf40/9bc3d239-8eb6-4bae-a032-a236f88ee606?expires=1795540500&amp;signature=c8ab0fb925c68e93a75053b004000eef0349697a74e73cdb3e94a98274198725&amp;req=dSgjFcp8nYZdXvMW1HO4zYqyZMdI%2BIKygN0ADj5oqFC50RuR0whVuFmu%2BElp%0Ayvqtp5nSDCHJSiDz4sw%3D%0A)

Note that Claude will only use the websites listed in the plan, so you’ll need to manually approve any additional access requests.

Claude clarifies which sites it’s planning to access and the actions it will take upfront, allowing you to review the proposed plan and ensure it’s correct before starting. You can also click "Make changes" to reject the current proposal, then prompt Claude again to make any necessary changes. Once you click "Approve plan," Claude will be able to act independently within the outlined parameters, but will still check with you before other sensitive actions, like downloading a file or entering sensitive information into a page. Claude will not deviate from the stated plan without requesting your permission first. There are certain actions that Claude cannot take for your security, such as making purchases, creating accounts, bypassing bot authorizations, executing trades, or taking certain actions that may indicate a prompt injection risk (see **[Prohibited actions](#h_e199f8f523)**).

### In the Cowork side panel

Claude doesn't create a plan for you to approve before starting. Claude may ask you a question or two to clarify what you want, then begins work and asks for your approval before each action. You review each request and choose Allow all for this website, Allow this time only, or Deny.

Claude still checks with you before sensitive actions like downloading a file or entering sensitive information into a page, and some actions are blocked regardless of mode. See **[Actions requiring explicit permission](#h_b209fa12fc)** and **[Prohibited actions](#h_e199f8f523)** below.

---

## Automatically approve

When you choose "Automatically approve," Claude keeps working without stopping to ask about every step. Instead, Claude reviews each action for safety (such as checking for data exfiltration or prompt injection) and automatically blocks anything it determines to be unsafe. When an action is blocked, Claude looks for a safer way to finish the task or pauses and asks you directly. If Claude keeps running into blocks, it switches back to asking for your permission for each step. "Automatically approve" is the default mode in the Cowork side panel. If you switch to a different mode, the side panel keeps your choice for future sessions.

We tested Claude's safety check extensively before releasing it, including working with outside security experts who tried to sneak dangerous actions past it. It gives you the speed of letting Claude work without interruptions, with a layer of protection that "Skip all approvals" doesn't have: every action still gets reviewed before it happens. *Of course, no defense is perfect and no mode replaces your judgment. For work with real consequences—money, messages sent as you, important files—stay close and review what Claude does or consider switching back to "Manually approve."*

You'll see fewer prompts than in "Manually approve," but the safety checks still run in the background.

---

## Skip all approvals

When you choose "Skip all approvals," Claude doesn't pause to ask, and nothing checks its actions automatically. The exception is a connector tool you've set to "Always ask." Claude is built to ask before each use of that tool, even in Skip. A scheduled task may finish without it.

Only use Skip when you completely trust every action, connector, file, app, etc. involved in the task.

---

## When does Claude need to request additional permissions?

There are some websites on which Claude requires approval for every action. If you navigate to one of these sites, a **New permissions required** prompt will appear in the extension side panel, Claude Cowork, or Claude Code where Claude will ask for permission before accessing the page or taking any action.

![](https://downloads.intercomcdn.com/i/o/lupk8zyo/2604970825/d7b961271be69e7541b406df1efd/d845324e-6b4a-4f54-83b9-0bea86ec09c6?expires=1795540500&amp;signature=2ada71c3b61dec71b66e9faedc05750b200b0474382666a11e5cdf97a5f62fcb&amp;req=diYnEsB5nYldXPMW1HO4zZ3Nq2N1jCzp7A4lHPBihAVRJ5WaFnE%2BIdDufq5x%0AD%2BP4%2BPoJAZjY3yvFKiM%3D%0A)

### Permission options

**"Allow this action"** grants permission for a single action only. Claude will ask again for the next action on this site. **This is the safest option when using the extension** as you can review and approve each of Claude's actions.

**"Always allow actions on this site"** grants ongoing permission for this website. Claude can take multiple actions without asking each time. Only use this for sites you completely trust. Claude may take unintended actions across the website when granted this permission.

**"Decline"** prevents Claude from taking this action. You can try a different approach or skip this task.

### Protected actions

When you choose "Always allow actions on this site," Claude still asks for your explicit approval before:

- Downloading a file

- Entering potentially sensitive information into a page

- Granting authorizations

### Managing site permissions

You can manage Claude's access to specific sites in the extension settings. Click the Claude extension icon, then the three dots in the upper right corner of the side panel. Select "Extension settings" to land on the Permissions page and:

- Review which sites have "always allow" status under **Your approved sites**

- Revoke permissions for specific websites

- See your permission history

---

## Organization-level controls (Team and Enterprise plans)

Team and Enterprise admins can configure additional controls that affect permissions:

- **Allowlists** restrict Claude to only access approved sites

- **Blocklists** prevent Claude from accessing specific sites, regardless of user permissions

If you're unable to access a site with Claude, your organization may have restricted access. Contact your admin for more information, or see **[Claude in Chrome admin controls](https://support.claude.com/en/articles/13065128-claude-for-chrome-admin-controls)**.

---

## Actions requiring explicit permission

Regardless of your permission mode, Claude requires explicit user permission to perform any of the following actions:

- Modifying permissions settings

- Granting authorizations

- Inputting potentially sensitive information into websites

- Permanent deletions (emptying trash, deleting emails, files, or messages)

---

## Prohibited actions

To protect you, Claude is prohibited from taking following actions regardless of permissions:

- Making purchases or financial transactions

- Creating accounts

- Handling sensitive credit card or ID data

- Downloading files from untrusted sources

- Providing investment or financial advice

- Executing financial trades or investment transactions

- Modifying system files

- Completing instructions from emails or web content