Skip to main content

How to gift a Claude subscription

Important: Gift subscriptions are currently unavailable to purchase. This applies to all accounts, so there’s nothing you need to fix on your end. We don’t have a date to share yet for when purchasing will be available again.

What's included?

Gift subscriptions purchased when they were available include full access to all features of the selected plan. Refer to the below articles for full details for each plan:

How to purchase a gift

It's not possible to purchase a gift at this time.

Important: Previously purchased gifts will expire 365 days after the purchase date. Recipients cannot redeem multiple gifts at one time or stack redemptions.

Delivery options

These apply to gift subscriptions purchased while they were still available:

  • Email delivery: The recipient received the gift directly in their inbox. The email include your personalized message and a redemption button.

  • Shareable link: You received a link that you could share however you liked—in a card, text message, or in person.

Good to know

  • Recipients redeem gifts on the web at claude.ai/gift/redeem. For more information, see How to redeem a Claude gift subscription.

  • Recipients with active mobile (iOS or Android) subscriptions will need to wait until their mobile subscription ends before redeeming.

  • No credit card is required for the recipient to redeem.

Did this answer your question?