Skip to main content

How to redeem a Claude gift subscription

Someone sent you a Claude gift subscription—here's how to redeem it and start using Claude.

How to redeem your gift

  1. Open the gift email or link you received.

  2. Click “Redeem your gift.”

  3. Sign in to your Claude account, or create a new account if you don't have one.

  4. Confirm redemption.

  5. You can also redeem directly at claude.ai/gift/redeem and enter your gift code.

Important: Your gift will expire 365 days after the purchase date. It’s not possible to redeem multiple gifts at one time or stack redemptions.

What happens when you redeem

Your experience depends on your current subscription status:

If you're a new or free user: Your account is upgraded to the gifted plan immediately. You'll have full access for the duration of the gift.

If you're a Pro subscriber (web) and receive a Pro gift: Your Pro subscription is extended by the gift duration.

If you're a Pro subscriber (web) and receive a Max gift: You're upgraded to the Max plan for the gift duration. When the gift ends, your Pro subscription resumes. Any unused time from your Pro billing cycle is added as account credit.

If you're a Max subscriber (web) and receive a lower-tier gift: The gift value is converted to account credit, which is automatically applied to your future invoices.

If you're a Max subscriber (web) and receive the same or higher Max tier: Your Max subscription is extended or upgraded accordingly.

Mobile Subscribers

If you have an active subscription through the iOS App Store or Google Play Store, you'll need to wait until that subscription ends before you can redeem a gift subscription. Gift subscriptions can only be redeemed on the web.

Your gift won't expire while you wait—you can redeem it once your mobile subscription ends.

Troubleshooting

I don't see the redemption email

Check your spam or junk folder. If you still can't find it, ask the person who sent the gift to confirm your email address or resend the gift link.

I'm getting an error when trying to redeem

Make sure you're signed in to Claude on the web (not the mobile app).

Can I use the gift on a different email address?

The gift can be redeemed by any Claude account, regardless of which email received the gift.

Did this answer your question?