Skip to main content

Understanding your billing address and tax calculation

Your billing address determines how taxes are calculated on your Claude purchases. This address should represent the primary place of business receiving the product.

How billing addresses work by plan type

Pro, Max, and self-serve Team plans

Your billing address is automatically set to match your payment method's billing address. To update it, navigate to Settings > Billing and click “Update” to the right of your current payment method.

Sales-assisted Team plans and Enterprise plans

You can update your billing address directly in Settings → Billing → Billing Addresses. Changes take effect immediately for future invoices.

API (usage tier 1-4 / self-serve)

Your billing address is tied to your payment method. Update your payment method by navigating to Settings > Billing in the Claude Console and clicking the pencil icon to the right of your current card number to change your billing address.

Paid API contracts

You can update your billing address directly in the Claude Console under Settings → Billing → Billing Addresses.

Requesting a different billing address

If you need a billing address that differs from your payment method address, contact our Support team with documentation verifying your primary business location:

  • Non-US customers: VAT registration certificate matching your requested location

  • US customers: State of incorporation, business license, or tax ID documentation

Once verified, your billing address won't automatically update when you change payment methods.

Did this answer your question?