Skip to main content

Team plan billing FAQs

What payment methods can I use to pay for the Team plan?

Accepted payment methods are credit, debit, or prepaid cards. Other forms of payment, including ACH bank transfers, are not accepted at this time.

How do I update my billing information and payment method?

An organization Owner can update your Team plan’s payment method by navigating to Organization settings > Billing.

Note: Your billing address determines your tax jurisdiction. See Understanding your billing address and tax calculation for details on how to view or update your billing address.

How can I change my billing email address?

Your organization's billing address determines where your invoices are sent. You can request to change this email address, or add additional billing email addresses, by contacting our Support team. Note that an organization Owner must authorize any changes to your billing address. For additional invoice recipients, the account Owner must be copied on the request. Once approved, all future invoices will be sent to the new email address(es).

How can I use a different name on my invoices?

If you want to use a name other than the one tied to your payment method, an organization Owner should check the "Use a different name on invoices" box when adding or updating your payment method in Organization settings > Billing:

When will I be billed?

Your payment method on file will be charged at the beginning of your billing cycle. The amount is based on the number of seats on your plan at the beginning of the billing cycle. If you add members or upgrade seats during the billing cycle, you'll be charged the prorated amount immediately. Removing members doesn't generate a credit or refund. The seat becomes available to assign to someone else.

See How is my Team plan bill calculated? for more information about Team plan pricing.

Where can I see my monthly API credits?

In the Claude Console. All credits appear under Settings > Billing in your linked Console organization, with their amount and expiry date. Usage is never charged to your Claude plan. Learn more about monthly API credits for Max, Ultra, and Team plans.

Where can I find the invoice or receipt for my Team plan payment?

An organization owner can follow these steps to access invoices:

  1. Find the Invoices section.

  2. Click the "View" button next to the invoice you want to open.

  3. A new Stripe tab will open.

  4. Click "Download invoice."

All invoices are automatically emailed to your organization's billing email address(es), so recipients can also search using the subject line "Your receipt from Anthropic" to find previous invoice emails.

My organization is tax-exempt; how can I remove the tax from our monthly invoices for our Team plan account?

It's not currently possible to create a tax-exempt Team plan account while signing up. However, after subscribing to the Team plan, you can send your tax-free verification document to our Support team for review. After our Billing team reviews the document, we can manually mark your billing account as exempt and issue a credit note to refund any tax charges.

Please click on the message icon in the bottom right of our Help Center to contact our Support team and share the relevant documentation.

My Team plan access is no longer active and I want to resubscribe.

An organization owner can resubscribe for Team plan access by navigating to Organization settings > Billing.

What happens to my Pro, Max, or Ultra subscription when I upgrade to Team?

When you upgrade from Pro, Max, or Ultra to Team in place, if you bought it directly from us, your individual subscription is cancelled automatically and you receive a prorated refund for the unused portion of your billing period. The refund is issued about 24 hours after your Team payment goes through, and depending on your bank, it can take several more business days to appear on your statement. For Google Play purchases, we ask Google Play to cancel your subscription and refund your unused time. Refunds usually take one to two weeks. Check Google Play, and cancel there if your plan is still active. Any unused credits you bought directly from us are refunded.

If you signed up for Pro, Max, or Ultra through the Apple App Store, in-place upgrades work differently. For more information, refer to Get started with the Team plan.

If you'd rather keep your personal subscription active, check the opt-out box (Keep your personal account separate) in the team-creation flow when you upgrade.

Did this answer your question?