Skip to main content

Access the Compliance API

The Compliance API lets your organization programmatically pull activity feed events, chat data, and file content across all your Claude deployments. Use it to monitor, audit, and meet compliance requirements with your own tools.

The Compliance API is available to Enterprise plan organizations and to Claude Platform customers in Claude chats. Organizations on Anthropic’s dedicated government deployments, such as Claude for Government, use a separate Compliance API.

Important: For Claude Enterprise organizations, only your organization's Primary Owner can enable the Compliance API, from Organization settings > API. You can create a key on the same page by clicking "+Create key" under Keys. Owners can create keys limited to their own organization. If your parent organization is enrolled in Centralized Management, a parent Owner creates keys that cover every linked organization at admin.claude.com > API keys. Owners see this page but not the Compliance API toggle—only the Primary Owner can turn the API on or off. Admins don't see the page at all. If your organization is linked to a parent organization, the parent organization's Primary Owner enables it and the setting applies to every linked organization. If your parent organization is enrolled in Centralized Management, a parent Owner turns it on at admin.claude.com > API keys.

Compliance API technical documentation

For setup instructions, endpoints, and reference material, including how to enable the API and create access keys to start pulling data, see the Compliance API documentation on Claude Platform Docs.

Compliance API security integrations

Security and compliance platforms have built integrations on top of the Claude Compliance API, so your team can monitor Claude activity within the tools you already use. Learn more about Compliance API integrations.

Audit log events in the Compliance API

The Compliance API now includes audit log events, giving you a full view across all your Claude deployments. To see which events are recorded via audit logs, see How to access audit logs.

Did this answer your question?