Skip to main content

How to get support for Claude for Government

Please note: This page is hosted outside of Claude for Government's FedRAMP boundary. Don't share sensitive information with our AI support bot.

This article explains how Claude for Government Admins can contact Anthropic Support. We've designed a specialized process to ensure your sensitive information remains secure while providing you with the help you need. Learn more about setting up and managing your agency’s deployment in the Claude for Government documentation.

How to get started

Claude for Government Desktop Org Admins or Tenant Admins can click "Support" at the bottom of the Claude for Government admin portal. This will open a help center article with a messenger icon in the lower right corner. Click "Send us a message" to initiate the support process.

Note: Only Claude for Government Desktop Org Admins and Tenant Admins can access this prioritized support path. If you have a different role and need to contact Support, please have an Org Admin or Tenant Admin submit the request on your behalf.

Did this answer your question?