# Claude in Chrome admin controls

This article explains how Team and Enterprise owners can manage Claude in Chrome for their organization. Claude in Chrome is a browser extension that allows Claude to read, click, and navigate websites on behalf of your users. As an owner, you control whether the extension is available for users to install and which sites they can access.

## Availability

Claude in Chrome admin controls are available for Team and Enterprise plans. The side panel runs as a Claude Cowork session on Pro, Max, Ultra, and Team plans. On Enterprise plans, it runs as a Cowork session once you've enabled it for your organization. See **[Enable the Cowork side panel](#h_bdb63199e1)** below. Where the Cowork side panel isn't enabled, users have the classic side panel, and your existing organization settings apply to it unchanged.

## Access Claude in Chrome settings

To manage Claude in Chrome settings for your organization:

1. Sign in to Claude with your Owner or Primary Owner account.

2. Navigate to **[Organization settings > Claude in Chrome](https://claude.ai/admin-settings/browser-extension)**.

## Enable or disable the extension

**Important:** Before enabling Claude in Chrome for your organization, review **[Use Claude in Chrome safely](https://support.claude.com/en/articles/12902428)** to understand the risks of browser-based AI, including the prompt injection classifiers, the safeguards in place, and remaining risks.

Use the **Enable for your team** toggle to enable or disable Claude in Chrome for your entire organization.

- **Team plans:** The extension is enabled by default. Disable it if you prefer users not to have access.

- **Enterprise plans:** The extension is on by default unless you've already disabled it. In organizations that have enabled HIPAA, the Claude in Chrome extension stays off until an Owner turns it on in **[Organization settings > Claude in Chrome](https://claude.ai/admin-settings/browser-extension)**.

Claude in Chrome and Claude Cowork are managed separately. Enabling Claude in Chrome for your organization lets users use the extension. Whether Claude can use it within Cowork is a separate capability setting, and users' browsers still need the extension deployed or installed. Cowork also has a browser built into the Claude Desktop app that doesn't require the extension; it's on by default on Enterprise plans and managed from **[Organization settings > Capabilities](https://claude.ai/admin-settings/capabilities)**. You can enable Claude in Chrome, the built-in browser, both, or neither. For Cowork admin settings, see **[Use Claude Cowork on Team and Enterprise plans](https://support.claude.com/en/articles/13455879-use-claude-cowork-on-team-and-enterprise-plans)**.

**Note:** When you enable the extension for an Enterprise organization, users are not automatically notified. You may want to communicate availability through your internal channels.

## Configure site access

Use allowlists and blocklists to control which websites Claude can access when it's working in Claude in Chrome or the Cowork built-in browser. The same list governs both, so there's no separate list to maintain for the built-in browser.

**Allowlist:** Specify which sites Claude is permitted to access by adding them to the allowlist.

**Blocklist:** Specify sites Claude should never access, regardless of other settings, by adding them to the blocklist. This adds an extra layer of protection beyond **[Claude's default blocked categories](https://support.claude.com/en/articles/12902428-using-claude-for-chrome-safely#h_34f8d5ca87)**.

**Recommendation:** Start with a more restrictive allowlist for the security of your organization's data, then expand access over time as you become comfortable with the extension's behavior.

**Note:** The allowlist and blocklist govern what URLs Claude can navigate to and act on. If a user manually types a blocked URL into the built-in browser, the page still loads with a "This site is blocked by your organization's policy" banner and Claude's tools are disabled on that page.

## Enable the Cowork side panel

On Enterprise plans, the Claude in Chrome side panel can run as a Claude Cowork session once it’s enabled for your organization. Side panel sessions are saved to users' history, move with them across surfaces, and support their skills, plugins, and connectors. Until you enable it, users see the classic side panel.

With the HIPAA configuration applied to Claude Code (local mode) and Cowork (local mode), Cowork in the cloud isn't available, so users keep the classic side panel.

**To turn on the Cowork side panel for your organization:**

1. Enable Cowork in the cloud for your organization in **[Organization settings > Cowork](https://claude.ai/admin-settings/cowork)**. See **[Use Claude Cowork on Team and Enterprise plans](https://support.claude.com/en/articles/13455879)**.

2. Navigate to **[Organization settings > Claude in Chrome](https://claude.ai/admin-settings/browser-extension)** and toggle **Enable for your team** on.

3. Deploy the extension through your Chrome management tools, or have users install it from the **Chrome Web Store**.

If your organization already uses Claude in Chrome, users will see the Cowork side panel automatically once you enable Cowork in the cloud. Users don’t need to reinstall anything.

## Control password manager access

1Password for Claude lets macOS users complete tasks that require signing in, with 1Password filling the credential directly on the page so Claude never sees the password or one-time code. The integration is off by default for your organization.

Once enabled, eligible users will see the integration surfaced in Claude Desktop. Users also need the 1Password desktop app, the 1Password browser extension, Claude Desktop, and Claude in Chrome installed on a Mac. For setup details and requirements, see **[Get started with 1Password for Claude](https://support.claude.com/en/articles/15936181)**.

## Manage user access on Claude Desktop

Users with both Claude in Chrome and Claude Desktop installed will now have the option to start a task on the desktop app and let it handle work in the browser without switching windows.

If you want to disable this for members of your organization, you can toggle the extension off entirely, or edit your Enterprise configuration.

**Disable the Chrome extension in organization settings:**

1. Sign in to Claude with your Owner account.

2. Navigate to **[Organization settings > Claude in Chrome](https://claude.ai/admin-settings/browser-extension)**.

3. Toggle the extension off.

Alternatively, disable `isLocalDevMcpEnabled` in **[your Enterprise configuration](https://support.claude.com/en/articles/12622667-enterprise-configuration)**.

## Deployment options

Once enabled, users can access Claude in Chrome in two ways:

- **Self-service:** Users install the extension themselves from the **[Chrome Web Store](https://chromewebstore.google.com/detail/claude/fcoeoabgfenejglbffodgkkbkcdhcgfn)**.

- **Managed deployment:** Use your existing Chrome management tools (Google Workspace admin console or MDM) to deploy the extension to specific users or groups.

Most Enterprise organizations already have Chrome extension management in place. You can use these existing controls to limit which employees can install the extension during a pilot phase.

## Run a pilot

To test Claude in Chrome with a subset of users before broader rollout:

1. Enable the extension at the organization level.

2. Configure a restrictive allowlist limiting Claude to specific, trusted sites.

3. Use your IT controls to limit which employees can install the extension.

4. Share **[Use Claude in Chrome safely](https://support.claude.com/en/articles/12902428)** with pilot users.

5. Gather feedback and expand access over time.

## How Claude in Chrome fits your existing controls

- **Role-based permissions:** Claude in Chrome has its own permission, separate from Claude Cowork. Two settings control Claude in Chrome: an organization-level toggle, and a per-role capability that admins can grant or withhold. That per-role capability applies to Enterprise organizations using custom roles. Claude in Chrome doesn't inherit a user's Cowork access.

- **Network controls:** Claude in Chrome sends its chat traffic through your existing Claude endpoints (`claude.ai`, `api.anthropic.com`, `platform.claude.com`), so any controls you've set on those apply here too. It also connects to the same bridge endpoint Claude Desktop uses (`wss://bridge.claudeusercontent.com`) and to standard telemetry services. In restrictive network environments, allow these connections. To limit which organization the extension can be used with, deploy the `forceLoginOrgUUID` Chrome enterprise policy.

- **Zero data retention (ZDR):** Not supported for Claude in Chrome, the same as Cowork.

## Educate your users

We recommend sharing these resources with users before they start using Claude in Chrome:

- **[Get started with Claude in Chrome](https://support.claude.com/en/articles/12012173-getting-started-with-claude-for-chrome)**: Installation and core capabilities

- **[Use Claude in Chrome safely](https://support.claude.com/en/articles/12902428)**: Risks and best practices

- **[Claude in Chrome permissions guide](https://support.claude.com/en/articles/12902446-claude-for-chrome-permissions-guide)**: How users control what Claude can access