Skip to main content

Minimum age requirement access restriction

This article explains why you may be unable to create a Claude account or sign in to an existing account when using the Claude mobile app.

Why am I seeing this message?

We require all users to be at least 18 years old to create and use a Claude account. If you're seeing this message, it means the app store on your device (App Store or Play Store) has identified you as under 18 based on your account information.

In certain US states, new laws require app stores to verify users' ages and share that information with app developers. Claude uses this information to enforce our minimum age requirement. This requirement is being rolled out in stages across different states.

What if my age is incorrect?

Anthropic does not have access to your app store account information and cannot change it. If you believe your age has been reported incorrectly, you'll need to contact the appropriate support team for your device:

Your age information is managed through your Google account or Apple Account. If your account is part of a family group (such as Google Family Link or Apple Family Sharing), your age may have been set by a parent or guardian when the account was created. You may need to work with them to review or update your account information.

Did this answer your question?