# Provision and manage skills for your organization

This article explains how organization owners can provision skills for everyone in their organization, and how to scope skills to specific groups using plugins. Provisioning skills lets you distribute approved workflows and capabilities across your organization from one place.

Organization-wide skill management is available to Team and Enterprise plans.

## Prerequisites

Before you can provision skills for your organization, navigate to **[Organization settings > Plugins & skills](https://claude.ai/admin-settings/skills)**, select the “Policy” tab, and check that both **Cloud code execution and file creation** and **Skills** are toggled on. Skills require code execution to function, so if code execution is disabled, skills will not be available.

---

## Provision skills for everyone

When you upload a skill through organization settings, it becomes available to everyone in your organization in **[Customize > Skills](https://claude.ai/customize/skills)**. Individual users no longer need to upload the same skill themselves. Provisioned skills also load in Claude Code for users who sign in with their Claude account. To stop skills from syncing to Claude Code, set `syncClaudeAiSkills` to `false` in Claude Code managed settings.

**To provision a skill:**

1. Navigate to **[Organization settings > Plugins & skills](https://claude.ai/admin-settings/skills)**.

2. Click "Add” in the upper right corner.

3. Choose “Upload a skill” or “Create a skill.”

4. If uploading, select a .zip file containing your skill (must include a SKILL.md file).

5. If creating, input the skill name and description in the modal, then click “Create.”

6. The skill is immediately provisioned to all users in your organization.

Owner-provisioned skills are enabled by default for everyone, but users can toggle individual skills off if they choose. This gives your organization consistent, approved workflows while letting users customize their own experience.

---

## Provision skills to specific groups

Provisioning a skill through **[Organization settings > Plugins & skills](https://claude.ai/admin-settings/skills)** gives it to everyone. Enterprise plans can give skills to only some users by bundling them into a plugin and assigning that plugin to a group. The group's members see those skills, and members outside the group don't.

For example, if you have 10 skills for your marketing team, add them to a plugin and assign it to the marketing group. Only that group gets those skills.

Skills provisioned this way appear in chat (on the web and the "Chat" tab in Claude Desktop), in Claude Cowork, and in Claude Code in the terminal for users who sign in with their Claude account. Group targeting you've already set up for Cowork carries over to chat with no extra steps.

To set this up, see **[Manage plugins for your organization](https://support.claude.com/en/articles/13837433)**.

---

## Control whether users can create skills

By default, users can create their own skills in Claude and upload skill files to their personal skills list. If you'd rather users only use skills you've provisioned, you can turn this off for your organization.

To turn off skill creation for users:

1. Navigate to **[Organization settings > Plugins & skills](https://claude.ai/admin-settings/skills)** and click the “Policy” tab.

2. Turn off **User-created skills**.

When **User-created skills** is off:

- Users can't create skills in Claude or upload skill files.

- Skills you've provisioned and Anthropic's built-in skills stay available, and users can still enable and use them.

**Note:** If your organization uses custom roles, a user also needs the **Create skills** capability on their role. The organization setting is the main switch: when it's off, users can't create or upload their own skills, regardless of role, but Owners can still provision skills for the organization. When it's on, Enterprise plan users on custom roles still need the role capability. Learn more about **[managing custom roles on Enterprise plans](https://support.claude.com/en/articles/13930452)**.

---

## Let users publish skills and plugins to your organization

Users can submit a skill or plugin they've built to your organization's library so everyone can use it. When your organization requires review, an owner approves each submission before it's published, and every later version goes through the same review.

### Set the publishing policy

1. Navigate to **[Organization settings > Plugins & skills](https://claude.ai/admin-settings/skills)** and select the “Policy” tab.

2. Under **Publishing**, choose an option:

  - **Requires review:** Users can submit skills and plugins, and an owner must approve each one before it's published.When submitting, the user proposes how the item is offered. You can accept or change that when you approve.

  - **Open:** Skills and plugins that users submit are published to the organization library without review, and are available to everyone in your organization to install. Users can't choose a different offering. On Enterprise plans with **[Skill and plugin security scanning](https://support.claude.com/en/articles/15927065)** on, a new item isn't listed for others until it passes the scan, which usually takes a few minutes.

  - **Off:** Users don't see the "Publish to org" button. Owners can still add skills and plugins to the organization directly.

Your starting setting depends on your plan:

- **Team plans:** Publishing is set to "Open," unless you already had **Share with organization** turned off, in which case "Off" is the default.

- **Enterprise plans:** If you haven't chosen a setting, Publishing is set to "Open" for organizations that have Skill and plugin security scanning on, and "Requires review" for all others. With "Open", skills and plugins that users publish are listed in your organization's library once they pass the automatic security scan, without waiting for owner approval. Users whose custom role doesn't allow publishing to the whole organization still go through review. To review every submission, select "Requires review." Organizations that already chose a setting keep it.

  - If your organization already had **Share with organization** turned on, it starts as “Open” instead.

Turning **Publishing** off doesn’t delete anything. Published items stay in the library until an owner removes them. Skills that users shared with everyone in your organization under the older **Share with organization** setting are hidden while **Publishing** is off, except from their authors. Shares with specific people or groups aren’t affected. When you switch to "Requires review" or "Open," those organization-wide shares become visible to everyone again, without going through review. A skill that failed a security scan stays blocked. A publish that was in progress when you turned Publishing off is stopped, and the author needs to publish it again.

### Review a submission

Owners, and anyone whose role has Libraries set to “Can manage,” can review requests. Your own submissions don’t go through review: when you click “Publish to org,” the item is published to the organization library right away. On Enterprise plans with **[Skill and plugin security scanning](https://support.claude.com/en/articles/15927065)** on, it’s published once it passes the scan.

**To review a submission:**

1. Navigate to **[Organization settings > Plugins & skills](https://claude.ai/admin-settings/skills)** and select the “Requests” tab.

  - Plugin and skillsubmissions appear here, and each request shows who submitted it, whether it's a skill or plugin, its security scan result, and its status. If a submission looks like a skill or plugin your organization already has, a **Possible duplicate** tag appears next to it.

2. Open a request. You'll see:

  - How the item will be offered

  - The scan result

  - Every file

  - For an update, what changed since the currently published version

  - Up to three possible duplicates, if any, each with a reason and a link

3. Choose how the item is offered and who gets it: everyone or specific groups. The submitter's proposed offering is preselected, and you can change it. Then click "Approve" to publish it, or click "Request changes" and add a note for the person who submitted it.

Keep these points in mind when reviewing:

- **You review a fixed version.** You see exactly the version that was submitted. The author can keep editing their own copy, but those edits don't reach the organization until they submit a new version and it's approved.

- **Possible duplicate hints are a note, not a block.** Only reviewers see them. They don't stop you from approving a submission, and the person who submitted it doesn't see them. No setup is needed. Duplicate checks don't run for organizations with HIPAA, zero data retention, FERPA, or customer-managed keys.

- **For Enterprise plans, submitted versions are scanned.** For Enterprise plans with **Skill and plugin security scanning** enabled, each version is checked for malicious content automatically. A submission that fails the scan can't be approved until the author fixes it and submits again. Learn more about **[skill and plugin scanning](https://support.claude.com/en/articles/15927065)**.

### Manage published skills and plugins

Every approved item is listed on the “Inventory” tab in **[Organization settings > Plugins & skills](https://claude.ai/admin-settings/skills)**. To see only your organization's items, set the **Source** filter to “Your organization."

Click the menu button at the end of a row to:

- View details and files

- View version history

- Choose how the item is offered under Default access (Available to install, Installed by default, Not available, or Required)

- Set access for specific groups under “Group access…”

- Copy a link to share with users

The “Inventory” tab also lists skills and plugins that users created or shared.

When you approve a new version, everyone who uses the item gets the update automatically. Until then, users stay on the currently approved version.

Published items are managed by your organization. If the author leaves, the published item stays in the library.

---

## Control skill sharing between users

In addition to provisioning skills top-down, you can let users share skills or plugins they've built with each other. Two independent toggles control this:

- **Skill sharing:** Users can share a skill or plugin with specific colleagues. Recipients see the skill in the **Shared with you** section of their skills list.

- **Share with groups:** Users can share a skill or plugin with an entire group. Recipients see it in the **Shared with you** section of their skills list, the same as items shared with individuals.

To let users add skills and plugins to the organization library, use the **Publishing** setting. Learn more about **[letting users publish skills and plugins to your organization](#h_1abc45a27c)**.

The **Skill sharing** toggle is on by default for Team plans and for Enterprise plans that haven't set a skills preference. For organizations with HIPAA readiness or other regulated configurations, skills and skill sharing are off by default and an admin can enable them in **[Organization settings > Plugins & skills](https://claude.ai/admin-settings/skills)** in the “Policy” tab. The **Share with groups** toggle is also off by default and can be enabled by an admin.

When the Primary Owner applies the **[HIPAA configuration to Claude Code (local mode) and Cowork (local mode)](https://support.claude.com/en/articles/17318731)**, these settings change:

- **Skills** turns off. Skills stay off until an Owner turns on **Skills** in **Organization settings > Plugins & skills**, in the "Policy" tab.

- **User-created skills** turns off. Members can't create skills until an Owner turns on **User-created skills** in the "Policy" tab.

- Members can't share skills with a group, and no setting turns that on.

With **Skills** on, the skills a member turns on in Claude are also available in their Cowork and Code tab sessions. Skills are available but not covered under your BAA.

**Note:** Shared skills and plugins are view-only, and stay off until the recipient chooses to enable them. Recipients can enable and use a shared skill or plugin but can't edit its contents. When the owner saves a new version, everyone it's shared with gets the update automatically at next use. The owner can revoke someone's access at any time, and access is removed automatically if the recipient leaves the organization.

### Share skills with a group

Before you can share with a group, an admin needs to turn on **Share resources with this group** in the group's visibility settings. See **[Manage groups and group spend limits on Enterprise plans](https://support.claude.com/en/articles/13799932-manage-groups-and-group-spend-limits-on-enterprise-plans)**.

If you use custom roles, also make sure the **Share skills with groups** capability is enabled for their role. See **[Manage custom roles on Enterprise plans](https://support.claude.com/en/articles/13930452)**.

Once these settings are on, users can begin sharing skills with groups.

### How shared skills differ from provisioned skills

|                               | **Owner-provisioned**  | **Shared peer-to-peer**               | **Published to the organization**                | **Shared with a group**               |
| ----------------------------- | ---------------------- | ------------------------------------- | ------------------------------------------------ | ------------------------------------- |
| **Who can share**             | Owners only            | Any user (if enabled)                 | Any user (if Publishing is on)                   | Any user (if enabled)                 |
| **Where it appears**          | Everyone's skills list | Recipient's "Shared with you" section | Organization library                             | Recipient's "Shared with you" section |
| **Can recipients remove it?** | Disable only           | Disable or delete                     | Depends on how an owner offers it                | Disable only                          |
| **Requires owner approval?**  | Owner uploads directly | No                                    | Yes, when Publishing is set to “Requires review” | No                                    |

**Important:** When Publishing is set to “Open,” anything a user publishes goes straight to the organization library without review and is available to everyone in your organization Choose “Requires review” if you want an owner to check each skill and plugin first.

### Monitor sharing activity

Skill sharing events are captured in the audit log and Compliance API as `role_assignment` events. You can see who shared a skill or plugin, with whom, and whether it was peer-to-peer, a group, or (skills only) organization-wide.

The audit log doesn't capture the contents of shared skills or plugins—only the share event itself. The “Inventory” tab shows metadata, sharing status, and scan status for skills and plugins that users created or shared, but not their contents.

---

## How users see provisioned and shared skills

Skills appear for each user in **[Customize > Skills](https://claude.ai/customize/skills)**, organized into three sections:

- **Personal skills:** Skills the user has created or uploaded.

- **Shared with you:** Skills colleagues have shared directly with a user. These appear grayed out until enabled.

- **Organization skills:** Skills an owner has provisioned and skills published to the organization. Users install these from the directory.

Owner-provisioned skills are marked with a visual indicator so users can distinguish them from other skill types. Users can click on any skill to preview its contents and description.

For more on how users browse and install from the directory, see **[Browse skills, connectors, and plugins in one directory](https://support.claude.com/en/articles/14328846-browse-skills-connectors-and-plugins-in-one-directory)**.

---

## Manage and remove provisioned skills

The “Inventory” tab in **[Organization settings > Plugins & skills](https://claude.ai/admin-settings/skills)** lists all skills provisioned for your organization. Set **Source** to “Your organization” and **Type** to “Skills,” or search by name. To remove a skill, click the menu button at the end of its row and select “Remove from library.” Once removed, the skill will no longer appear in users' skills lists in **[Customize > Skills](https://claude.ai/customize/skills).**

**Note:** Only owners can add or remove organization-wide skills. Individual users cannot delete provisioned skills, though they can toggle them off for their own use.

---

## Scan skills and plugins for malicious content

On the Enterprise plan, you can turn on skill scanning for your organization. When it's on, Claude checks each third-party skill and plugin your users upload or edit for malicious content before it can run. Scanning is on by default, where available, for Enterprise organizations that haven’t set it. Organizations that already turned it on or off keep their choice.

To turn on skill scanning for your organization:

1. Go to **[Organization settings > Plugins & skills](https://claude.ai/admin-settings/skills)** and select the “Policy” tab.

2. Turn on **Skill and plugin security scanning**.

If you use custom roles, you can further define who scanning applies to by turning on the **Skill and plugin security scanning** capability for roles that should have access to skill scanning.

Here's what your users see:

- A skill or plugin that passes the scan installs normally.

- A skill or plugin that may carry risk stays usable behind a caution banner the user acknowledges.

- A skill or plugin with malicious content is blocked and can't be used.

A blocked skill can't be overridden by the person who uploaded it, unless they're an Owner, Primary Owner, or have a role with Libraries permission that's set to "Can manage." Scanning isn't available for organizations using customer-managed encryption keys (CMEK), zero data retention (ZDR), or HIPAA configurations. Learn more about **[skill and plugin scanning](https://support.claude.com/en/articles/15927065)**.

---

## Best practices

- **Test skills before provisioning:** Upload and test skills on your own account first to verify they work as expected before distributing them organization-wide.

- **Scope specialized skills to groups:** When a skill is only relevant to one team, bundle it into a plugin and assign it to that group instead of provisioning it to everyone.

- **Use descriptive names:** Give skills clear names that help users understand their purpose at a glance.

- **Write clear descriptions:** The skill's description helps Claude determine when to use it automatically. Ensure descriptions accurately reflect what the skill does.

- **Consider default status carefully:** Enable skills by default when they're broadly useful to most users. Keep specialized skills disabled by default for the users who don't need them.

- **Decide on publishing deliberately:** Set Publishing to “Requires review” if you want an owner to check skills and plugins before they reach everyone.