Skip to main content

Manage your active sessions

Claude lets you view and manage all the devices and browsers where you're currently logged in. This helps you stay in control of your account security—if you notice a session you don't recognize, or you want to log out of a device you no longer use, you can terminate that session directly.

What you'll see

Each active session displays the following information:

  • Device and browser — The browser and operating system used for the session (e.g., "Chrome on macOS")

  • Location — The approximate geographic location based on IP address

  • Updated (called Last active in the updated Settings layout) — When this session was last used or modified by a policy change

  • Current session — A badge indicating which session you're using right now

View your active sessions

  1. Click your profile icon in the bottom-left corner.

  2. Navigate to Settings > Account.

  3. Scroll to the Active sessions section (called Where you're logged in in the updated Settings layout).

Terminate a session

If you see a session you don't recognize or no longer need, you can terminate it remotely. This will log that device out of your Claude account, but not out of Claude Code.

  1. Find the session you want to terminate.

  2. Click the three-dot menu (⋮) next to that session.

  3. Select "Log out."

  4. Confirm your choice in the modal that appears.

Note: Once a session is terminated, that device will need to log in again to access your account, except in Claude Code. An Apple Watch signs in again by itself when it's near your iPhone. Learn more about signing out of Claude for Apple Watch.

Log out of your current session

You can also log out of the device you're currently using from this page:

  1. Find the session marked as Current.

  2. Click the three-dot menu (⋮).

  3. Select "Log out."

  4. Confirm your choice.

This works the same as logging out from the main menu.

Why this matters

Previously, there was no way to see what sessions were active on your account. With session management, you can:

  • See all devices and locations where your account is logged in

  • Spot unfamiliar sessions that might indicate unauthorized access

  • Revoke access by terminating suspicious sessions

If you ever notice a session from a location you don't recognize or a device you don't use, terminate it right away and consider changing your password.

Did this answer your question?