# Set up single sign-on \(SSO\)

Single sign-on is available for Team plans, Enterprise plans, and Console organizations.

This guide covers the steps to configure SSO for Team and Enterprise plans, and Claude Console organizations.

## Step 1: Review prerequisites and important considerations

Before proceeding with SSO setup, complete the following:

**Review the considerations guide:** Read **[Important considerations before enabling single sign-on (SSO) and JIT/SCIM provisioning](https://support.claude.com/en/articles/10276682-important-considerations-before-enabling-single-sign-on-sso-and-jit-scim-provisioning)** to understand parent organizations, determine your setup path, and complete any prerequisite steps such as merging organizations.

**Confirm you have the required role:**

- For Team or Enterprise plans: You must be an Owner or Primary Owner

- For Claude Console: You must be an Admin

**Confirm you have access to the following:**

- DNS settings for your company's email address domain

- Your company's SSO Identity Provider (IdP) used to log in to third-party applications (e.g., Okta, Google Workspace, etc.)

Please contact your organization's IT Administrator if you do not have permissions to manage Claude or company DNS settings.

**Note:** WorkOS is Anthropic's provider for domain verification and SSO setup. More details can be found in **[Anthropic's Subprocessor List](https://trust.anthropic.com/subprocessors)**. You will be taken through a WorkOS setup flow when configuring SSO and provisioning features—find your Identity Provider in their **[Integration documentation](https://workos.com/docs/integrations)**.

---

## Step 2: Verify your domain(s)

Domain verification proves that you own your company's domain. Once verified, you can configure SSO for accounts with your company's domain.

You can verify multiple domains for a single organization, but all domains must be managed through a single IdP. We don't support verifying domains from separate IdPs within the same organization.

**Note:** Verifying your domain by itself will not impact existing users' ability to access our products. End users’ access is only affected once SSO is set up and explicitly enforced.

1. Navigate to your **Organization and access** settings in Claude (**[claude.ai/admin-settings/organization](https://claude.ai/admin-settings/organization)**) or your **Identity and access** settings in Console (**[platform.claude.com/settings/identity](https://platform.claude.com/settings/identity)**) – note this page will only appear on Console if you've worked with Sales to enable SSO or completed a merge proposal.

2. In the **Domains** section, click “Add or edit domains.”

3. Enter the domain(s) you want to verify in the **Update organization email domains** modal and click the “+” button:

![](https://downloads.intercomcdn.com/i/o/lupk8zyo/2498843282/561d5ceb1c3a5df75bdfee8bfc3f/d2491145-362d-490b-bdcf-66a0a7656ddc?expires=1795648500&amp;signature=35766538bcf0402d09ac2a98a9c65c0cf929c35c84c37b4b455ffcb62dc26753&amp;req=diQuHsF6noNXW%2FMW1HO4zSdmH3k%2F%2FsyJe3H0OpmIzWH4FS6DV1YwPGvfMlD3%0A8j6c%0A)

4. Click “Save” when you’re finished adding domains.

5. The domain(s) you added will now appear in the **Domains** section; click “Verify” to the right of the domain(s) to begin the verification process.

6. Enter your domain in the text box and click “Continue”:

![](https://downloads.intercomcdn.com/i/o/lupk8zyo/2047042630/0617a562cd28a7ff0e607d66a30b/6bd08e1d-2b65-40ab-bc79-a257153854c1?expires=1795648500&amp;signature=d7edf779de64d80b526c0bbf181c4c11eab541a63efd0f693bab3b2f3fa6f841&amp;req=diAjEcl6n4dcWfMW1HO4zWHctBiRk9mvyoyXAW0OlXpc9GcZJYzZnmhOwjnS%0AsMBp%0A)

7. The setup screen displays a TXT record. **Copy the full Value using the copy button**—it begins with `anthropic-domain-verification-` and is longer than what's visible in the box. In your DNS provider, add a TXT record to your domain and **Value** set to the copied string. The domain must match exactly what you entered in the previous step, including any subdomains. Add it alongside any existing TXT records; don't replace them. The value is case-sensitive, so paste it exactly. Please refer to your DNS provider's documentation on this topic.

  1. **Important:** Save the TXT value before leaving the setup screen. Once the domain shows as Pending, the admin console doesn't display the value again. If you lose it, you'll need to remove and re-add the domain, which generates a new value.

8. Wait 10 minutes for your DNS change to propagate.

  - **Note:** *DNS changes can take 24-48 hours to propagate globally.*

9. When you see the green "Verified" badge, you can close the instructions page.

10. If your domain shows as "Pending," use the "Refresh" button.

### If your domain stays Pending

Clicking "Refresh" re-checks your DNS; it won't show Verified until the published TXT record exactly matches the expected value. If it stays Pending after DNS has propagated, check the following:

- **The record exists at the root.** Look up your domain's TXT records with a tool such as **[DNSChecker](https://dnschecker.org/#TXT)** and confirm a record beginning with `anthropic-domain-verification-` appears for `yourdomain.com` (not `www.yourdomain.com` or another subdomain). If it doesn't appear, the record may have been added at the wrong host or hasn't propagated yet.

- **The value matches exactly.** The check is case-sensitive and requires the full string including the `anthropic-domain-verification-…=` prefix. A single character difference will keep it Pending.

- **You haven't removed and re-added the domain.** Each re-add generates a new verification value. If you re-added the domain after publishing the TXT record, the published value no longer matches—you'll need to update the DNS record with the new value.

If the record is correct and propagated but the status still shows Pending, contact Support.

![](https://downloads.intercomcdn.com/i/o/lupk8zyo/2047044496/b8df54a0331784cc9ae8f00112aa/bf9609c1-dc93-4665-a066-4cae2fe4b002?expires=1795648500&amp;signature=f883b4cdf87e695c91189b9d2d94ecf38f925c94a6ca78d9cbe313c59ff84d78&amp;req=diAjEcl6mYVWX%2FMW1HO4zVjmWCwGa3y8PM2D8Zcdgrho%2Fm74jDd%2FvCC7b1dS%0AmeeaWToPjRG9twykJaE%3D%0A)

**Note:** Once your domain is verified, you'll see a **Restrict organization creation** toggle under **Security** on the Organization and access organization settings page. Enable this if you want to prevent users from creating new Claude or Console organizations—including personal accounts—using your verified domains.

---

## Step 3: Set up SSO with your Identity Provider

1. Navigate to your **Organization and access** settings in Claude (**[claude.ai/admin-settings/organization](https://claude.ai/admin-settings/organization)**) or your **Identity and access** settings in Console (**[platform.claude.com/settings/identity](https://platform.claude.com/settings/identity)**).

2. In the **Authentication** section, click “Setup SSO” (or “Manage SSO”).

3. Follow the setup guide provided for your Identity Provider (see below for additional guides).

4. At the end of these steps, you’ll be prompted to Test Single Sign-on to confirm there are no errors and the configuration is successful.

5. Once complete, navigate back to the **Organization and access** settings page for further configuration options.

**Important:** SSO enforcement might result in users being unable to log in if they are not correctly assigned to the Anthropic app in the IdP. If you have more than one Claude/Console org connected to your “parent org,” you will want to consider creating a unique IdP Group for each. For more information, see **[enable group mappings](https://support.claude.com/en/articles/13133195-setting-up-jit-or-scim-provisioning#h_adee31eeba)**.

For IdP-specific setup instructions, see:

- **[Okta SAML](https://workos.com/docs/integrations/okta-saml)**

- **[Entra ID SAML (formerly Azure AD)](https://workos.com/docs/integrations/entra-id-saml)**

- **[Google SAML](https://workos.com/docs/integrations/google-saml)**

- **[OneLogin SAML](https://workos.com/docs/integrations/onelogin-saml)**

- **[JumpCloud SAML](https://workos.com/docs/integrations/jumpcloud-saml)**

- **[Duo SAML](https://workos.com/docs/integrations/duo-saml/4-enter-duo-saml-settings-in-your-workos-dashboard)**

---

## Step 4: Choose to require SSO

You can now choose to toggle on **Require SSO for Console** and/or **Require SSO for Claude,** on the **Organization and access** page, under the **Authentication** section:

![](https://downloads.intercomcdn.com/i/o/lupk8zyo/2312690200/bd2403586d4f6651ccd79e2a45af/b9f8d7ce-0def-49d9-bfb2-3a14352d7214?expires=1795648500&amp;signature=f93a83c8079c2df47dddce204da765867969f1660ab87af7c999481e9ead3f0f&amp;req=diMmFM93nYNfWfMW1HO4zdAICgqnBnQPItXtKivx6ZGlLs8dZwDNEY5fkfdI%0AxO1Yrd1ww9JEvdKtpWU%3D%0A)

When SSO is required, users must use the “Continue with SSO” option to log in to their Claude/Console accounts. When SSO is not required, they will have the option to choose “Continue with SSO” or “Continue with email.”

Before you decide, review **[What happens to existing users when SSO is enabled](https://support.claude.com/en/articles/10276682-important-considerations-before-enabling-single-sign-on-sso-and-jit-scim-provisioning#h_644f467167)**.

---

## Step 5: Choose your provisioning approach

Once SSO is enabled, you need to decide how users will be added to your organization by choosing an option within the **User provisioning** section of your **Organization and access** settings.

**Invite only** is the default. Users are added and removed directly in your Claude or Console settings. Please see **[Manage members on Team and Enterprise plans](https://support.claude.com/en/articles/13133750-managing-members-on-team-and-enterprise-plans)**.

**Just-in-Time (JIT) provisioning** can be enabled to automatically provision users when they first log in. By default, users assigned to your Anthropic IdP app first login, they will receive the User role. This is the simplest automated option and requires no additional configuration beyond selecting "Just-in-Time (JIT)" as your provisioning mode.

### Enable group mappings - when to configure additional provisioning features

For more control over provisioning, see **[Set up JIT or SCIM provisioning](https://support.claude.com/en/articles/13133195-setting-up-jit-or-scim-provisioning)**. You'll want to review this guide if you need to:

- Automatically assign roles or seat tiers based on IdP group membership.

- Use SCIM directory sync for automatic provisioning and deprovisioning.

- Manage access across multiple organizations (e.g., if you have both a Team/Enterprise organization and a Console organization linked to the same parent and need to control which users are provisioned to each).

**Note:** We don't currently support IdP-initiated login for Claude Console organizations that share SSO settings with a Team or Enterprise plan organization. Users will be redirected to claude.ai with IdP-initiated login. As a workaround, if possible in your IdP, create a bookmark called "Claude Console" that links to platform.claude.com/login?sso=true to redirect users to Console for SP-initiated login.

---

## Update your SSO certificate or client secret

When your Identity Provider’s X.509 signing certificate (SAML) or client secret (OpenID Connect) expires or is rotated, you’ll need to update it in Claude or Console to maintain SSO functionality.

1. Navigate to your settings:

  - For Team and Enterprise plans: **[claude.ai/admin-settings/organization](https://claude.ai/admin-settings/organization)**

  - For Claude Console: **[platform.claude.com/settings/identity](https://platform.claude.com/settings/identity)**

2. In the **Authentication** section, click “Manage SSO.”

3. Update the credential for your connection type:

  1. **SAML:** Find the **Metadata configuration** section, click “Edit,” and update your certificate information.

  2. **OpenID Connect:** Replace the expired client secret with the new one from your Identity Provider. OpenID Connect connections don’t use a certificate.

4. Save your changes.

5. Click "Test sign-in" on the same page to confirm everything is working.

**Important:** If **Require SSO** is turned on and your certificate or client secret has already expired, no one in your organization can sign in to update it, because every sign-in option routes through SSO. **[Contact Support](https://support.claude.com/en/articles/9015913)** from an Owner’s or Primary Owner’s email address and we’ll help you regain access so an Owner can update it. To avoid this, note the expiry date of your certificate or client secret in your Identity Provider and rotate it ahead of time.

---

## Turn off SSO

You can toggle **Require SSO for Claude** or **Require SSO for Console** off at any time. This will make SSO optional for all users.

To fully disconnect SSO, first turn off **Require SSO for Claude** and **Require SSO for Console** if they’re on. Otherwise, people can be blocked from signing in until the change takes effect. Then click “Manage SSO,” select “Delete connection” under **Danger zone**, and type DELETE CONNECTION to confirm. This can’t be undone. It signs out everyone with an email address on your verified domains, and they sign back in with an email login link.

## Locked out of admin access?

If none of your Owners or Admins can sign in (for example, after a certificate or client secret expiry, an Identity Provider change, or a group mapping that removed your administrators), contact Support from an Owner’s or Primary Owner’s email address. We’ll verify your ownership of the organization and help you regain access so you can correct the configuration.