Skip to main content

Set up JIT or SCIM provisioning

This guide covers how to configure user provisioning and role assignment for your Claude or Claude Console organization.

JIT provisioning is available for Team plans, Enterprise plans, and Console organizations. SCIM provisioning is available for Enterprise and Console organizations only.

Before you begin: This guide assumes you have already completed the steps in Set up single sign-on (SSO), including domain verification and SSO configuration with your Identity Provider (IdP), and you have an Admin (Console) or Owner (Claude) role.


Step 1: Choose your provisioning mode

Once SSO is configured, you need to decide how users will be provisioned to your organization. This is controlled via the User provisioning section in Organization settings > Organization and access.

Provisioning options

Invite only is the default. Users are added and removed directly in Claude or Console settings.

Just-in-time (JIT): Users assigned to your Anthropic IdP app are automatically provisioned when they first log in. This option is available to all plans.

SCIM directory sync: Users are automatically provisioned and deprovisioned based on assignments in your IdP, without requiring them to log in first. SCIM is available for Enterprise plans and Console organizations with their own parent organization or joined to an Enterprise parent organization. SCIM is not available for Team plans or Console organizations joined to a Team plan's parent organization.

Provisioning behavior overview

Use this table to help decide which provisioning mode is right for your organization:

Mode

Provisioning

Role and seat type changes

Removal

Invite only

Users are manually added

Roles and seat types are manually changed

Users are manually removed

Just-in-time (JIT)

Users assigned to your IdP app are provisioned at login with the User role

Roles and seat types are manually changed

Manual removal required: users removed from your IdP app can no longer log in, but remain in the user list until they attempt to log in or are removed

JIT + group mappings

Users in at least one mapped group are provisioned at login with the highest-permissioned role from their group memberships

Roles and seat types update on next login based on group membership

Users without group access can't log in but remain in the list until login attempt or manual removal

SCIM directory sync

Users assigned to your IdP app are automatically provisioned to all organizations joined to your parent org.

Roles and seat types are manually changed

Users removed from your IdP app are automatically removed

SCIM + group mappings

Users in at least one mapped group are automatically provisioned, with appropriate role, to just the org(s) joined to the parent org where that group is added.

Role and seat types changes automatically propagate based on group membership

Automatic removal when group access is revoked

Both JIT and SCIM can be combined with Enable group mappings to control role or seat tier assignment based on IdP group membership. If you select either of these options for your provisioning mode, Enable group mappings will appear within the User provisioning section:

Available roles and seat tiers

Product

Roles

Seat types

Team plan

Owner, Admin, User

Premium, Standard

Seat-based Enterprise plan

Owner, Admin, User, Custom

Premium, Standard

Usage-based Enterprise plan (with two seat types)

Owner, Admin, User, Custom

Chat, Chat + Claude Code

Usage-based Enterprise plan (single seat type)

Owner, Admin, User, Custom

Enterprise

Console

Admin, Developer, Limited Developer, Billing, Claude Code User, User

For information on purchasing seats or adjusting your plan's seat allocation, see our guides for Team plans and Enterprise plans.


Step 2: Set up SCIM directory sync (if using SCIM)

Note: Skip this step if you're using Invite only or JIT provisioning.

If you chose SCIM as your provisioning mode, you need to establish the connection between your Identity Provider and Anthropic before enabling it.

  1. Navigate to your Organization and access settings in Claude (claude.ai/admin-settings/organization) or your Identity and access settings in Console (platform.claude.com/settings/identity)

  2. In the User provisioning section, click “Setup SCIM” (or “Manage SCIM”)next to SCIM directory sync.

  3. Follow the WorkOS setup guide to configure SCIM in your Identity Provider. You'll need to copy values from WorkOS into your IdP's Anthropic application.

‼️ When you reach the IdP Group step, pause to review Steps 3 and 4 of this guide, alongside the other guides.

For IdP-specific JIT / SCIM setup instructions, see:

Once your IdP is connected, continue to Step 3.


Step 3: Configure provisioning mode and enable group mappings

  1. Find the User provisioning section of your settings.

  2. Select your chosen option:

    1. Invite only: New members can only join if manually invited by an existing member. SSO access alone won't add them to your org.

    2. Just-in-time (JIT): Allow people with SSO access to join when they first log in. Each new member uses one of your available seats.

    3. SCIM directory sync: Add or remove members automatically as your directory changes. Your org always stays current.

  3. If you selected “Just-in-time (JIT)” or “SCIM directory sync,” do NOT click “Save changes” immediately. You must first ensure all users are assigned to your Anthropic application in your IdP.

  4. Once you’ve confirmed all users are assigned in your IdP you can either:

    1. Click “Save changes” to complete the set up and trigger the initial provisioning, or

    2. Toggle on Enable group mappings and move to Step 4.

Important: Saving before users are properly assigned will result in those users being deprovisioned from the organization. Where it's available, the admin console shows a preview of what the sync will change, including how many members will be removed, before it applies. Review it before you confirm, and cancel if the removal count is higher than you expect. Learn more about how SCIM sync works.


Step 4: Configure groups in your Identity Provider and map groups to roles and seat types

  1. Create groups in your IdP for each role you want to assign. Unless you're on the single-seat Enterprise plan, create groups for each seat type as well.

    1. While there are no longer naming requirements for these groups, we recommend including something in the group name (e.g., anthropic-claude- or anthropic-console-) to make them easier to identify.

  2. Add users to the groups you created, ensuring at least one user (including yourself) is in a group that will be mapped to an Admin (Console) or Owner (Claude) role.

  3. Return to your Organization and access or Identity and access settings in Claude or Console, and find User provisioning.

  4. Toggle Enable group mappings on (if it’s not already):

  5. In the Enable group mappings section, click “Add” next to each role and select the corresponding group from your IdP in the dropdown.

    1. When using group mappings, you must assign all users to a role-based group in order to ensure they’re provisioned an account. Assigning users to seat-tier based groups is optional.

    2. You can map an IdP group to the “Custom” role. Members assigned this role have no default permissions—their access is determined entirely by the custom roles assigned to their groups in Claude.

  6. For all plans except single-seat Enterprise: In the Assign seat tiers to IdP groups section (optional), click "Add" next to each seat type and select the corresponding group from your IdP. If a user isn't assigned to a seat type group, they will be assigned to the highest available type by default.

    1. For single-seat Enterprise: Seat type mapping does not apply. All provisioned users are automatically assigned an Enterprise seat, provided one is available in your organization.

  7. Verify all necessary groups are mapped to the appropriate roles and seat types.

  8. Click “Save changes.”

    1. Note: Microsoft Entra only pushes SCIM changes every 40 minutes, so there may be a delay before changes appear. You can check which users are synced from your IdP by clicking "Manage SCIM" and viewing the Directory. Those users in the Directory will be provisioned to Claude / Console.

Important: All users who need access must be assigned to the appropriate groups before you save your group mappings configuration. These users should already be assigned to your Anthropic application in your IdP from when you enabled SSO.

How the Primary Owner role works with SCIM

  • Your organization's Primary Owner is exempt from SCIM reconciliation. If the Primary Owner account is not present in the IdP directory, or is not a member of any group mapped to a role, it will be skipped when SCIM syncs. The Primary Owner's membership and role are preserved.

  • This exemption applies only to the single Primary Owner role. Owner and Admin roles are not exempt and must be in a group mapped to a role, or they will be removed when SCIM group mappings are enabled.

  • The Primary Owner role cannot be assigned via SCIM group mappings. It can only be transferred manually from Organization settings > Members. Set your intended Primary Owner before enabling SCIM.

  • The Primary Owner is not exempt from SSO sign-in enforcement. SSO enforcement is applied by email domain; if the Primary Owner's email is on an enforced domain, they must authenticate through SSO.


Troubleshooting

Users assigned correctly and showing in the directory but aren’t being added to the Claude as members?

Verify you have enough seats purchased and available to add members to your org.

  1. Check the number of available seats shown in Organization settings > Organization and access and purchase additional seats if needed (see our guides for Team plans and Enterprise plans).

  2. Once you have available seats, go back to the Organization and access page and click “Sync now,” next to Directory sync (SCIM). This will trigger a sync to provision accounts for those users not yet added as members.

Users aren't being provisioned with the correct role

  1. Verify the user is assigned to the correct group in your IdP.

  2. Verify the group is mapped to the correct role in your Organization and access settings.

  3. For JIT: The user needs to log out and log back in for role changes to take effect.

  4. For SCIM: Click "Sync" to prompt an immediate sync, or wait for the automatic sync cycle:

I lost Admin/Owner access after enabling group mappings

This happens when the person configuring group mappings isn't assigned to a group mapped to an Admin or Owner role, causing their permissions to be downgraded to User.

To fix this:

Option 1: Have another Admin/Owner reinstate your role

  1. Contact another Admin or Owner of your organization.

  2. Ask them to navigate to Organization settings > Organization (for Claude) or Settings > Members (for Console).

  3. Have them change your role back to Admin or Owner.

Option 2: Fix via your Identity Provider

  1. In your IdP, assign yourself to a group with the correct prefix that maps to an Admin or Owner role.

  2. For JIT: Log out and log back in to regain access.

  3. For SCIM: Ask another Admin or Owner to click "Sync" in the Organization and access settings, or wait for the automatic sync cycle.

Did this answer your question?