Skip to main content

Manage members on Team and Enterprise plans

This guide covers how to add, remove, and manage the people on your Team or Enterprise plan.

Permissions note: Organization Admins can manage members in Organization settings > Members, but only Owners and Primary Owners can access Organization settings > Billing. For more information, see our article about roles and permissions.

For information on purchasing seats or adjusting your plan's seat allocation, see our guides for Team plans and Enterprise plans.


Add members

Add members by invitation

Note: Pending invitations occupy your available seats immediately; a new member does not need to accept the invite to take up a seat.

Admins and above can add members by following these steps:

  1. Navigate to Organization settings > Members and click “Add member.”

  2. Enter the person's email address (it must use one of your organization's allowed email domains).

  3. Select the appropriate seat type.

  4. Set the role and permissions for the member.

    1. Note: On Enterprise plans, you can also select “Custom” as a member’s role. Members set to this role have their access controlled through group memberships and custom roles. To see exactly what a custom role member can access, open the “⋮” menu on the right side of their row and select "View effective role." For details, see Manage custom roles on Enterprise plans.

  5. Click “Add members.”

This sends an email invitation to the person. The invitation expires after 21 days, so you'll need to re-invite them if they don't accept within that time period.

Add multiple members at once: You can invite multiple members by clicking "Bulk add" and typing or pasting email addresses separated by commas or new lines.

Note: The seat type selector only shows seat types your plan already owns. If all seats of the selected type are assigned, you'll be prompted to purchase one. See our guides for Team plans and Enterprise plans for more information.

Add members via organization discovery

Members can also join your organization on their own through organization discovery. When you enable discoverability, colleagues with a matching email domain can find your organization during signup and request to join—no invitation needed. You can configure whether they're added automatically or require your approval. See Find and join a Team or Enterprise organization for details.

Share an invite link

Admins and above can generate a shareable invite link and distribute it to teammates—for example, by posting it in a Slack channel, email thread, or team wiki—without needing to enter individual email addresses.

Availability:

  • Team plans: Invite links are enabled by default for new organizations.

  • Enterprise plans (non-SSO): Invite links are disabled by default. Admins can enable them in Organization settings > Organization and access.

  • SSO organizations: Invite links are not available. Member provisioning is managed through your Identity Provider.

To find and copy your invite link, navigate to Organization settings > Organization and access. New members who join via link are assigned to the lowest available seat tier, defaulting to a standard seat if none are available.

Admins can disable the link at any time—this immediately invalidates all existing links. Regenerating the link also invalidates the previous one.

For more details on how the joining flow works, see Join an organization via invite link.

Automated provisioning with SSO

Organizations with single sign-on (SSO) configured can automate member provisioning. Learn more about setting up SSO.

  • Just-in-time (JIT) provisioning: Members assigned to the Anthropic app in your Identity Provider will have accounts created automatically the first time they log in. On plans with multiple seat types, users are assigned to the highest-available seat type upon first login. On single-seat Enterprise plans, users are automatically assigned the Enterprise seat. Admins and above can manually reassign seat types afterward in Organization settings > Members.

  • SCIM provisioning (Enterprise plan only): With SCIM directory sync enabled, members assigned to the Anthropic app in your Identity Provider are provisioned automatically, up to the number of total seats on your plan. On plans with multiple seat types, seat types are distributed from highest to lowest available. On single-seat Enterprise plans, all users are automatically assigned the Enterprise seat. Admins and above can manually reassign seat types afterward in Organization settings > Members.

Important: An Owner or Primary Owner must ensure seats are available before new users can be provisioned. We recommend monitoring your seat usage and adding seats proactively to ensure uninterrupted access for your team. You can enable group mappings with JIT or SCIM to provision users directly to a specific role and seat tier.


Member-to-member invites

Organization members can invite teammates by email, even if they aren't admins. This makes it easier for your team to grow organically without requiring admin involvement for every new member.

How it works

Any member can access the invite flow from the account selector in Claude. They enter a teammate's email address and submit the invite. What happens next depends on your organization's new member approval setting:

  • Approve one-by-one (default): The invite request goes to an admin for review. The invite is only sent to the teammate after an admin approves it.

  • Approve automatically: The invite is sent right away and the invitee can join immediately.

Invites sent by members follow the same domain restrictions as other join methods — the invitee's email must match one of your organization's allowed domains.

Availability

  • Team plans: Member-to-member invites are enabled by default for new organizations.

  • Enterprise plans: Member-to-member invites are disabled by default. Admins can enable them from Admin settings.

Admin controls

Admins can enable or disable member-to-member invites from the admin settings. When disabled, only admins can send invitations. Invitees added through member invites are assigned the default member role and placed in the lowest available seat tier.


Remove members

You can remove a member by navigating to Organization settings > Members, clicking the menu button to the right of the member, then selecting "Remove from team." However, if you are an Owner or Primary Owner, you can't remove yourself from your organization. Another Primary Owner or Owner must remove you from the team.

For Enterprise organizations using SCIM provisioning, members are automatically removed from Claude when they are removed from your Identity Provider.

When a member is removed:

  • They lose access to the organization immediately.

  • The seat they occupied becomes available to assign to another user.

  • If you re-add the member later using the same email address, their account history will be maintained.

Removing a member frees up their seat for reassignment, but does not automatically reduce your plan's total seat count. See our guides for Team plans and Enterprise plans for information on reducing seats.

Note: If you're on a Team plan, the option to remove members from Organization settings > Members will no longer be available after you cancel your plan. For more information, see Cancel your organization's Team plan subscription.


Export member data

Admins and above can export a CSV of your organization's current member list from your organization settings.

The export includes member details such as name, email address, role, and seat type. This is useful for auditing membership, reconciling seat usage, or maintaining an external record of your team.

To export:

  1. Click the "Export CSV" button at the top of the Members section.

  2. A CSV file will download to your device.


Manage invitations

Resend an expired invitation

You can resend an invite from Organization settings > Members. Click the “Pending” tab, find the member, and select to resend the invite.

Revoke a pending invitation

You can revoke a pending invite from Organization settings > Members. Click the “Pending” tab, find the member, and select "Remove from team."


Sign a member out everywhere (beta)

If a member loses a device or their account may be compromised, you can end their sign-in sessions right away without removing them from your organization. There are two ways:

  • In Organization settings: Go to Organization settings > Members, click the three-dot “...” menu to the right of the member, then select "Sign out everywhere."

  • Via the Admin API (Claude Enterprise, beta): the Primary Owner creates an API key with the write:members scope, then calls POST /v1/organizations/users/{user_id}/sign_out. Visit the Claude Platform Docs to learn more about signing a member out everywhere using the Admin API.

This ends the member's sessions on every device and revokes their trusted devices. Claude Code and Claude Desktop sessions authorized for your organization need to sign in again on next use. The member stays in your organization and keeps their role, and their chats and projects aren't deleted.

Before you use it:

  • Sessions and trusted devices belong to the person's account, so this also signs them out of any other organization or individual plan they use.

  • Scheduled Claude Code routines keep running. It also doesn't unlink computers connected to Cowork.

  • The member can sign in again right after. To keep them out, also remove them from your organization or from your identity provider.

  • You can't use it on yourself or on the Primary Owner, and only Owners can sign out other Owners.


Frequently asked questions

Can I invite someone who already uses Claude personally with their work email?

Yes. Once they join your team, they'll have both a personal account and a Team or Enterprise plan account. They can toggle between accounts through the menu by clicking their initials or name in the lower left corner. They can keep both accounts (unless your organization has claimed their account) or close the personal one. Not everything moves. Learn more in Move your personal Claude account to a Team or Enterprise organization.

How do I add a member that I previously removed?

To add a member that you previously removed, follow the same steps as adding a new member. Their account history will be maintained.

How do I change the Primary Owner?

The current Primary Owner can transfer ownership by:

  1. Click the Role dropdown next to the new user and select "Primary Owner."

  2. Type the new Primary Owner's email address in the modal to confirm and transfer ownership.

Important: There can only be one Primary Owner per organization. Following these steps transfers the role to a different user.

What happens to the initial invitation for a new Enterprise organization?

When Anthropic provides a new Enterprise organization and invites the Primary Owner, the same 21-day expiration period applies to that initial invitation. If your invitation has expired, please reach out to your account manager.

How can I check whether my seat is Standard or Premium?

Only Admins and above can see seat types, in the Tier column in Organization settings > Members. If you don’t have an Admin, Owner, or Primary Owner role, you can’t see your own seat type in Claude. To confirm your seat type, ask an Owner or Admin in your organization.

Did this answer your question?