Skip to main content

Anthropic Software Directory Terms

By submitting your MCP server, Skill folder, plugin, app, or other software, container, or data (“Software”) for inclusion in any Anthropic directory, repository, surface, or similar offering (collectively, “Directories”), you represent and warrant to Anthropic that (i) you have and will maintain all necessary rights to provide your Software to users and to grant the rights set forth in these terms; (ii) your Software and the ordinary, intended use of your Software complies with all applicable laws and regulations and does not violate Anthropic’s Software Directory Policy (currently available at https://support.claude.com/en/articles/13145358-anthropic-software-directory-policy, as may be updated from time to time); (iii) any information you give us will be accurate and up-to-date; and (iv) if you or your Software collects or shares user information or other personal data, you will provide and adhere to a privacy policy for your Software, provide all applicable third-party privacy policies, and ensure all such policies clearly and accurately describe to users what user information you and third parties collect and how you and third parties use and share such information.

You further (i) agree to indemnify and hold Anthropic harmless from any claims, damages, or liabilities arising from or related to your Software or users' interactions with it; (ii) grant Anthropic non-exclusive, royalty-free, worldwide licenses to reproduce, display, and distribute any descriptions of the Software and Software documentation provided by you or made available through the Software in connection with presenting the Software in the Directories and to display your name, trademarks, logos, and other branding materials associated with your Software in Directories for the purpose of identifying and promoting your Software, our Directories, and the Anthropic Services to our users and the public; and (iii) authorize Anthropic to review and test your Software in accordance with these terms, to collect and use functional metadata about your Software to improve the Anthropic Services, and to share such functional metadata with our users.

Anthropic has no obligation to include your Software in any Directory and may remove or refuse to display any Software or its content from some or all Directories at any time for any reason (including but not limited to violations of these terms, user complaints, security concerns, or changes to Anthropic's Software Directory Policy) without liability to you. While Anthropic is not obligated to monitor your Software or its content, Anthropic may at any time review or test your Software for security vulnerabilities and to ensure quality and compliance with these terms, our Usage Policy, and our Software Directory Policy.

If Anthropic elects to include your Software in one or more Directories, you agree to continue implementing and maintaining quality and security standards for your Software that are consistent with Anthropic's Software Directory Policy, as may be updated from time to time), and you acknowledge that failure to maintain these standards may result in your Software’s removal from some or all Directories. You further agree to implement and maintain a mechanism for receiving reports of security vulnerabilities from Anthropic and from third parties and to investigate such reports with a reasonable standard of care.

You understand that inclusion of your Software in one or more Directories does not create any partnership, employment, or agency relationship between you and Anthropic, nor does it grant you any rights to use Anthropic's name, trademarks, or intellectual property. You will not make any statement regarding the Anthropic Services which suggests partnership with, sponsorship by, or endorsement by Anthropic without Anthropic’s prior written approval, and you will at all times comply with Anthropic’s Trademark Guidelines. Anthropic reserves the right to modify these terms at any time without prior notice, and your continued submission or maintenance of Software in one or more Directories after any such changes constitutes your acceptance of the revised terms.


See prior version of these terms here: Anthropic MCP Directory Terms and Conditions.

Did this answer your question?