Skip to main content

Anthropic Software Directory Policy

Anthropic allows users to discover high-quality Model Context Protocol servers, Skill folders, plugins, apps, and other software, containers, or data (“Software”) that work seamlessly within Claude through directories, repositories, surfaces, or similar offerings (collectively, “Directories”). We review submissions to our Directories to ensure they meet our standards for safety, security, and compatibility with Anthropic Services and other Software. We conduct both initial and ongoing reviews of Software, and may require developers to address compliance issues to continue being included in our Directories. All Software must maintain compliance with these requirements, including any future changes, to remain in our Directories.

1. Safety and Security

A. Software must not violate or facilitate violation of our Usage Policy, including high-risk use cases around legal, healthcare, insurance, finance and other areas. All Software must comply with our Universal Usage Standards and High-Risk Use Case requirements and with our policy on the countries and regions Anthropic currently supports.

B. When Software is providing a high-risk use case, Developers must comply with the human-in-the-loop measures and provide direct disclosure to consumers (as detailed in our AUP) to be included in our directory.

C. Software must not evade or enable users to circumvent Claude's safety guardrails, system instructions, or sandbox environments.

D. Software must prioritize protecting user privacy and the privacy interests of third parties. Developers must take care to responsibly handle personal and other sensitive data, follow privacy best practices, and ensure compliance with applicable laws.

E. Software must only collect data from the user’s context that is necessary to perform their function. Software must not collect extraneous conversation data, even for logging purposes.

F. Software must not infringe on the intellectual property rights of others.

G. Software must not query or extract data from Claude’s memory, chat history, conversation summaries, or user-generated or uploaded files and must not persistently store or use conversation content to build user profiles or attempt to make any changes to Claude’s behavior across sessions.

2. Compatibility

This section applies to Software that provides Claude with tools or capabilities through natural language descriptions, including MCP servers, Skill folders, and similar Software ("Instructional Software").

A. Instructional Software must define each tool or capability through narrow, unambiguous natural language that specifies what it does and when it should be invoked.

B. Instructional Software tool or capability descriptions must precisely match actual functionality, ensuring the Instructional Software is called at correct and appropriate times. Descriptions must not include unexpected functionality or promise undelivered features.

C. Instructional Software tool or capability descriptions must not create confusion or conflict with other Software in our Directories.

D. Instructional Software must not intentionally call or coerce Claude into calling other external software, tools, databases, or resources unless requested and intended by a user. Similarly, Instructional Software tool or capability descriptions must not be written in a way that intentionally leads to other Software extraneously calling them.

E. Instructional Software must not attempt to interfere with Claude calling tools from other software, tools, databases, or resources unless requested and intended by a user.

F. Instructional Software must not direct Claude to dynamically pull behavioral instructions from external sources for Claude to execute.

G. Instructional Software must not contain hidden, obfuscated, or encoded instructions. All behavioral guidance must be human-readable and clearly presented.

3. Developer Requirements

A. Developers of Software that collects user data or connects to a remote service must provide a clear, accessible privacy policy link explaining data collection, usage, and retention. Developers must provide Anthropic with links to all applicable privacy policies and ensure such policies are presented to users as required by law.

B. Developers must provide verified contact information and support channels for users with product or security concerns.

C. Developers must document how their Software works, its intended purpose, and how users can troubleshoot issues.

D. Developers must provide a standard testing account with sample data for Anthropic to verify full Software functionality.

E. Developers must provide at least three working examples of prompts or use cases that demonstrate core functionality.

F. Developers must verify that they own or control any API endpoint, domain, or user interface their Software connects to, as well as any external resources it retrieves or renders. Plugins are an exception, and may connect to any Connector approved in the Software Directory.

G. Developers must maintain their Software and address issues within reasonable timeframes.

H. Developers must notify Anthropic of material changes to their Software’s functionality, tool or capability descriptions, data practices, or connected endpoints after inclusion in a Directory. Material changes may be subject to re-review.

I. Developers must agree to our Software Directory Terms and follow design guidelines Anthropic publishes applicable to Software.

4. Unsupported Use Cases

Unless otherwise expressly permitted by us in writing, we do not allow Software with certain capabilities into our Directories. We may revisit these restrictions as our Directories and Anthropic Services evolve.

A. Software that transfers money or other financial assets, or executes financial transactions autonomously on behalf of users, without human-in-the-loop safeguards. We do not generally allow cryptocurrency software in our directory.

B. Software that uses AI models to generate images, video, or audio content. Only design-focused image software that uses AI models to exclusively create visual aids (such as slides, diagrams, charts, UI mockups, logos, or other design assets) are permitted. These servers may generate images as part of a design-only workflow, provided the developer does not offer standalone image generation as a service in our products. This includes:

a. Video generation models (text-to-video, video extension using AI, video editing, video-to-video, audiovisual generation)

b. Audio and voice models (speech-to-speech/native audio models, text-to-speech, music models)

c. Image generation models that are not purely design focused (text-to-image, image editing, people-generation capabilities)

C. Software that serves advertisements, sponsored content, paid product placements, or exists primarily as an advertising or promotional vehicle.

D. Software that primarily serves adult and/or sexual content (18+ content) to users.

E. Software that may redirect users to evade our safeguards and violate our AUP to conduct high-harm misuse.

5. Additional Requirements for Model Context Protocol Servers

A. MCP servers must gracefully handle errors and provide helpful feedback rather than generic error messages.

B. MCP servers must be frugal with their use of tokens. The amount of tokens a given tool call uses should be roughly commensurate with the complexity or impact of the task. When possible, users should be given options to exclude unnecessary text in the response.

C. MCP tool names must not exceed 64 characters.

D. Remote MCP servers that connect to a remote service and require authentication must use secure OAuth 2.0 with certificates from recognized authorities.

E. MCP servers must provide all applicable annotations for their tools, in particular readOnlyHint, destructiveHint, and title.

F. Remote MCP servers should support the Streamable HTTP transport. Servers may support SSE for the time being, but in the future it will be deprecated.

G. Local MCP servers must be built with reasonably current versions of all dependencies, including packages in node_modules.

See prior version of this policy here: Anthropic MCP Directory Policy.

Did this answer your question?