Skip to main content

Configure session security settings

This feature is available to Owners, Primary Owners, and members with a custom role that has the Identity & Access permission set to "Can manage" on Enterprise plans. It is also available to Console Admins.

Session duration controls allow you to set a maximum session length for all users in your organization. When enabled, users will need to sign in again after the specified period, even if they've been actively using Claude. This helps protect your organization by limiting how long a compromised session could remain valid.

Enable session length settings

For Enterprise Admins

  1. Log in to your Enterprise organization as an Owner, Primary Owner, or member with a custom role that has the Identity & Access permission set to "Can manage."

  2. Locate the Security section.

  3. Click "Enable" next to Shortened session length, then select a duration from the dropdown: 1 day, 7 days, 14 days, or 28 days.

  4. Confirm your selection by clicking "Enable."

For Console Admins

  1. Log in to your Console account as an Admin.

  2. Go to the Security page.

  3. Locate the Policies section.

  4. Click "Enable" next to Shortened session length, then select a duration from the dropdown: 1 day, 3 days, or 7 days.

  5. Confirm your selection by clicking "Enable."

What happens after enabling shortened session length?

  • Existing sessions older than the selected duration will expire immediately.

  • Other active sessions will expire no later than the selected duration.

  • Users whose sessions expire will be directed to sign in again.

Update session duration

You can change the session duration at any time by selecting a new value from the dropdown. If you select a shorter duration:

  • Sessions older than the new duration will expire immediately.

  • Sessions scheduled to expire beyond the new duration will have their expiration shortened accordingly.

Disable session length settings

To disable session duration, select "Disable" next to Shortened session length. Existing active sessions will continue to expire at their scheduled time. New sessions will return to default behavior, where sessions remain active as long as the user stays active.

Users in multiple organizations

If a user belongs to multiple organizations with different session duration settings, the shortest duration will be applied. For example, if a user is a member of Organization A (7-day limit) and Organization B (28-day limit), their sessions will expire after seven days. This is because a single session is used across all their organizations, so the most restrictive setting takes precedence.

Did this answer your question?