Skip to main content

Crisis Helpline Support in Claude

For medical emergencies, active injuries, or situations where you're in immediate physical danger, please contact emergency services (such as 911 in the US and Canada, or 112 in much of Europe) or go to your nearest emergency room.

This guidance was developed in partnership with ThroughLine and Koko.

Claude may sometimes display crisis support resources in a banner or in its responses. These resources are designed to connect you with people who specialize in helping during difficult moments, and with tools that can help you stay safe. There are two kinds of support you might see:

  • Crisis helplines: talk to a trained person by phone, text, or chat, any time of day.

  • A digital safety plan: a short, personal plan you make to help get through moments when thoughts of suicide or self-harm come up.

Why am I seeing a crisis support message?

Claude may show a banner with crisis support resources, such as helplines or a safety plan tool, when your conversation touches on topics that may be related to emotional distress, suicidal thoughts, or self-harm. This banner is surfaced by a separate detection system, not from Claude directly.

These resources are there to make it easier to get help if you want it. You decide whether to use these resources, and there are no consequences for your account based on your decision to access resources.

If the banner doesn't feel relevant to your situation, that's completely okay—you can simply dismiss it. We'd rather offer support when it's not needed than miss an opportunity to help someone who could use it. After you see the banner, it won't appear again for about two hours, but you can always find a helpline at claude.findahelpline.com or make a safety plan on Koko's website.

What is a crisis helpline?

Crisis helplines are free services staffed by trained personnel (who could be a volunteer, a counselor, or an individual who has been through similar situations) who provide support during tough times. You can usually reach them through multiple options (often phone, text, and/or online chat). Most operate around the clock, every day of the year, so help is available whenever you need it.

What helplines offer

  • A caring ear: Responders are there to hear what you're experiencing, without judgment or criticism.

  • Safety support: If you're having thoughts of suicide or self-harm, they can work with you to create a plan for staying safe. You can also start a safety plan on your own with Koko (see below).

  • In-the-moment guidance: They can help you work through overwhelming feelings and figure out next steps.

  • Connections to ongoing care: They can point you toward community resources, support groups, or mental health services if you're looking for longer-term help.

  • Support for concerned loved ones: If you're worried about a friend or family member, helplines can help you think through how to be there for them.

You don't need to be at a breaking point to reach out. People contact helplines for all kinds of reasons—sometimes just to have someone listen.

How to connect with a helpline

Contacting a helpline is straightforward, and there's no special preparation needed:

  • Choose your method: Many helplines let you call, text, or chat online. You can check what's available and pick whichever feels most comfortable for you.

  • Speak freely: Share what's on your mind however it comes out. There's no script to follow. Something like "I'm not sure where to start" works perfectly fine.

  • Feel free to let them guide the conversation: The helpline responder will ask some questions to understand your situation and how they can best support you. You're always in control of what you share and where the conversation goes.

  • Share only what you're comfortable with: You can remain anonymous. There's no requirement to provide your name or any identifying details.

A few things to keep in mind

  • Crisis helplines provide immediate support, not ongoing therapy. However, they can help connect you with longer-term resources.

  • For medical emergencies, active injuries, or situations where you're in immediate physical danger, please contact emergency services (911 in the US or Canada and 112 in much of Europe) or go to your nearest emergency room.

What is a safety plan?

A safety plan is a short, personal guide you can turn to when things feel hard. It helps you spot your own warning signs, then lays out what you can do to get through the moment: things that help you cope, people you can reach out to, and ways to make your surroundings safer.

Safety planning is a widely recommended approach to supporting people who experience thoughts of suicide or self-harm.

Who it's for

A safety plan can help anyone. It's especially helpful if you've experienced thoughts of suicide or self-harm, and it can also be a way to prepare in case those thoughts ever come up. It's best made when you're feeling a little steadier, so you have a plan to come back to when things get harder. In difficult moments, it can bring some relief and help you feel more in control.

A safety plan isn't a substitute for crisis support. If you're in crisis or thinking about hurting yourself right now, please contact a helpline at claude.findahelpline.com, or emergency services if you're in immediate danger.

Making a safety plan with Koko

  • It takes about five minutes. You're guided one step at a time, and you decide what goes in it.

  • It's free and anonymous. No account needed.

  • Nothing from Claude is shared. Koko doesn't see your Claude conversations or account.

About Koko

Koko is a nonprofit that builds free, anonymous mental health tools.

Understanding who provides what

Crisis helplines, Koko, and Anthropic are separate organizations with different roles. This distinction matters because it affects what kind of help you can get from each. It's important to note that:

  • Helpline responders are not Anthropic employees. They specialize in emotional and mental health support. Questions about Claude, your account, technical issues, or billing aren't something they can address.

  • Koko is not part of Anthropic. Koko provides the safety plan tool. Questions about Claude, your account, technical issues, or billing aren't something Koko can address.

  • Your Claude activity stays private. Anthropic doesn't send your conversations to helplines or to Koko. Neither has any information about what you've discussed with Claude or any details about your account.

Need help with Claude itself?

For anything related to Claude or your Anthropic account, here's where to go:

  • Support center: Visit support.claude.com

  • Account questions: Check your account settings for help options

  • Feedback on responses: The thumbs down button on any Claude response lets you flag concerns

Frequently asked questions

We worked with ThroughLine to provide answers to common questions about using a crisis helpline.

Is there a cost for using these crisis support tools?

Crisis helplines and the safety plan are both free. Standard phone or texting rates, as well as data usage, from your carrier may apply, but the service itself is free.

Where can I find a helpline?

If you're in the United States, the 988 Suicide & Crisis Lifeline is available by call or text. For other countries, a directory of services worldwide maintained by ThroughLine can be found at claude.findahelpline.com.

Does talking to a helpline actually make a difference?

Studies consistently show that crisis counseling reduces distress and helps people feel more grounded. Responders are specifically trained to help during difficult moments, including supporting people through thoughts of self-harm.

I'm not in a crisis. Is it still okay to call?

Absolutely. Many people reach out when they're stressed, lonely, or just having a hard day. You don't need to meet some threshold of "bad enough" to deserve support.

Can I call about someone else I'm worried about?

Yes. Helplines support people who are concerned about others too. They can offer guidance on how to approach the situation and be helpful to the person you care about.

Are there options besides phone calls?

Many helplines offer text and online chat alongside traditional phone support. You can use whatever channel feels most comfortable to you. Additionally, the optional safety plan is a digital tool that can also be used.

Will the helpline contact my family or anyone else?

Generally, no. Conversations with support personnel are kept confidential. The main exception is if a responder believes there's an immediate, serious safety risk - and even then, they'll typically try to work with you first. Different helplines have slightly different policies, so feel free to ask when you connect.

What about non-English speakers or people outside the United States?

Helplines exist in countries around the globe, many offering support in local languages. You can locate services in your region on claude.findahelpline.com. The digital safety plan is currently available in English, German, Spanish, French, Italian, Portuguese, Russian, Japanese, and Chinese, with more languages added regularly.

Is it okay to contact a helpline multiple times?

Yes, though some services have guidelines around frequency. Feel free to ask about their approach when you're connected.

Does Anthropic send my Claude conversations to helplines or the safety plan?

No. Your interactions with Claude remain with Anthropic. Helpline personnel or the safety plan have no access to your messages, account information, or anything else related to your use of Claude.

What if I have to wait to speak with someone?

High demand sometimes means wait times. If that happens, you can stay on the line, try reaching out via a different method (chat instead of phone, for instance), or contact an alternative helpline. claude.findahelpline.com lists multiple options for most locations. Additionally, the safety plan can be completed digitally while you are waiting.

I feel nervous about reaching out.

That's a common feeling. Helplines understand this and won't push you to share more than you're ready to. You control the pace and depth of the conversation. If it helps, you might start with something simple: "I'm feeling nervous about this call."

How are the crisis resources in Claude selected?

We work with ThroughLine, an organization that curates and maintains a global directory of verified crisis helplines. The resources shown are selected based on your location to provide relevant, local support options. The safety plan tool is provided by Koko, a nonprofit that builds free, anonymous mental health tools.

Did this answer your question?