Skip to main content

Log in to your Claude account

When you open Claude on a web browser (claude.ai), the desktop app, or a mobile app, you will see two different options for logging in to your Claude account.

Continue with Google

Click “Continue with Google” if you want to use your Google account credentials to log in to Claude. This opens a modal where you can enter your Google email address and password. After entering your credentials and clicking “Next,” you will be authenticated into your Claude account.

Continue with email

If you’d prefer to use your email address to log in, enter it in the field pictured above, and click “Continue with email.” This will send you an email with the subject line “Secure link to log in to Claude.ai” and a login link.

Clicking the link on the same device

If you requested the login email and clicked the link using the same device, you’ll be automatically redirected to your logged-in Claude account.

Clicking the link on another device

If you requested the login email and clicked the link using a different device (requesting from a web browser and clicking the email link on a phone, for example), then you will still see a “Sign in with Claude.ai” link in the email, but clicking it will generate a verification code. You should enter this code on the original device where you requested the login email to authenticate.

Authenticating to subscription plans

Claude offers subscription plans (Free, Pro, Max, Ultra, Team, Enterprise) that let subscribers authenticate using OAuth tokens or other methods. Subscription plans can only be used by subscribers, and the usage included in these plans is designed to support ordinary use of native Anthropic applications, including the Claude web, desktop, and mobile applications and Claude Code.

The preferred way to access Anthropic services using third-party software, tools, or services (“third-party tools”), including open-source projects, is through API key authentication through Claude Console or a supported cloud provider, or through linked billing in apps that offer it. Anthropic may at its discretion allow paid subscribers who have enabled usage credits to use certain third-party tools to access Anthropic services included in paid subscription plans, but reserves the right to draw use of such third-party tools from usage credits rather than subscription limits. Users are responsible for any usage credit charges incurred this way. Use of third-party tools that misrepresent their identity to Anthropic’s servers, attempt to route third-party traffic against subscription limits, or otherwise violate applicable terms or policies is prohibited and such use may be enforced against.

Developers

If you’re building a product, application, or tool for others, use API key authentication through Claude Console or a supported cloud provider. You can also offer linked billing, which lets your customers link their own Claude Console organization to your app and pay Anthropic directly, without sharing an API key. Applications that misrepresent their identity to Anthropic’s servers, attempt to route third-party traffic against subscription limits, or otherwise violate applicable terms or policies are prohibited and may be enforced against.


Troubleshooting

I entered my email address but I haven’t received my login email.

If you requested a login email but you haven’t received it yet, do the following:

  • Check your spam and junk folders for emails from @mail.anthropic.com.

  • Check your server's quarantined emails.

  • Whitelist @mail.anthropic.com in your email settings.

  • Try logging in again after a few minutes.

Note: Business, government, or .edu email users may need to contact their IT department to adjust email security settings.

I received the email but I'm still having trouble logging in.

If you received the login email but can’t log in with the link or code, take note of the error message you’re seeing. If you’re creating an account or logging in for the first time and seeing a message about your phone number, please refer to Verifying your phone number.

Otherwise, visit the Claude status page to check if there are any known service disruptions or maintenance activities. If the status page shows an ongoing system-wide incident, it's best to wait for service restoration before attempting further troubleshooting.


Frequently asked questions

How can I set a password for my Claude account?

It’s not possible to create a dedicated password for your Claude account at this time.

Can I use my Claude account across multiple devices?

To use your Claude account across multiple devices, enter the same email address you use to log in on your usual device. For example, if you signed up for your Claude account on a web browser, you can access the same account on the Claude mobile apps by entering the same email address when you log in.

I have multiple accounts – how can I switch between them?

If you have both an individual Claude account and a Team or Enterprise plan account tied to the same email address, follow these steps to switch to your other account:

  1. Click your initials in the bottom left corner.

  2. Select the desired account.

  3. Look for the check mark indicating the active account.

If your accounts are on different email addresses, log out, then log in with the other email address. See Move your personal Claude account to a Team or Enterprise organization.

I don’t want to use “Continue with Google” to log in anymore; how can I revoke access to my Google account?

If you've previously authenticated using Google, you can follow these steps to unlink your Google account from Claude and use only the emailed login link moving forward:

  1. Locate “Claude by Anthropic” in the list and click on it.

  2. Click "See details."

  3. Click the "Stop using Sign in with Google” button.

You should also follow these steps if you're experiencing issues with Google login. After clearing your existing connection, try logging in to Claude again using "Continue with Google."

I used Apple’s Hide My Email feature to create my Claude account – how can I log in on another device?

If you signed up for your Claude account using Apple's Hide My Email feature, follow these steps to log in:

  1. Use your @privaterelay.appleid.com email address.

  2. Click "Continue with email" on Claude, Claude Desktop, or Claude Mobile.

  3. A secure login link will be sent to the address you entered, and Apple forwards it to the inbox set in your Apple Hide My Email settings. If you don't see it, check that forwarding is on and goes to an inbox you can open. Learn more about managing your apps with Sign in with Apple.

  4. Click the “Sign in with Claude.ai” link in the email you received to log in.

If you are already logged in to Claude for iOS, you can see the email address you used:

  1. Open Claude for iOS.

  2. Open the side menu.

  3. Tap the gear or your initials at the bottom.

  4. Look for your email address under Settings.

Did this answer your question?