Skip to main content

Enforce network-level access control with Tenant Restrictions

Tenant Restrictions are available for members of Enterprise plans and Console organizations.

Tenant Restrictions enable IT administrators on Enterprise plans to enforce network-level access control for Claude. Tenant Restrictions also apply to artifacts, including Claude Docs. This feature ensures that users on corporate networks can only access approved organizational accounts, preventing unauthorized use of personal accounts.

How it works

When enabled, your network proxy injects an HTTP header into requests to Claude. Anthropic validates this header and blocks access from any organization not in the allowed list.

Supported authentication methods:

  • Web access (claude.ai)

  • Desktop / App Access

  • API key authentication

  • OAuth token authentication

Header format

anthropic-allowed-org-ids: <org-uuid-1>,<org-uuid-2>,...
  • Comma-delimited list of organization UUIDs

  • No spaces between values

Example:

anthropic-allowed-org-ids: 550e8400-e29b-41d4-a716-446655440000,6ba7b810-
9dad-11d1-80b4-00c04fd430c8

Split large allowlists across multiple headers

If your allowlist is too long for a single header line on your proxy platform, split it across numbered continuation headers. Append ;n=K to the base header to declare the total number of header lines, then add the remaining UUIDs in headers anthropic-allowed-org-ids1 through anthropic-allowed-org-ids{K-1}.

anthropic-allowed-org-ids: <org-uuid>,<org-uuid>,...;n=K
anthropic-allowed-org-ids1: <org-uuid>,<org-uuid>,...
...
anthropic-allowed-org-ids{K-1}: <org-uuid>,<org-uuid>,...
  • Maximum of 10 header lines (K ≤ 10)

  • Maximum of 500 organization UUIDs total across all lines

  • Your proxy must send every declared slot. If you set ;n=3, all three headers must be present on the request.

  • Configure your proxy to overwrite these headers on every request rather than add them only if absent.


Configuration steps

1. Find your organization UUID

Members of Enterprise plans can find this in two different places:

  1. Navigate to Settings > Account and find Organization ID.

  2. Navigate to Organization settings > Organization and access and scroll down to the bottom of the page to locate Organization ID.

Members of Console organizations can find this in Settings > Organization.

If you use or are setting up Centralized Management, also add your parent organization ID to the header. You can find it under Organization settings > Organization and access in Claude, or Settings > Organization in Console.

2. Configure your network proxy

Configure your proxy to inject the header for Claude traffic:

Rule: Claude Tenant Restriction
Application: claude.ai, api.anthropic.com, claude.com, anthropic.com
Action: Inject Header
Header Name: anthropic-allowed-org-ids
Header Value:
TLS Inspection: Required

3. Test your configuration

From restricted network, test with your org's API key:

curl https://api.anthropic.com/v1/messages \
-H "x-api-key: $CLAUDE_API_KEY" \
-H "anthropic-version: 2023-06-01" \
-H "content-type: application/json" \
-d '{"model":"claude-sonnet-4-6","max_tokens":1024,"messages":
[{"role":"user","content":"Hello"}]}'


Error responses

Access blocked

When a user's organization isn't on the allowlist, they receive a 403 error:

{
"type": "error",
"error": {
"type": "permission_error",
"message": "Access restricted by network policy. Contact IT Administrator.",
"error_code": "tenant_restriction_violation"
}
}

Header configuration errors

If your proxy sends the headers incorrectly, requests fail with a 400 status and one of these messages:

  • Multiple anthropic-allowed-org-ids headers: A header name appeared more than once on the same request. Configure your proxy to overwrite each header rather than append a duplicate.

  • Malformed anthropic-allowed-org-ids headers: The ;n=K value is invalid, a declared continuation slot is missing or extra, or the total allowlist exceeds 500 UUIDs.

Supported proxy platforms

  • Cato Networks (Tenant Restriction policy)

  • Cloudflare Zero Trust / Gateway (HTTP policy, add custom request headers)

  • Island (header injection in Island Enterprise Browser, Island Extension, and Secure Web Gateway)

  • Netskope (Header Insertion rules)

  • Palo Alto Prisma Access (SaaS App Management)

  • Zscaler ZIA (Cloud App Control policies)

  • Generic HTTPS proxies with header injection capability

Use cases

Scenario

Header Value

Single Organization

<your-org-uuid>

Multiple Organizations (Partners)

<org-uuid-1>,<org-uuid-2>

Security benefits

  • Data Loss Prevention: Block personal account usage from corporate networks.

  • Compliance: Enforce data residency and access policies.

  • Shadow IT Control: Prevent unauthorized Claude usage.

  • Audit Trail: Complete visibility into access attempts.

Backward compatibility

  • No impact to networks without tenant restrictions configured.

  • Standard authentication continues for unmanaged networks.

  • Existing API key authentication remains unchanged.

Did this answer your question?