Skip to main content

Restrict access to Claude with IP allowlisting

IP allowlisting is available for Enterprise plans only.

IP allowlisting enables Enterprise plan administrators to control which IP addresses can access Claude through their organization. This feature ensures that requests can only be made from approved network locations, providing an additional layer of security.

When enabled, we validate the source IP address of every authenticated request against your organization's configured allowlist. Requests from IP addresses not added to the allowlist will be blocked.

IP allowlisting supports CIDR ranges. For example: 10.0.0.0/8, 2001:db8::/32.

What IP allowlisting covers

When IP allowlisting is on, the following are only available from your allowlisted IP addresses:

  • Chats and projects

  • Artifacts, including Claude Docs and other artifact types

  • Artifact links shared within your organization

  • Live editing and collaboration in Claude Docs

  • Access to Claude Docs from connected tools

If someone in your organization opens an artifact from an IP address that isn't on your allowlist, they see an access-denied message instead of the content.

Important: Artifacts shared outside your organization aren't limited by your allowlist. To keep artifacts behind your allowlist, turn off External sharing and Email invitations outside your organization in Organization settings > Artifacts. Artifacts you've allowed for external sharing individually stay available outside your allowlist. Learn more about managing sharing outside your organization.

How to configure IP allowlisting

If your Enterprise organization is interested in enabling an IP allowlist, please compile a list of all necessary CIDR ranges for your organization, including office locations, VPN exit points, and any other approved access points. Omitting required CIDR ranges could result in users getting locked out of Claude. Then, reach out to your Anthropic Contact or our Support team to share your list of CIDR ranges. They can add these to your account’s allowlist to enable the feature.

When a request originates from an IP address that’s not in your allowlist, access is denied. Users should contact their IT administrator if they believe they're being blocked in error.

Did this answer your question?