Skip to main content

HIPAA-ready Enterprise plans

This feature is available for Enterprise plans only (both self-serve and sales-assisted).

We offer a HIPAA-ready version of Claude that is available for organizations on Enterprise plans that choose to process protected health information (PHI) through Claude. This article explains what the offering includes, which features are available, and how to get started.

Overview

The HIPAA-ready Enterprise offering is designed for healthcare providers, health plans, healthcare data processors, and their business associates who are subject to HIPAA requirements. This offering includes a Business Associate Agreement (BAA), functionality, and safeguards designed to support an organization's HIPAA compliance requirements.

Who is this for?

This offering is designed for HIPAA-covered entities and their business associates, including:

  • Healthcare providers (e.g., hospitals, clinics, physicians)

  • Health plans and insurers

  • Healthcare data processors

  • Business associates that handle PHI on behalf of covered entities

  • Other HIPAA regulated entities

If you're unsure whether your organization benefits from a HIPAA-ready product, ask yourself: will you be processing protected health information through Claude? If yes, you need the HIPAA-ready offering with a BAA.

Feature availability

The HIPAA-ready Enterprise offering includes many of the features available on standard Enterprise plans—but enabling HIPAA doesn't bring every feature under your BAA. Features fall into three categories: covered by your BAA, available but not covered, and disabled. PHI should only be processed through covered features, so it's important for administrators to know which features fall in which category and to configure their workspace accordingly. The Implementation Guide for HIPAA Entities on the Anthropic Trust Center lists every feature's status and is the authoritative source.

Important: Enabling HIPAA alone doesn't bring Claude Code or Cowork under your BAA. The Primary Owner must also apply the HIPAA configuration to Claude Code (local mode) and Cowork (local mode). This configuration is currently only available to organizations with an Anthropic account team. Claude Code (local mode) is Claude Code in the terminal and in the Code tab of Claude Desktop. Cowork (local mode) is Cowork in Claude Desktop.

  • Before the Primary Owner applies the configuration: Cowork is available but not covered under your BAA. Claude Code is covered only with zero data retention (ZDR) enabled, which is available on qualified accounts only. Without ZDR, Claude Code is also available but not covered. Don't use PHI with a product that isn't covered.

  • After the Primary Owner applies the configuration: Your BAA covers Claude Code (local mode) and Cowork (local mode). Cloud features such as Claude Code cloud sessions, Claude Code Remote Control, and Cowork in the cloud aren't available. The Primary Owner can't remove the configuration.

Learn how to get the configuration and how to prepare in Unified Claude Coverage for HIPAA customers.

Additional resources

For detailed implementation requirements and technical specifications, review the Implementation Guide for HIPAA Entities on the Anthropic Trust Center. You can download the Implementation Guide directly during the setup flow.

Note: You'll need to request access to view the Implementation Guide. Requests from domains matching existing customer accounts are approved automatically.


Get started

Eligible Enterprise organizations can enable HIPAA directly from organization settings—no sales or legal cycle required. The Business Associate Agreement (BAA) is included in the flow as click-to-accept, so there's no separate document to sign and return. Clicking “Accept and Enable HIPAA” constitutes acceptance of the BAA.

Eligibility

Your organization must be on an Enterprise plan to enable HIPAA. Some Enterprise organizations can't enable HIPAA from organization settings. If you're the Primary Owner and “Enable” is grayed out, hover over it to see what to do next. If it says to contact Anthropic Support, reach out to request HIPAA. It isn't enabled until you see the checkmark described under Confirmation. Team plans and individual plans (Free, Pro, Max, and Ultra) can't enable HIPAA.

HIPAA configuration isn't available for Claude for Teachers school and district organizations, so you won't see a HIPAA option under Organization settings > Data and privacy. Claude for Teachers organizations handle student data under the K-12 Terms of Service and K-12 Data Processing Agreement, with FERPA-configured protections. Learn more in Claude for Teachers: your data and our terms.

Only the Primary Owner of the organization can accept the BAA and enable HIPAA. Other Owners or Admins can't complete this flow on the org's behalf. If you're an admin but not the Primary Owner of the Enterprise organization, ask your Primary Owner to sign in and complete enablement.

Before you begin

Two things to know up front:

  • Enabling HIPAA resets certain settings across your organization. Some configurations return to defaults as part of the transition to a HIPAA-ready state. The onboarding modal and the Implementation Guide (downloadable during the flow) detail what changes.

  • This is a one-way decision. Once HIPAA is enabled and the BAA is accepted, the change can't be reversed from organization settings.

You must review the BAA and the Implementation Guide before accepting, as this is an irreversible organization transition.

Note: The BAA offered through the self-serve flow is a standard agreement and can't be modified.

Enable HIPAA

  1. Sign in to Claude as the Primary Owner and go to Organization settings > Data and privacy.

  2. Go to HIPAA Compliance.

  3. Click “Enable” to open the consent flow. If “Enable” is grayed out, see Eligibility.

  4. Download the Business Associate Agreement, review it, then click “Next.”

  5. Download the Implementation Guide, review it, then click “Next.”

  6. Click “Accept and enable HIPAA.”

Confirmation

Once enabled, you'll see a checkmark in the HIPAA Compliance section of organization settings, confirming your organization has been configured to process PHI through Claude in accordance with HIPAA. If you don't see this checkmark, your organization isn't enabled. Enabling HIPAA alone doesn't bring Claude Code or Cowork under your BAA. The Primary Owner must also apply the HIPAA configuration to Claude Code (local mode) and Cowork (local mode). See Unified Claude Coverage for HIPAA customers.

The onboarding modal will guide you through next steps for your team.

For help with the BAA, the Implementation Guide, or post-enablement questions, reach out to your Anthropic account team or our support team.


If you have an existing API BAA

If your organization signed a BAA for Claude API usage before December 2, 2025, that agreement only covers API usage—it does not extend to the HIPAA-ready Enterprise plan. To add this Enterprise plan access, you'll need to sign a new BAA with your account team.

BAAs signed after December 2, 2025 can cover both API usage and the Enterprise plan under a single agreement.

If you use the Claude API, learn more about HIPAA-ready Claude API access and how to set it up.

Did this answer your question?