Skip to main content

HIPAA-ready Enterprise plans

This feature is available for Enterprise plans only (both self-serve and sales-assisted).

We offer a HIPAA-ready version of Claude that is available for organizations on Enterprise plans that choose to process protected health information (PHI) through Claude. This article explains what the offering includes, which features are available, and how to get started.

Overview

The HIPAA-ready Enterprise offering is designed for healthcare providers, health plans, healthcare data processors, and their business associates who are subject to HIPAA requirements. This offering includes a Business Associate Agreement (BAA), functionality, and safeguards designed to support an organization's HIPAA compliance requirements.

Who is this for?

This offering is designed for HIPAA-covered entities and their business associates, including:

  • Healthcare providers (e.g., hospitals, clinics, physicians)

  • Health plans and insurers

  • Healthcare data processors

  • Business associates that handle PHI on behalf of covered entities

  • Other HIPAA regulated entities

If you're unsure whether your organization benefits from a HIPAA-ready product, ask yourself: will you be processing protected health information through Claude? If yes, you need the HIPAA-ready offering with a BAA.

Feature availability

The HIPAA-ready Enterprise offering includes many of the features available on standard Enterprise plans—but enabling HIPAA doesn't bring every feature under your BAA. Features fall into three categories: covered by your BAA, available but not covered, and disabled. PHI should only be processed through covered features, so it's important for administrators to know which features fall in which category and to configure their workspace accordingly. The Implementation Guide for HIPAA Entities on the Anthropic Trust Center lists every feature's status and is the authoritative source.

Important: Enabling HIPAA alone doesn't bring Claude Code or Cowork under your BAA. The Primary Owner must also apply the HIPAA configuration to Claude Code (local mode) and Cowork (local mode). This configuration is currently only available to organizations with an Anthropic account team. Claude Code (local mode) is Claude Code in the terminal and in the Code tab of Claude Desktop. Cowork (local mode) is Cowork in Claude Desktop.

  • Before the Primary Owner applies the configuration: Cowork is available but not covered under your BAA. Claude Code is covered only with zero data retention (ZDR) enabled, which is available on qualified accounts only. Without ZDR, Claude Code is also available but not covered. Don't use PHI with a product that isn't covered.

  • After the Primary Owner applies the configuration: Your BAA covers Claude Code (local mode) and Cowork (local mode). Cloud features such as Claude Code cloud sessions, Claude Code Remote Control, and Cowork in the cloud aren't available. The Primary Owner can't remove the configuration.

Learn how to get the configuration and how to prepare in Unified Claude Coverage for HIPAA customers.

Additional resources

For detailed implementation requirements and technical specifications, review the Implementation Guide for HIPAA Entities on the Anthropic Trust Center. You can download the Implementation Guide directly during the setup flow.

Note: You'll need to request access to view the Implementation Guide. Requests from domains matching existing customer accounts are approved automatically.


Get started

Eligible Enterprise organizations can enable HIPAA directly from organization settings—no sales or legal cycle required. The Business Associate Agreement (BAA) is included in the flow as click-to-accept, so there's no separate document to sign and return. Clicking “Accept and Enable HIPAA” constitutes acceptance of the BAA.

Eligibility

Your organization must be on an Enterprise plan to enable HIPAA. Some Enterprise organizations can't enable HIPAA from organization settings. If you're the Primary Owner and “Enable” is grayed out, hover over it to see what to do next. If it says to contact Anthropic Support, reach out to request HIPAA. It isn't enabled until you see the checkmark described under Confirmation. Team plans and individual plans (Free, Pro, Max, and Ultra) can't enable HIPAA.

HIPAA configuration isn't available for Claude for Teachers school and district organizations, so you won't see a HIPAA option under Organization settings > Data and privacy. Claude for Teachers organizations handle student data under the K-12 Terms of Service and K-12 Data Processing Agreement, with FERPA-configured protections. Learn more in Claude for Teachers: your data and our terms.

Only the Primary Owner of the organization can accept the BAA and enable HIPAA. Other Owners or Admins can't complete this flow on the org's behalf. If you're an admin but not the Primary Owner of the Enterprise organization, ask your Primary Owner to sign in and complete enablement.

Before you begin

Three things to know up front:

  • Enabling HIPAA resets certain settings across your organization. Some configurations return to defaults as part of the transition to a HIPAA-ready state. The onboarding modal and the Implementation Guide (downloadable during the flow) detail what changes.

  • This is a one-way decision. Once HIPAA is enabled and the BAA is accepted, the change can't be reversed from organization settings.

  • Some files may not be available afterward. Before you enable HIPAA, ask members to save any files they need from chats, Cowork tasks, and Claude Code cloud sessions.

You must review the BAA and the Implementation Guide before accepting, as this is an irreversible organization transition.

Note: The BAA offered through the self-serve flow is a standard agreement and can't be modified.

Enable HIPAA

  1. Sign in to Claude as the Primary Owner and go to Organization settings > Data and privacy.

  2. Go to HIPAA Compliance.

  3. Click “Enable” to open the consent flow. If “Enable” is grayed out, see Eligibility.

  4. Download the Business Associate Agreement, review it, then click “Next.”

  5. Download the Implementation Guide, review it, then click “Next.”

  6. Click “Accept and enable HIPAA.”

Confirmation

Once enabled, you'll see a checkmark in the HIPAA Compliance section of organization settings, confirming your organization has been configured to process PHI through Claude in accordance with HIPAA. If you don't see this checkmark, your organization isn't enabled. Enabling HIPAA alone doesn't bring Claude Code or Cowork under your BAA. The Primary Owner must also apply the HIPAA configuration to Claude Code (local mode) and Cowork (local mode). See Unified Claude Coverage for HIPAA customers.

The onboarding modal will guide you through next steps for your team.

For help with the BAA, the Implementation Guide, or post-enablement questions, reach out to your Anthropic account team or our support team.


If you have an existing API BAA

If your organization signed a BAA for Claude API usage before December 2, 2025, that agreement only covers API usage—it does not extend to the HIPAA-ready Enterprise plan. To add this Enterprise plan access, you'll need to sign a new BAA with your account team.

BAAs signed after December 2, 2025 can cover both API usage and the Enterprise plan under a single agreement.

If you use the Claude API, learn more about HIPAA-ready Claude API access and how to set it up.

Did this answer your question?