Skip to main content

Account management FAQs

How do I change my team name?

Owners can update the team name on their plan by navigating to Organization settings > Organization and clicking "Update" under the current team name. Type in a new name and click "Save."

How can I change a Team or Enterprise plan member’s name?

It's not possible to change another user's name on their behalf, but a user can edit their own name by following these steps:

  1. Log in to your Claude account.

  2. Navigate to Settings > General.

  3. Make edits to the "Full name" field and click "Save changes."

Can I create multiple teams?

For Team plans:

Yes, you can create multiple teams by purchasing multiple Team plans. To create a new Team plan, you can navigate directly to our team creation page and start by naming your team.

For Enterprise plans:

If you're interested in purchasing multiple Enterprise plans, you can reach out to our Sales team.

How do I view a list of all members on a team?

Admins and Owners can view a list of all members on a team by navigating to Organization settings > Organization.

How can I view or add allowed email domains?

The email domain that was used to create your Team or Enterprise plan organization is the allowed email domain for your team members. After the account is created, Owners of organizations that are not using domain capture can add additional domains by following these steps:

  1. Click "Add or edit domains" under Domains.

  2. In the Update organization email domains modal that appears, enter the new domain.

  3. Click the "+" button to add the domain.

  4. Click the "Save" button.

Owners can remove domains by opening up the same modal and clicking the trash can icon to the right of the domain:

While the account creator must use a business email address, you can add public domains like @gmail.com, @yahoo.com, and @hotmail.com as allowed domains for other members of your organization.

Did this answer your question?