# Get started with Claude Cowork

This article explains how to use **[Claude Cowork](https://claude.com/product/cowork)**, which brings Claude Code's agentic capabilities to knowledge work beyond coding.

## Availability

Claude Cowork is available on paid plans (Pro, Max, Ultra, Team, and Enterprise):

- **Claude Desktop for macOS, Windows, and Linux (beta)**:  Available on all paid plans. Download or update at **[claude.com/download](https://claude.com/download)**.

- **Web and Claude Mobile:** Pro, Max, Ultra, and Team plans (in beta on Team), and Enterprise plans when an owner enables it.

- **Claude in Chrome side panel:** All paid plans. On Enterprise plans, an owner needs to enable Claude in Chrome and Cowork in the cloud. See **[Get started with Claude in Chrome](https://support.claude.com/en/articles/12012173-get-started-with-claude-in-chrome)** for more information.

The new Claude experience, which combines chat and Cowork, is rolling out to Pro, Max, and Ultra plans. On Team plans (in beta) and Enterprise plans, it's available where **Chat and Cowork unified** is turned on. If your message box no longer shows "Chat" and "Cowork" options, you have the new experience, and some steps in this article may look different. Learn more in **[Claude Cowork and chat are one Claude](https://support.claude.com/en/articles/16761823)**.

On desktop, web, and mobile, chat and Cowork share one home, so you start both from the same place. Find the message box and select "Cowork," then describe your task. To go back to a regular conversation, select "Chat." In the Chrome side panel, opening the panel starts a Cowork session directly.

---

## What is Claude Cowork?

Claude Cowork uses the same agentic architecture that powers Claude Code, with no terminal required. Instead of responding to prompts one at a time, Claude can take on complex, multi-step tasks and execute them on your behalf.

With Cowork, you can describe an outcome, step away, and come back to finished work—formatted documents, organized files, synthesized research, and more. Cowork runs your sessions remotely in the cloud, so your sessions and files live with your Claude account and follow you across desktop, web, and mobile. Chat and Cowork now share one home, so handing Claude a task starts from the same message box as a conversation. With scheduled tasks, Claude can complete work for you automatically. With projects, you can organize related tasks into persistent workspaces with their own files, links, instructions, and memory.

**Important:**

- Cowork has unique risks due to its agentic nature and internet access.

- Cowork respects your current network egress permissions.

  - **Important:** Network egress permissions don't apply to the web fetch or **[web search](https://support.claude.com/en/articles/10684626-enabling-and-using-web-search)** tools or MCPs, including Claude in Chrome. Web fetch runs server-side and is limited to search results and URLs you've shared.

  - Team or Enterprise plan owners can turn off web search for Cowork and Chat in **[Organization settings > Capabilities](https://claude.ai/admin-settings/capabilities)**, or Claude in Chrome via **[Organization settings > Claude in Chrome](https://claude.ai/admin-settings/browser-extension).**

- You control your Cowork tasks and can delete a task at any time using the "Delete" option (click "⋮" next to the task, or select tasks from your Tasks list and click the trash icon). Your Cowork task will be removed from your task history immediately, and deleted from our backend storage systems within 30 days, in accordance with our **[data retention periods](https://privacy.claude.com/en/articles/10023548-how-long-do-you-store-my-data)**.

- For more information, review **[Use Cowork safely](https://support.claude.com/en/articles/13364135-using-cowork-safely)**.

For important limitations and considerations for Team and Enterprise organizations using Cowork, see **[Cowork for Team and Enterprise plans](https://support.claude.com/en/articles/13455879-cowork-for-team-and-enterprise-plans)**.

### Key capabilities

- **Work from anywhere:** Sessions in the cloud follow your Claude account. Start a task on one surface, steer it from another, and pick up the finished output wherever you are. See **[Use Claude Cowork on web, desktop, and mobile](https://support.claude.com/en/articles/15520349)**.

- **Work that continues without you:** In sessions in the cloud, Claude keeps working when you close your laptop or step away.

- **Shared memory with chat:** In sessions in the cloud, Claude starts from what it already remembers from your chats, and what comes up in a Cowork task carries back to chat. To run a single task without memory, turn "Memory" off in the "+" menu before you send the first message. This is set when the task starts and can't be changed later. Learn more about **[Claude's memory](https://support.claude.com/en/articles/11817273-use-claude-s-chat-search-and-memory-to-build-on-previous-context#h_82126ebcc9)**.

- **Direct local file access:** On desktop, Claude can read from and write to your local files without manual uploads or downloads.

- **Sub-agent coordination:** Claude breaks complex work into smaller tasks and coordinates parallel workstreams to complete them.

- **Professional outputs:** Generate polished deliverables like Excel spreadsheets with working formulas, PowerPoint presentations, and formatted documents.

- **Edit drafts in place:** When Claude drafts a Markdown document, highlight the text you want changed, click "Edit with Claude," and type your request. Claude makes the edit right where you marked it, with no need to describe the section in your task thread.

- **Long-running tasks:** Work on complex tasks for extended periods without conversation timeouts or context limits interrupting your progress.

- **Scheduled tasks:** Create and save tasks that you can have Claude run on-demand or automatically on a cadence of your choosing. Scheduled tasks run in the cloud, with no device online.

- **Spreadsheets and presentations:** Cowork can produce spreadsheets and slides that can be further edited with Claude for Excel and Powerpoint.

- **Projects:** Group related tasks into workspaces with their own files, context, instructions, and memory. See **[Organize your tasks with projects in Cowork](https://support.claude.com/en/articles/14116274-organize-your-tasks-with-projects-in-cowork)**.

- **Browser actions:** For tasks that touch websites, Claude can open sites, read pages, click, type, and fill forms. On desktop, Claude uses a browser built into the Claude Desktop app by default, with nothing to install. If you already use Claude in Chrome, Claude works in your own browser instead, and you can change your preferred browser anytime in **[Settings > Cowork](https://claude.ai/settings/cowork)**. You can also run a Cowork session directly in the Chrome side panel. Learn more in **[Use the built-in browser in Claude Cowork](https://support.claude.com/en/articles/16607400)** and **[Get started with Claude in Chrome](https://support.claude.com/en/articles/12012173-get-started-with-claude-in-chrome)**.

---

## How Claude Cowork runs your tasks

Cowork runs your tasks in the cloud. Claude's work runs on Anthropic's servers, in an isolated environment, and your sessions and files are saved to your Claude account. Work continues if you close your laptop, and you can open the same session from any surface.

When a task needs something on your computer, like a local file or your browser, Claude reaches it through the Claude Desktop app on that computer. When you start a task in Cowork, Claude:

1. Analyzes your request and creates a plan.

2. Breaks complex work into subtasks when needed.

3. Runs code and shell commands in an isolated environment on Anthropic's servers.

4. Coordinates multiple workstreams in parallel if appropriate.

5. Delivers finished outputs to your session, where you can preview and download them.

You maintain visibility into what Claude is planning and doing throughout the process so you can steer when it matters, or let Claude run independently.

---

## Get started

### Requirements

- **Paid Claude subscription:** Cowork is available to paid Claude plans (Pro, Max, Ultra, Team, Enterprise) only.

- **For local file access, browser use, and computer use:** The **[Claude Desktop app](https://support.claude.com/en/articles/10065433-installing-claude-desktop)** for macOS or Windows, open and connected. These capabilities reach things on your computer, so they need the app even though your session runs in the cloud.

- **Active internet connection:** Required throughout the session.

## Start a Cowork session

**Note:** If your message box doesn’t show “Chat” and “Cowork” options, you have the new Claude experience. Skip step 2, since every conversation can take on a Cowork task.

Chat and Cowork share one home. To start a session on any surface:

1. Open Claude on the web at claude.ai, in the Claude Desktop app, or in the Claude mobile app.

2. In the message box, select "Cowork."

3. Describe the task you want Claude to complete.

4. Review Claude's approach, then let it run.

**Note:** Sessions keep running even when the desktop app is closed or your computer is asleep. If your task uses local files, your browser, or your computer, keep the desktop app open so Claude can reach them.

## What to expect during a task

When Claude is working on a task in Cowork:

- **Progress indicators** show what Claude is doing at each step.

- **Transparency:** Claude surfaces its reasoning and approach so you can follow along.

- **Steering:** You can jump in to course-correct or provide additional direction mid-task.

- **Check in from anywhere:** Open the same session on another surface to monitor progress, answer Claude's questions, or redirect the work.

- **Parallel work:** For complex tasks, Claude may coordinate multiple sub-agents working simultaneously.

- **Deletion protection:** When using Cowork, Claude requires your explicit permission before permanently deleting any files. You will see a permission prompt and will need to select "Allow" before Claude is allowed to perform deletion tasks.

Tasks can run for extended periods depending on complexity. You can monitor progress or step away and return when Claude finishes.

---

## Choose how Claude checks with you

Cowork has three modes that control when Claude asks your permission before taking an action, like using your connectors. You can change the mode at any time from the mode selector in the chat box.

**Note:** If you have the new Claude experience, the permission setting in the message box offers **Auto** (rolling out as the default on Pro, Max, Ultra, and Team plans) and **Manual** (default on Enterprise plans, except in the Cowork side panel in Chrome). If you last chose Manual in a browser or app, new conversations there keep starting in Manual. If you haven't chosen a mode, new conversations start in the default.

|                   | **Connector tool permission: "Always allow"**                                                                                                                                                             | **Connector tool permission: "Needs approval"**                               | **Connector tool permission: "Always ask"** | **Connector tool permission: "Blocked"** |
| ----------------- | --------------------------------------------------------------------------------------------------------------------------------------------------------------------------------------------------------- | ----------------------------------------------------------------------------- | ------------------------------------------- | ---------------------------------------- |
| **"Manual" mode** | Approved                                                                                                                                                                                                  | Asks for permission                                                           | Asks for permission                         | Denied                                   |
| **"Auto" mode**   | Runs without asking you and without the automated check. The exception is a tool its connector marks as destructive, such as one that deletes data: that tool is still checked, or Claude asks you first. | Runs without asking you, unless an automated check flags the action as risky. | Asks for permission (**see below**)         | Denied                                   |
| **"Skip" mode**   | Approved                                                                                                                                                                                                  | Approved                                                                      | Asks for permission (**see below**)         | Denied                                   |

In Auto mode, an automated check reviews actions before they run, except as noted in the table. It can miss risky actions. To approve every "Needs approval" action yourself, use Manual. As a reminder, you control which connectors Claude can use via the "+" menu in the chat box or the **[Customize > Connectors](https://claude.ai/customize/connectors)** page.

**Note:** On Team and Enterprise plans, your admin controls whether "Automatically approve" is available to your organization and whether new tasks start in it. If your admin turns it off, the mode doesn't appear in your mode selector. Your organization may also require per-task approval for write-capable connector tools, so "Always allow" preferences may not apply. See **[Use Claude Cowork on Team and Enterprise plans](https://support.claude.com/en/articles/13455879-use-claude-cowork-on-team-and-enterprise-plans#h_1bd1fa754d)**.

**Manually approve (Manual)**, formerly "Ask before acting." Claude pauses and asks for approval for actions. You review each request and choose Allow or Deny.

**Automatically approve (Auto).** Claude keeps working without stopping to ask about every step. Instead, Claude reviews each action for safety (such as checking for data exfiltration or **[prompt injection](https://support.claude.com/en/articles/13364135-use-claude-cowork-safely)**) and automatically blocks anything it determines to be unsafe. Connector tools you've set to "Always allow" are the exception: see the table above. When an action is blocked, Claude looks for a safer way to finish the task or pauses and asks you directly. If Claude keeps running into blocks, it switches back to asking your permission for each step. When Claude uses a browser or your computer, the automated check that reviews its actions can see the latest screenshot, and Anthropic can keep a copy of that screenshot in its record of the check.

Before making auto mode the default in Claude Code, we tested it internally and with third-party red-teaming. We used those findings to strengthen how auto mode works across all our products. It gives you the speed of letting Claude work without interruptions, with a layer of protection that "Skip all approvals" doesn't have: actions are reviewed before they happen, except connector tools you've set to "Always allow." *Of course, no defense is perfect and no mode replaces your judgment. For work with real consequences—money, messages sent as you, important files—stay close and review what Claude does or consider switching back to "Manually approve."*

Auto mode applies to all of your existing connectors, plugins, the built-in browser, Claude in Chrome, and some Cowork actions like fetching websites.

**Skip all approvals (Skip)**, formerly "Act without asking." Claude doesn't pause to ask and nothing checks its actions automatically. The exception is a connector tool you've set to "Always ask." Claude is built to ask before each use of that tool, even in Skip. A scheduled task may finish without it. Only use "Skip" when you completely trust every action, connector, file, app, etc. involved in the task.

### Have Claude always ask before using a connector tool

"Always ask" is rolling out gradually on Pro, Max, Ultra, Team, and Enterprise plans. On Team and Enterprise plans, your organization's settings come first, so you may not see this option.

To approve a specific connector tool yourself, such as one that sends email, set it to "Always ask." Claude is built to ask before each use of that tool, in chat and Cowork, in every mode. It isn't fully supported in Dispatch or research yet.

1. On the web or in Claude Desktop, navigate to **[Customize > Connectors](https://claude.ai/customize/connectors)**.

2. Select the connector.

3. Select the **Permissions** tab to see **Tool permissions**.

4. On the tool's row, choose "Always ask."

Claude pauses until you choose "Allow once" or decline. Your answer replaces Auto mode's automated check for this tool, so review each request before you allow it. If you choose "Always allow" for the tool or its group, including in a chat or on your phone, it overrides this setting.

"Always ask" applies only to the tool you choose. Claude may be able to get the same information with a different tool, in this connector or another one, without asking you. If other tools can reach that information, set them to "Always ask" too, if they have this option.

Scheduled tasks may wait for your answer or finish without the tool. To let one task use the tool without asking, click "Scheduled" in the left sidebar on the web or in Claude Desktop, then open the task and edit it. Set its approval mode to Manual, and choose "Allow for all scheduled runs" when Claude asks.

---

## Add global and folder instructions

### Global instructions

You can give Claude standing instructions that apply to every Cowork session. Use this to specify your preferred tone, output format, or background on your role.

**Note:** In the new Claude experience, **Global instructions** are part of **Instructions for Claude** in **Settings > Your Claude** (or **Settings > Account** in the older Settings layout), and they apply to every conversation.

To set global instructions:

1. Navigate to **[Settings > Cowork](https://claude.ai/settings/cowork)**.

2. Click "Edit" next to **Global instructions**.

3. Type your instructions in the text box and click "Save":

![](https://downloads.intercomcdn.com/i/o/lupk8zyo/2525926874/15324ac4155d7802272e8bdef04b/ec66cd09-a4db-4f1d-8f30-226c9d126333?expires=1796163300&amp;signature=c3f36e33547eaff04c057bb0cecf002de18f30f5d5583088d522010d617277e0&amp;req=diUlE8B8m4lYXfMW1HO4zcDl697tMFKz8iWjaktE941k8M%2FOZYizE3aOGdtN%0AFLbinukIxGS7vciGFQI%3D%0A)

### Folder instructions

Folder instructions add project-specific context to Cowork when you select a local folder on desktop. Claude can also update these on its own during a session.

---

## Claude Cowork plugins

Plugins customize how Claude works for your role, team, and company. Each one bundles skills, connectors, and sub-agents into a single package. A plugin you add is saved to your account, so it works in chat and Claude Code as well as Cowork. For details on finding, adding, and customizing plugins, see **[Use plugins in Claude](https://support.claude.com/en/articles/13837440-use-plugins-in-cowork)**.

---

## Schedule recurring tasks

You can set up tasks that Claude runs automatically or on demand. To schedule a task, type `/schedule` in any Cowork task. You can also click "Scheduled" in the left sidebar to view, create, and manage your scheduled tasks.

Scheduled tasks run in the cloud, so they don't need your computer to be awake or the desktop app open.

For more in-depth details, see **[Schedule recurring tasks in Cowork](https://support.claude.com/en/articles/13854387-schedule-recurring-tasks-in-cowork)**.

---

## Usage limits

Multi-step tasks, like ones that run code, create files, or use your connected apps and browser, use more of your usage than a quick question. Each step Claude takes uses tokens.

If you're hitting usage limits often, try:

- Grouping related work into one task instead of several.

- Starting a new conversation for unrelated work, so Claude isn't carrying extra context.

- Telling Claude when you only need a quick answer, not a file or finished deliverable.

- Checking your usage in **[Settings > Usage](https://claude.ai/settings/usage)**.

For more information, see **[Usage limit best practices](https://support.claude.com/en/articles/9797557-usage-limit-best-practices)**.

---

## Permissions and security

Cowork runs with layered protections:

- **Session isolation:** Claude's work runs in an isolated environment on Anthropic's servers, separate from your computer and your network. Shell commands and code Claude writes run inside that environment. Isolation protects your computer; it doesn't change what Claude can read or do through the access you've granted.

- **Controlled file and network access:** Claude can only read and write files in folders you've connected, and network access follows the egress settings you've configured.

**Important:** Claude has access to the local files you grant it permission to access, and can take real actions on your behalf. Review Claude's planned actions before allowing it to proceed, especially when working with sensitive files.

Permissions work the same as for chat. You control:

1. Which **[MCPs you connect to Claude](https://claude.ai/settings/connectors)** and how often they ask for permission. In Auto mode, tools set to "Needs approval" can run without asking you. See **[Choose how Claude checks with you](#h_c274f6c9b5)**.

2. **[Claude's internet access](https://claude.ai/settings/capabilities)**

Please carefully assess how much you trust an MCP or website before extending access beyond Claude's default settings.

---

## Example use cases

Cowork is designed for complex, multi-step work that benefits from file access and extended execution time. Here are some examples:

### File and document management

- **Organize files:** "Organize my Downloads folder by type and date" — Claude can sort hundreds of files into categorized folders.

- **Process receipts:** Drop receipts in a folder and ask Claude to create a formatted expense report.

- **Batch rename:** Rename files with consistent patterns like YYYY-MM-DD formatting.

### Research and analysis

- **Research synthesis:** Combine information from web searches, articles, papers, and notes into coherent reports or summaries.

- **Transcript analysis:** Extract themes, key points, and action items from meeting notes, interviews, or lecture recordings.

- **Personal knowledge synthesis:** Analyze your notes, journals, or research files to surface patterns, themes, and connections you might have missed.

### Document creation

- **Spreadsheets with formulas:** Generate Excel files with working VLOOKUP, conditional formatting, and multiple tabs—not just CSVs that need fixing.

- **Presentations:** Create slide decks from rough notes or meeting transcripts.

- **Reports from messy inputs:** Turn voice memos and scattered notes into polished documents.

### Data and analysis

- **Statistical analysis:** Outlier detection, cross-tabulation, and time-series analysis on your data files.

- **Data visualization:** Generate charts using your data.

- **Data transformation:** Clean, transform, and process datasets.

For more detailed examples, see our **[use cases](https://claude.com/resources/use-cases)** and filter by the "Cowork" category.

---

## Current limitations

Some Cowork capabilities are not yet available:

- **No session sharing:** Sessions can't be shared with others, but you can share individual artifacts you create during a session. Learn more about **[using artifacts in Claude Cowork](https://support.claude.com/en/articles/14729249)**.

- **Some features are desktop-only:** Live artifacts created before August 19, 2026 and plugins that include local MCP servers work through the desktop app only.

We're iterating on Cowork based on feedback. To share feedback on Free, Pro, Max and Ultra plans, use the feedback button in the app. If you're on a Team or Enterprise plan, you won't see a feedback button in the app, so you should contact your organization admin or your Anthropic Contact if you have suggestions.

---

## Troubleshooting

### I'm seeing "Setting up Claude's workspace" when I start Cowork; what does this mean?

This message is expected and indicates that Cowork is updating to the most recent version to apply any fixes and improvements.

### Claude stopped working on my task

For local sessions (on Pro, Max, and Ultra plans, **[tasks you started on your computer before October 6](https://support.claude.com/en/articles/15520349-use-claude-cowork-on-web-desktop-and-mobile#h_f951c27c48)**), ensure the Claude Desktop app was open throughout the entire task. If the app was closed or your computer went to sleep, the session may have ended. Sessions in the cloud keep running in the background; open the session from any surface to check its progress.

### I'm hitting usage limits quickly

Multi-step tasks use more of your usage than quick questions. Group related work into one task, start a new conversation for unrelated work, and check your usage in **[Settings > Usage](https://claude.ai/settings/usage)**. Learn more in **[Usage limit best practices](https://support.claude.com/en/articles/9797557-usage-limit-best-practices)**.

### Files aren't appearing where expected

Check that you've granted Claude the appropriate file access permissions. Review the output location Claude specified when completing the task.