How to change your Console color modeLog in to your Console account.Go to platform.claude.com/settings/general.Under Appearance, select System, Light, or Dark.