# Export your organization's data

Organization data exports are only available to Team and Enterprise plan Primary Owners. Data exports include conversation data and the user data for your organization. Primary Owners and Owners can also let users export their own data. Learn more in the **[Let users export their own data](#h_68f7c2a1e0)** section below.

If you're an individual Claude user on a Free, Pro, Max, or Ultra plan looking to export your data, see **[Export your Claude data](https://support.claude.com/en/articles/9450526)**.

Primary Owners of Team and Enterprise plans can export organization data from **[Organization settings > Data and privacy](https://claude.ai/admin-settings/data-privacy-controls)** on the web app or Claude Desktop.

**Important:** Data exports don’t include the Word, Excel, PowerPoint, or PDF files that Claude creates. Users can download these files from the chat while they’re available. Enterprise organizations using the Compliance API may also be able to retrieve them. Exports also don’t include security center attestation data.

Follow these steps to export your organization's data:

1. Click on your initials in the lower left corner of your account.

2. Select "Organization settings" from the menu.

3. Click "Data and privacy" to open that section.

4. Click on the "Export Data" button.

Once the export has been processed, you will receive a download link via email.

**Important:** Messages, files, and projects deleted from your account, either manually by individual users or via enterprise retention settings, will not be included in data exports initiated after the deletion.

Please note:

- There may be a small delay while the export is generated.

- The email will be sent to the address associated with your account.

- You must be signed in to your account to download your data using this link.

- The download link will expire 24 hours after it's created, and it may work only once, so download the file right away.

- If your link expires or won't open, you can request a new one by repeating the export process.

If you're an Enterprise Primary Owner looking to export audit logs, see **[How to access audit logs](https://support.claude.com/en/articles/9970975-how-to-access-audit-logs)**.

---

## Let users export their own data

Owners and Primary Owners can let users in your organization export their own chats without exporting the whole organization.

To turn this on:

1. Navigate to **[Organization settings > Data and privacy](https://claude.ai/admin-settings/data-privacy-controls)**.

2. In the “Data management” section, turn on “Allow members to export their own data."

Once the setting is on, users export their data from **[Settings > Privacy](https://claude.ai/settings/data-privacy-controls)** in Claude on the web or Claude Desktop. Exports aren’t available in Claude for iOS or Claude for Android. Each export covers the user’s own chats and doesn’t include the contents of uploaded files. Learn more about **[exporting your Claude data](https://support.claude.com/en/articles/9450526)**.

**Note:** Primary Owners don’t see the personal "Export data" button, even when this setting is on. These roles export the whole organization’s data using the steps above.