Skip to main content

Log in to your Console account

When you navigate to the Claude Console, you will see two different options for logging in to your Console account.

Continue with Google

Click "Continue with Google" if you want to use your Google account credentials to log in to the Console. This opens a modal where you can enter your Google email address and password. After entering your credentials and clicking "Next," you will be authenticated into your Console account.

Continue with email

If you'd prefer to use your email address to log in, enter it in the field pictured above, and click "Continue with email." This will send you an email with the subject line "Secure link to log in to Claude Console" and a login link.

Clicking the link on the same device

If you requested the login email and clicked the link using the same device, you'll be automatically redirected to your logged-in Console account.

Clicking the link on another device

If you requested the login email and clicked the link using a different device (requesting from a web browser and clicking the email link on a phone, for example), then you will still see a "Sign in to Claude Console" button in the email, but clicking it will generate a verification code. You should enter this code on the original device where you requested the login email to authenticate.

Troubleshooting

I entered my email address but I haven't received my login email.

If you requested a login email but you haven't received it yet, do the following:

  • Check your spam and junk folders for emails from @mail.anthropic.com.

  • Check your server's quarantined emails.

  • Whitelist @mail.anthropic.com in your email settings.

  • Try logging in again after a few minutes.

Note: Business, government, or .edu email users may need to contact their IT department to adjust email security settings.

I received the email but I'm still having trouble logging in.

If you received the login email but can't log in with the link or code, take note of the error message you're seeing. Visit the Claude status page to check if there are any known service disruptions or maintenance activities. If the status page shows an ongoing system-wide incident, it's best to wait for service restoration before attempting further troubleshooting.

Frequently Asked Questions

How can I set a password for my Console account?

It's not possible to create a dedicated password for your Console account at this time.

Does my organization use Single Sign-On (SSO)?

If you're a member of an organization that has configured single sign-on for the Console, you'll be redirected to your SSO provider when you attempt to log in. For information about setting up SSO for your organization, see Set up single sign-on (SSO).

I have multiple Console accounts – how can I switch between them?

If you're a member of multiple Console organizations tied to the same email address, follow these steps to switch to your other account:

  1. Click your initials in the bottom left corner to open a menu showing all the accounts tied to your logged-in email address.

  2. Select the desired account.

  3. Look for the check mark indicating the active account.

I don't want to use "Continue with Google" to log in anymore; how can I revoke access to my Google account?

If you've previously authenticated using Google, you can follow these steps to unlink your Google account from the Console and use only the emailed login link moving forward:

  1. Locate "Claude by Anthropic" in the list and click on it.

  2. Click "See details."

  3. Click the "Stop using Sign in with Google" button.

Can I have both a Claude account and a Console account?

Yes, you can have both a Claude account (for using Claude at claude.ai) and a Console account (for accessing the Workbench and Claude API). These are separate accounts, though you can use the same email address for both. Learn more in Can I have a Claude account and a Console account?

Did this answer your question?