# Purchase and manage seats on Enterprise plans

This article covers how to add seats, manage your seat allocation, and handle member access on Enterprise plans. For pricing and billing details, see **[How am I billed for my Enterprise plan?](https://support.claude.com/en/articles/11526368-usage-based-enterprise-plans)**

**Permissions note:** Of the built-in roles, only Owners and Primary Owners can purchase seats and access **[Organization settings > Organization and access](https://claude.ai/admin-settings/organization)**. Org members with a **[custom role](https://support.claude.com/en/articles/13930452-manage-custom-roles-on-enterprise-plans)** that has the Billing permission set to "Can manage" can also purchase seats. Admins and above can reassign seat types for members in **[Organization settings > Members](https://claude.ai/admin-settings/members)**. To check your role, click your name or initials in the lower left corner—your role is listed next to your organization's plan type.

For information on adding and removing members from your organization, see **[Manage members on Team and Enterprise plans](https://support.claude.com/en/articles/13133750-managing-members-on-team-and-enterprise-plans)**.

**Important:** The main sections of this article describe the current Enterprise seat model, which applies to all new Enterprise plans.

- If your organization was provisioned before the transition to the single Enterprise seat and you see **Chat** and **Chat + Claude Code** seat types in **[Organization settings > Members](https://claude.ai/admin-settings/members)**, refer to **[Information for Chat and Chat + Claude Code plans](#h_2673e097fb)**.

  - **[HIPAA-ready Enterprise organizations](https://support.claude.com/en/articles/13296973-hipaa-ready-enterprise-plans)** are an exception: they are provisioned with separate Chat and Chat + Claude Code seat types and are not eligible for the single Enterprise seat billing model.

- If you see **Standard** and **Premium** seat types, refer to **[Information for seat-based Enterprise plans](#h_6a78e30e26)**.

- Chat-only seats and Standard/Premium seats are no longer available for new contracts—both legacy plan types are transitioning to the single Enterprise seat at their next renewal.

---

## Your seat type

Usage-based Enterprise plans use a single seat type: the **Enterprise seat**, priced per user per month (billed annually). This seat includes access to Claude on web, desktop, and mobile, as well as Claude Code.

Enterprise plans require a minimum of 20 seats.

---

## Who can use a seat

Each Enterprise seat is assigned to one named individual, and only that person may use it. This applies to every Enterprise seat type, including legacy Chat, Chat + Claude Code, Standard, and Premium seats. This means:

- Only the assigned user may sign in to the account. Users can't share login credentials or let others use their account.

- Users can't use another user's account to get around their own spend limits or usage limits.

Reassigning a seat is meant for normal team changes, such as a user joining, leaving, or changing roles. It isn't designed for rotating one seat among several active users. To give someone else access, assign them their own seat.

---

## Purchase new seats

You can add seats to your Enterprise plan at any time during your annual term. New seats are prorated for the remainder of your billing cycle and charged immediately.

1. Log in with your Owner or Primary Owner account.

2. Go to **[Organization settings > Organization and access](https://claude.ai/admin-settings/organization)**.

3. Click "Manage" under **Total seats**.

4. Click "Add or change seats."

5. Enter the number of seats you'd like to add.

6. Review your changes and the prorated charge before confirming.

7. Click "Confirm & purchase" to finalize.

**Note:** You can also purchase a seat while adding a new member. If you don't have an available seat when inviting someone, you'll be prompted to purchase one.

For details on how seat additions are billed, see **[How am I billed for my Enterprise plan?](https://support.claude.com/en/articles/11526368-how-am-i-billed-for-my-enterprise-plan)**

---

## Remove seats

**Self-serve Enterprise plans:** Seats cannot be removed during your annual term. You can add seats at any time, but reductions to your seat count only take effect at renewal. If you need to make an exception, contact **[our Sales team](https://claude.com/contact-sales)** to discuss converting to a sales-assisted plan.

**Sales-assisted Enterprise plans:** Contact your account manager to discuss changes to your seat allocation.

Removing a member from your organization is different from reducing your seat count. When you remove a member, their seat becomes available to assign to someone else, so your total seat allocation and bill don't change. To reduce your bill, you'll need to reduce your total seat allocation. See **[Manage members on Team and Enterprise plans](https://support.claude.com/en/articles/13133750-managing-members-on-team-and-enterprise-plans)** for instructions on removing members.

---

## Temporarily remove a member's access

The **No seat assigned** option lets you temporarily remove a member's access to Claude without removing them from your organization. This is useful for contractors or team members who need intermittent access.

To unassign a member:

1. Go to **[Organization settings > Members](https://claude.ai/admin-settings/members)**.

2. Find the member you want to unassign.

3. Click the dropdown under **Tier**.

4. Select "No seat assigned."

To restore their access, repeat the process and select “Enterprise seat.”

**Note:** Members with no seat assigned remain part of your organization but can't use Claude until you reassign them a seat. They do not count toward your organization's seat limit. Pending invitations do count. If "Add member" is unavailable even though seats show as available, revoke pending invitations that won't be accepted, or purchase additional seats.

---

## Seat assignment with JIT or SCIM provisioning

**[Users provisioned via JIT or SCIM](https://support.claude.com/en/articles/13133195-setting-up-jit-or-scim-provisioning-to-manage-user-assignments-on-team-or-enterprise-plans)** are automatically assigned an Enterprise seat when they're added, provided one is available in your allocation. If no seat is available, provisioning will not complete until an owner purchases an additional seat.

Admins and above can manually adjust a member's status (e.g., remove their seat assignment) afterward in **[Organization settings > Members](https://claude.ai/admin-settings/members)**.

---

## Cancel your Enterprise plan

**Self-serve Enterprise plans:** An Owner or Primary Owner can cancel your plan from **[Organization settings > Billing](https://claude.ai/admin-settings/billing)**. Cancellation takes effect at the end of your current annual billing cycle—your organization will continue to have access until then.

**Sales-assisted Enterprise plans:** Reach out to your Anthropic Contact or **[our Sales team](https://claude.com/contact-sales)** to discuss cancellation.

---

## Information for Chat and Chat + Claude Code plans

**Important:** Chat and Chat + Claude Code are legacy seat types that are no longer available for new Enterprise contracts. This section only applies to organizations that were provisioned with these seat types before the transition to the single Enterprise seat. If you recently signed a new Enterprise contract, the main sections of this article apply to you—your plan uses the single Enterprise seat, which includes Claude Code access for all members.

Some existing usage-based Enterprise organizations currently have two seat types: **Chat** and **Chat + Claude Code**. If you see these seat types in **[Organization settings > Members](https://claude.ai/admin-settings/members)**, this section applies to you. Your plan will transition to the single Enterprise seat model at your next contract renewal—see below for more information.

### Seat types

| **Seat type**      | **What's included**                         |
| ------------------ | ------------------------------------------- |
| Chat               | Claude on web, desktop, and mobile apps     |
| Chat + Claude Code | Everything in Chat, plus Claude Code access |

You can mix and match seat types based on your team's needs. Assign Chat + Claude Code seats to team members who need coding workflows, while keeping others on Chat seats.

### Reassign users between seat types

You can move users between Chat and Chat + Claude Code seats within your existing allocation.

1. Go to **[Organization settings > Members](https://claude.ai/admin-settings/members)**.

2. Find the member you want to reassign.

3. Click the dropdown under **Tier**.

4. Select "Chat" or "Chat + Claude Code."

Members moved from Chat + Claude Code to Chat will lose Claude Code access, and vice versa.

The **Tier** dropdown only shows seat types your plan already owns. If your plan includes Chat + Claude Code seats but they're all assigned, you'll be prompted to purchase one. If your plan has no seats of that type, see **[Purchase new seats](#h_91344d9191)** above to add one first.

### Swap users between seat types

If all your Chat + Claude Code seats are assigned and you need to move one user to that type while moving another off it, use **No seat assigned** to free up a seat first.

**Example:** You have ten Chat + Claude Code seats, all assigned. You want to move User A (currently on Chat + Claude Code) to Chat, and move User B (currently on Chat) to Chat + Claude Code — without purchasing an additional seat.

1. Go to **[Organization settings > Members](https://claude.ai/admin-settings/members)**.

2. Find User A and change their seat type to "No seat assigned." This frees up one Chat + Claude Code seat.

3. Find User B and change their seat type to "Chat + Claude Code." They now occupy the freed seat.

4. Find User A and change their seat type to "Chat."

### Seat assignment with JIT or SCIM provisioning

Users provisioned via JIT or SCIM are automatically assigned to the highest-available seat type (Chat + Claude Code, if available) when they're added. Admins and above can manually reassign seat types afterward in **[Organization settings > Members](https://claude.ai/admin-settings/members)**.

You can also use Advanced Group Mappings with JIT or SCIM to provision users directly to a specific seat type.

### Transition to the single Enterprise seat

**Note: [HIPAA-ready organizations](https://support.claude.com/en/articles/13296973-hipaa-ready-enterprise-plans)** are provisioned with separate Chat and Chat + Claude Code seat types and are not eligible for the unified seat type.

At your next renewal, you will switch to the single Enterprise seat model upon signing a new contract. This seat includes Claude Code, Cowork, Chat and more.

Reach out to your Anthropic Contact or **[our Sales team](https://claude.com/contact-sales)** with questions about your upcoming renewal.

---

## Information for seat-based Enterprise plans

**Important:** Standard and Premium are legacy seat types that are no longer available for new Enterprise contracts. This section only applies to organizations that were provisioned with these seat types before the transition to usage-based billing. If you recently signed a new Enterprise contract, the main sections of this article apply to you.

Some Enterprise organizations are on older seat-based plans with a different billing structure than the usage-based model described above. If you see **Standard** and **Premium** seats in **[Organization settings > Members](https://claude.ai/admin-settings/members)**, this section applies to you.

### Seat types

| **Seat type** | **What's included**                              |
| ------------- | ------------------------------------------------ |
| Standard      | Core Enterprise features and usage limits        |
| Premium       | Everything in Standard, plus higher usage limits |

**Note:** Only Admins and above can see each user’s seat type, shown in the **Tier** column in **[Organization settings > Members](https://claude.ai/admin-settings/member)**. Other users can’t see their own seat type anywhere in Claude. If you need to confirm whether your seat is Standard or Premium, ask an Owner or Admin in your organization.

### Reassign users between seat types

You can move users between Standard and Premium seats within your existing allocation.

1. Go to **[Organization settings > Members](https://claude.ai/admin-settings/members)**.

2. Find the member you want to reassign.

3. Click the dropdown under **Tier**.

4. Select "Standard" or "Premium."

Members moved from Premium to Standard will have lower usage limits, and vice versa.

The **Tier** dropdown only shows seat types your plan already owns. If your plan includes Premium seats but they're all assigned, reassigning another user to Premium will prompt you to purchase an additional seat. If your plan has no seats of that type, see **[Purchase new seats](#h_91344d9191)** above to add one first.

### Swap users between seat types

If all your Premium seats are assigned and you need to move one user to Premium while moving another to Standard, use **No seat assigned** to free up a seat first.

**Example:** You have ten Premium seats, all assigned. You want to move User A (currently on Premium) to Standard, and move User B (currently on Standard) to Premium—without purchasing an additional seat.

1. Go to **[Organization settings > Members](https://claude.ai/admin-settings/members)**.

2. Find User A and change their seat type to "No seat assigned." This frees up one Premium seat.

3. Find User B and change their seat type to "Premium." They now occupy the freed seat.

4. Find User A and change their seat type to "Standard."

### Billing and usage credits

Seat-based Enterprise plans charge a flat monthly fee per seat that includes usage limits. Owners can enable usage credits to allow team members to continue working after reaching their seat's usage limits. For details, see **[Manage usage credits for Team and seat-based Enterprise plans](https://support.claude.com/en/articles/12005970-)**.

For specific information about seat-based Enterprise pricing, reach out to your Anthropic Contact or **[our Sales team](https://claude.com/contact-sales)**.

### Transition to the single Enterprise seat

At your next contract renewal, your plan will transition to the usage-based single Enterprise seat model described in the main sections of this article. If you'd like to migrate before your renewal, reach out to your Anthropic Contact or **[our Sales team](https://claude.com/contact-sales)**.

**Important:** Before you move to the single Enterprise seat, review your organization, group, and individual spend limits in **[Organization settings > Usage](https://claude.ai/admin-settings/usage)**. After the move, they count all usage, not just usage credits, so a low limit can quickly block your users. To learn more, see **[Claude Enterprise seat type migration guide](https://support.claude.com/en/articles/14128681)**.