Skip to main content

Switch to a different Identity Provider (IdP)

If your parent organization is enrolled in Centralized Management, parent Owners and Admins manage identity providers, SSO certificates, and verified domains at admin.claude.com instead. Learn more about getting started with Centralized Management.

This guide walks you through the process of migrating your Claude or Console organization from one identity provider to another while preserving user access and avoiding disruption.

Note: This process applies to organizations that already have SSO configured. If you're setting up SSO for the first time, see Setting up single sign-on (SSO).

Before you begin

  • Confirm you have the required role:

    • For Team or Enterprise plans: You must be an Owner or Primary Owner.

    • For Claude Console: You must be an Admin.

  • Notify your users in advance that they will be temporarily signed out during the migration.

  • Schedule the switch during a low-disruption period.

  • Ensure that the SSO and SCIM email attribute for all users in your new IdP exactly matches what was used with your previous IdP. If these email addresses don't match exactly, users will be provisioned with duplicate accounts.

Steps to switch your IdP

  1. Disable SCIM pushes from your current IdP (if applicable): Stop Create/Update events on your current IdP's side to prevent any sync signals from being sent during the migration.

    1. For more information about SCIM, see Setting up JIT or SCIM provisioning.

  2. Switch provisioning mode to "Invite only" (if applicable): Wait approximately one hour after disabling SCIM pushes, then navigate to the "Identity and access" page on all connected Claude (claude.ai/admin-settings/organization) or Console (platform.claude.com/settings/identity) organizations. Under Global SSO Configuration, set the provisioning mode to "Invite only."

    1. This stops SCIM from automatically managing users—users remain in the organization but are no longer subject to SCIM events.

  3. Delete the SCIM directory (if applicable): Click "Manage SCIM" > "Delete Directory." When in invite only mode, deleting the directory will not trigger directory sync events, including user deprovisioning.

  4. Delete the SSO connection: Turn off Require SSO for Claude and Require SSO for Console if they're on. Otherwise, people can be blocked from signing in until the change takes effect. Then click "Manage SSO," select "Delete connection" under Danger zone, and type DELETE CONNECTION to confirm.

    1. Important: This can't be undone. It will sign out everyone with an email address on your verified domains. They will be able to sign in via email link until you turn Require SSO back on.

  5. Verify the deletion: Refresh the "Identity and access" page and confirm that the button state has changed from "Manage SSO" to "Setup SSO."

  6. Set up your new IdP for SSO and provisioning: Follow the SSO setup steps and configure JIT or SCIM with group mappings enabled (if needed) to ensure all users are assigned in the new IdP with the correct groups for all your connected Claude and/or Console organizations. If applicable, after setup you can click "Manage SCIM" to verify which users have synced to the directory and confirm they're associated with the correct groups. If you required SSO before the switch, turn it back on after you test the new connection. It stays off until you do.

  7. Re-enable provisioning (if applicable): Select "Approve automatically (JIT)" or "Sync with SCIM" to switch the provisioning mode and click "Save Changes" to apply.

Did this answer your question?