Skip to main content

Invite members to the Claude Console

The instructions in this article apply to your overall Console organization. If you are working within a specific Console Workspace, see this article: Create and manage Workspaces in the Claude Console.

Only organization Admins can manage Console members and invitations. See Claude Console roles and permissions.

Invite members to your Console organization

  1. Log in as a Admin.

  2. Go to the Members page (platform.claude.com/settings/members).

  3. Click the "+ Invite" button in the upper right corner of the page.

  4. Enter up to 50 email addresses in the text box, separated by commas or new lines.

  5. Select the role for the new users from the drop-down.

  6. Click "Send Invites."

  7. The newly-added users will receive an emailed invite and appear on the Members list with a "Pending" badge.

Do Console invitations expire?

Yes, newly-invited members have three weeks to accept the invitation via email.

Revoke invitations to your Console organization

  1. Locate the "Pending" member on the Members page (platform.claude.com/settings/members).

  2. Click the trash can icon to the right of the listed user to revoke their invitation.

  3. Confirm the action by clicking "Revoke" in the Revoke invitation? modal.

Did this answer your question?