Skip to main content

Use interactive connectors in Claude

Interactive connectors are available for all users on Claude, Cowork, Claude Desktop, and Claude for iOS/Android. The side panel, full-site views, and opening or pinning interactive connectors from Claude’s navigation are rolling out on the web and in Claude Desktop to accounts with the new Claude experience. They aren’t available on Claude Mobile yet.

What are interactive connectors?

Some connectors can now display live, interactive apps directly within your Claude conversations. Instead of returning text-only responses, these connectors render interfaces—like analytics dashboards, task boards, or design tools—that you can interact with without leaving the chat.

For example, you might ask Claude about your project status, and instead of just describing it, Claude opens your Asana board right in the conversation. You can check off tasks, update statuses, and keep chatting with Claude—all in one place.

Some interactive connectors can also open a tool’s site in Claude. You can make changes yourself or ask Claude to make them. Each connector’s developer chooses which of these views and actions to support, so what you see varies by connector.

Claude can also generate its own custom visuals—diagrams, charts, and simple interactive elements built from scratch for your question. When a connected service offers an interactive interface that handles your request, like an MCP app, Claude will use it. Custom visuals fill the gaps when no connector interface fits what you’re asking for.

For more on Claude-generated visuals, see Custom visuals in chat.


How interactive connectors appear

Interactive connectors display in three ways:

Inline cards are compact components embedded directly in the conversation. They're ideal for quick summaries, confirmations, and single actions—like a status update or a message draft ready to send.

Side panel keeps the interactive connector open beside your chat, so you can keep chatting and watch it update. Expand it to full screen from the panel’s title bar.

Fullscreen view provides an immersive interface for complex interactions like data visualizations, document editing, or detailed project views. The conversation input remains available so you can continue talking to Claude while interacting with the connector.

If you need to ask Claude to modify something, refine a result, or navigate to a different context, type in the conversation input—Claude can interpret your request and update the interface accordingly. Claude can only take actions the connector’s developer has made available. You approve these actions the same way you approve any connector’s actions.

Interact with connectors

You can interact directly with elements inside the connector:

  • Filter, sort, or drill into data

  • Toggle settings, check boxes, or make selections

  • Confirm and execute actions (mark complete, send, save)

  • Expand and collapse content sections

  • Ask Claude to make changes in the interactive connector you have open

If you need to ask Claude to modify something, refine a result, or navigate to a different context, type in the conversation input—Claude can interpret your request and update the interface accordingly.

Open and pin interactive connectors

You can open a supported interactive connector from Claude's navigation without asking Claude first, and pin it to your sidebar. If you see your library in the sidebar, follow these steps:

To open an interactive connector:

  1. Open your library. If you see tabs, select "Artifacts."

  2. Select the connector's tile. If it doesn't have one, click "New" in the top right, then "More templates" or "More," and select the connector.

When an interactive connector is open full page, ask Claude about it in the box at the bottom, or work in it yourself.

To pin an interactive connector:

  1. Hover over your library in the sidebar and click "+."

  2. Select "Pin to sidebar."

Some Free accounts don't have the "+," and health and banking apps can't be pinned yet.

Note: Pins are saved per browser, so a pin you add on the web doesn’t appear in Claude Desktop.

Which connectors are interactive?

In the Connectors Directory, connectors with this capability are marked with an "Interactive” badge. Current interactive connectors include:

  • Amplitude — View and interact with analytics dashboards

  • Asana — Manage tasks and project boards

  • Box — Work with documents and files

  • Canva — Create and edit designs

  • Clay — Manage contacts and outreach

  • Figma — Review and annotate designs

  • Hex — Explore data and notebooks

  • Slack — Draft and send messages

We’re adding support for more interactive connectors over time.

Get started with interactive connectors

  1. Navigate to the Connectors Directory.

  2. Look for connectors marked with the "Interactive" badge.

  3. Connect and authenticate with the connector.

  4. Start a conversation with Claude and ask about something the connector handles—the interactive elements will appear automatically when relevant.

Note: Interactive connectors are default on when you have the relevant connector enabled. No additional setup is needed.

Considerations for Team and Enterprise plans

Can Team and Enterprise owners control interactive connectors separately from standard connectors?

Yes. Team and Enterprise owners can disable the specific tool calls that render interactive connectors within Organization settings > Connectors. This does not disable the connector itself — text-based tool functionality continues to work normally.


Permissions and security

How are interactive connectors secured?

In-chat views run in sandboxed iframes with strict Content Security Policies. All communication between the interface and Claude uses auditable JSON-RPC messaging. Servers must predeclare which external domains they need, and the host can review HTML content before rendering.

Do interactive connectors require additional permissions beyond the connector itself?

Interactive connectors use the same permissions you granted when connecting the tool.

Who provides interactive connectors?

Third-party interactive connectors are provided by the connector’s developer, who is responsible for the content shown.

Can interactive connectors make purchases or financial transactions?

No. Purchases through a connector's in-chat views aren't supported.


Troubleshooting

The interface isn't appearing

  • Check that the connector is connected and enabled for your current conversation.

  • Try starting a new conversation and asking Claude a question that the connector handles.

The connector isn't responding to interactions

  • Check your internet connection.

  • Try refreshing the page or restarting Claude Desktop.

  • If the issue persists, disconnect and reconnect it from your connectors.

I want to disable interactive connectors

  • Team and Enterprise users: Ask your organization owner to disable the relevant tool calls in Organization settings > Connectors.

  • Individual users: You can disable specific connector tools via the "Search and tools" menu in your conversation.


I'm a developer. Where can I learn about building MCP Apps?

MCP Apps is the open-source extension to the Model Context Protocol that powers interactive apps. If you are building your own interactive connector, note that it must meet additional design, security, and testing requirements. For details, see Submitting to the Connectors Directory on Claude Docs.

Did this answer your question?