# Use Claude Cowork on Team and Enterprise plans

This article explains important limitations and considerations for Team and Enterprise organizations using Claude Cowork.

## Availability

Claude Cowork is available on paid plans (Pro, Max, Ultra, Team, and Enterprise):

- **Claude Desktop for macOS, Windows, and Linux (beta):** All paid plans. Download or update at **claude.com/download**.

- **Web and Claude Mobile:** Pro, Max, Ultra, and Team plans (in beta on Team), and Enterprise plans when an owner enables it.

- **Claude in Chrome side panel:** All paid plans. On Enterprise plans, an owner needs to enable Claude in Chrome and Cowork in the cloud. See **[Get started with Claude in Chrome](https://support.claude.com/en/articles/12012173)**.

The new Claude experience, which combines chat and Cowork, is rolling out to Pro, Max, and Ultra plans. On Team and Enterprise plans, it's available where **Chat and Cowork unified** is turned on. Organizations that haven't turned it on keep chat and Cowork as separate options, so this article still applies. Owners can learn more in the article that applies to your plan:

- **[Set up and manage the new unified Claude experience for your Team organization](https://support.claude.com/en/articles/18342806)**

- **[Set up and manage the new unified Claude experience for your Enterprise organization](https://support.claude.com/en/articles/17444462)**

---

## Where Cowork runs

On Team and Enterprise plans, Cowork sessions can run in two places:

- **Sessions in the cloud:** Running Cowork in the cloud lets members run tasks on Anthropic's infrastructure instead of their own machines. This means work continues across desktop, web, and mobile and scheduled tasks run when the laptop closes and no device is online.

- **Local sessions:** Claude's work runs on the user’s computer, with code in an isolated virtual machine.

## Admin controls

Claude Cowork is on by default, but organization owners can manually disable it. In organizations that have enabled HIPAA, Cowork is off by default. An Owner can turn on Cowork in **[Organization settings > Cowork](https://claude.ai/admin-settings/cowork)**.

### Enable or disable Cowork

1. Log in to your Team or Enterprise organization as an Owner or Primary Owner.

2. Navigate to **[Organization settings > Cowork](https://claude.ai/admin-settings/cowork)**.

3. Locate the **Enable for your organization** toggle under **Cowork**.

4. Toggle off to disable Cowork for all users in your organization.

This toggle controls whether Cowork is available at all. Whether sessions can run in the cloud is a separate control.

**Note:** This is an organization-wide setting. On Enterprise plans, you can use groups and custom roles to enable Cowork for specific teams. See **[Access controls](#h_8465b1b558)** below.

### Enable or disable sessions in the cloud

For Team and Enterprise plans, there's a separate organization-wide toggle in **[Organization settings > Cowork](https://claude.ai/admin-settings/cowork)** under "Run Cowork in the cloud."

- **Team plans:** on by default. An owner can turn it off any time from the "Run Cowork in the cloud" toggle.

- **Enterprise plans:** off by default. An owner turns on "Run Cowork in the cloud," then grants the Cowork in the cloud capability to a group with custom roles. See **[Manage custom roles on Enterprise plans](https://support.claude.com/en/articles/13930452-manage-custom-roles-on-enterprise-plans)**. With the HIPAA configuration applied to Claude Code (local mode) and Cowork (local mode), Cowork in the cloud isn't available, and no setting turns it on.

### Enable or disable the built-in browser

Claude can use the web in Cowork in two ways: a browser built into the Claude Desktop app, or your users' own Chrome browser through the Claude in Chrome extension. You can enable one, both, or neither.

- **Built-in browser:** Controlled from **[Organization settings > Capabilities](https://claude.ai/admin-settings/capabilities)**. On Team plans, it's on by default. Team owners can turn it off anytime. On Enterprise plans, it's on by default unless you've turned it off. In organizations that have enabled HIPAA, the built-in browser stays off until an Owner turns it on in **[Organization settings > Capabilities](https://claude.ai/admin-settings/capabilities)**. With the **[HIPAA configuration applied to Claude Code (local mode) and Cowork (local mode)](https://support.claude.com/en/articles/17318731)**, the built-in browser isn't available, and no setting turns it on. When it's off, users can't open the built-in browser and Claude can't use it.

- **Claude in Chrome:** Controlled from **[Organization settings > Claude in Chrome](https://claude.ai/admin-settings/browser-extension)**, and users' browsers still need the extension deployed or installed. See **[Claude in Chrome admin controls](https://support.claude.com/en/articles/13065128)**.

Both run the same safety layers: a blocklist for high-risk sites and safety checks on every action. Those automated checks can see the latest screenshot, and Anthropic can keep a copy of that screenshot in its record of the check. The built-in browser needs the Claude Desktop app open and online; Claude in Chrome needs the extension installed in the user's browser. Browser traffic comes from the user's machine, where the desktop app runs. To site operators it looks like traffic from that device, even when the session is steered from web or mobile.

Learn more in **[Use the built-in browser in Claude Cowork](https://support.claude.com/en/articles/16607400)**.

### Computer use (beta)

On Team and Enterprise plans, computer use doesn't work in tasks started with the "Cowork" option. It works in the new Claude experience once an owner turns it on. This is rolling out to organizations gradually. Learn more in **[Set up computer use for Team and Enterprise plans](https://support.claude.com/en/articles/18483812-set-up-computer-use-for-team-and-enterprise-plans)**.

### Auto mode availability

Two organization settings in **[Organization settings > Capabilities](https://claude.ai/admin-settings/capabilities)** control "Automatically approve" mode in Cowork:

- **Allow "Automatically approve" mode** controls whether members can use the mode. This setting is on by default, so the mode is available to your members unless you turn it off. When it's off, "Automatically approve" doesn't appear in your members' mode selector.

- **Start new tasks in "Automatically approve" mode** controls whether new chats and tasks can start in that mode. It's on unless you turn it off or **Allow "Automatically approve" mode** is off. It takes effect as "Automatically approve" rolls out as the default on Team plans. On Enterprise plans, new tasks outside the Cowork side panel in Chrome still start in "Manually approve." In the Cowork side panel in Chrome, new tasks already start in "Automatically approve," and this setting applies there now. Turn it off to keep "Manually approve" as the default. Users who have already picked a mode keep it, and scheduled tasks aren't affected.

Members can switch modes within any session.

Learn more about how the modes differ in **[Get started with Claude Cowork](https://support.claude.com/en/articles/13345190-get-started-with-claude-cowork#h_e1353133dd)**.

### Connector tool approvals

The organization setting **Allow "Always allow" for connector tools** in **[Organization settings > Cowork](https://claude.ai/admin-settings/cowork)** (under **Permissions**) controls whether members can skip per-task approval for write-capable connector tools in Cowork. This setting is off by default.

When the setting is off:

- The "Allow for all tasks" option appears grayed out in Cowork's approval dialog, even when your organization-wide tool policies allow these tools.

- Previously saved always-allow preferences for write tools aren't honored. Members approve these tools per task until the setting is turned on.

Read-only tools are exempt only when the connector annotates them as read-only. Most custom connectors don't annotate their tools, so every tool on those connectors is gated.

On Enterprise plans, this setting works alongside custom role grants, and the most restrictive layer wins. Role grants can't override it. For the full layering model, see **[Manage custom roles on Enterprise plans](https://support.claude.com/en/articles/13930452-manage-custom-roles-on-enterprise-plans#h_979e558d00)**.

### Plugins

Plugins are included with Cowork and controlled by the same admin toggle—there's no separate setting to manage plugin access within Cowork.

For details on what members can do with plugins, see **[Use plugins in Claude](https://support.claude.com/en/articles/13837440-use-plugins-in-cowork)**.

---

## Projects

Projects in Cowork let users organize tasks into dedicated workspaces with their own files, links, instructions, and memory. Projects are available to all Cowork users. There are no separate admin controls for projects, so owners cannot restrict project creation at the organization level at this time.

Projects are available wherever members use Cowork. Projects tied to a local folder support Cowork sessions on desktop only. For local sessions, project data is stored on the user's computer; for sessions in the cloud, projects are saved with the member's Claude account. For full details, see **[Organize your tasks with projects in Cowork](https://support.claude.com/en/articles/14116274-organize-your-tasks-with-projects-in-cowork).**

---

## Manage plugins for your organization

Owners can create plugin marketplaces to distribute curated plugins across their organization. This gives you control over which plugins users see and use in chat, Cowork, and Claude Code (for users who sign in to Claude Code with their Claude account).

- **Installed by default** — Automatically added for everyone in your organization. Members can turn it off if they choose.

- **Available to install** — Appears on the **Discover** tab for members to add on their own.

- **Required** — Automatically installed for all members. Members can’t turn it off or remove it.

- **Not available** — Hidden from members. Useful for staging or deprecating plugins.

On Enterprise plans, admins can also override these preferences for specific groups—for example, auto-installing a plugin for one team while hiding it from everyone else. For details, see **[Manage plugins for your organization](https://support.claude.com/en/articles/13837433-manage-cowork-plugins-for-your-organization)**.

---

## Company branding

Cowork now surfaces your organization's branding, including a redesigned home screen tailored to your team. Team and Enterprise owners can configure branding within **Organization settings**.

---

## Security, compliance, and monitoring

**Note:** For the most up-to-date and extensive guide see **[Cowork security best practices](https://trust.anthropic.com/resources?s=uukz8hyx7jmdmo80lys36s&name=claude-cowork-security-best-practices)**.

**Important:** On a HIPAA-ready Enterprise plan, after the Primary Owner applies the HIPAA configuration to Claude Code (local mode) and Cowork (local mode), your Business Associate Agreement (BAA) covers Cowork sessions in Claude Desktop. Without that configuration, Cowork is available but not covered under your BAA. With that configuration applied, Cowork in the cloud isn't available. See **[Use Claude Code (local mode) and Cowork (local mode) on a HIPAA-ready Enterprise plan](https://support.claude.com/en/articles/17318731)**.

### Monitoring

**Compliance API**

Cowork sessions via Claude, Claude Desktop, and Claude Mobile are captured in the Compliance API. Learn more about **[retrieving remote sessions in the Compliance API](https://platform.claude.com/docs/en/manage-claude/compliance-content-data)**.

**Local conversation storage**

For local sessions, Cowork stores conversation history on users' computers. This data is not subject to Anthropic's standard **[data retention policies](https://privacy.claude.com/en/articles/7996866-how-long-do-you-store-my-organization-s-data)**, and admins cannot centrally manage or delete it. Claude Enterprise admins can retrieve this content through the Compliance API. Deletion endpoints for local sessions aren't available yet. In organizations that have enabled HIPAA and turned on the Compliance API, Anthropic captures Cowork sessions that run on members' computers, so that your organization can retrieve them through the Compliance API. The Compliance API returns sessions from the most recent 30 days. If your organization's retention period is shorter than 30 days, the Compliance API returns sessions from that period.

For sessions in the cloud, sessions and files are saved to the member's Claude account.

**OpenTelemetry**

Team and Enterprise owners can stream Cowork events to your SIEM and observability tools through OpenTelemetry. This gives security teams visibility into tool calls, file access, human approval decisions, and more. It doesn't replace audit logging for compliance purposes.

For setup, supported events, and security considerations, see **[Monitor Cowork activity with OpenTelemetry](https://support.claude.com/en/articles/14477985-monitor-cowork-activity-with-opentelemetry)**. You can also refer to **[Monitoring](https://claude.com/docs/cowork/monitoring)** in our Claude Docs.

**Endpoint detection and response (EDR)**

For local sessions, admins can run their organization's EDR sensor inside the VM on the user's computer, so activity in the VM reports to the console your security team already uses. This is in beta on macOS and Windows, and it doesn't cover sessions in the cloud. Learn more about **[running your EDR sensor in Claude Cowork](https://support.claude.com/en/articles/17828685-run-your-endpoint-detection-and-response-edr-sensor-in-claude-cowork)**.

### Prompt injection risks

Cowork has unique risks due to its agentic nature and internet access. We've implemented safety measures including model training and content classifiers, but the risk of prompt injection attacks is non-zero.

Users should:

- Avoid granting access to files with sensitive information

- Monitor Claude for suspicious actions

- Limit browser and web access to trusted sources

- Report suspicious behavior immediately

### Network access

Cowork respects your organization's current network egress permissions. Before enabling Cowork, review your network access settings in **[Organization settings > Capabilities](https://claude.ai/admin-settings/capabilities)** under **Code execution**.

Network settings are applied when a new Cowork session is created. If you change the network access mode or add domains to the allowlist during an active conversation, those changes won't take effect in that session. Start a new conversation for the updated settings to apply.

Network egress permissions don't apply to the web fetch or **[web search](https://support.claude.com/en/articles/10684626-enabling-and-using-web-search)** tools, or to MCPs, including Claude in Chrome. Web fetch runs server-side and is limited to search results and URLs you've shared. Team and Enterprise owners can turn off web search for Cowork and Chat in **[Organization settings > Capabilities](https://claude.ai/admin-settings/capabilities)**, and Claude in Chrome in **[Organization settings > Claude in Chrome](https://claude.ai/admin-settings/browser-extension)**.