Skip to main content

Find and join a Team or Enterprise organization

Organization discovery allows you to find and join your company's existing Team or Enterprise plan organization when you start the sign-up flow with a work email address. Instead of creating a separate personal account, you can request to join—or be added automatically—depending on your organization's configuration.

Organization discovery must be enabled by an admin before the capability is available. It’s unavailable for organizations that have single sign-on (SSO) enabled. If your organization uses SSO, your existing provisioning settings remain in effect.


Admin setup

Enable discoverability

Admins and above can manage organization discovery from Organization settings > Organization and access.

  • New organizations:

    • Team plans: Discoverability is on by default. Admins see the option during plan onboarding with it pre-selected.

    • Enterprise plans: Discoverability is off by default. Admins will see the option disabled on the Organization and access page.

  • Existing organizations: Discoverability is off by default. Admins can turn it on from settings at any time.

To enable discoverability:

  1. Log in as an Admin, Owner, Primary Owner.

  2. Your organization’s domains are listed at the top of the page.

  3. Find the domain you want users to search for and click the toggle under Discoverable.

  4. Find New member approval under User provisioning and choose either “Approve automatically” or “Require admin approval.”

Configure allowed domains

Admins can specify which email domains are allowed to discover and join the organization by clicking “+ Add domain” under Domains on the organization and access page. The organization owner’s domain will appear on the Domains list automatically, but admins can configure additional allowed domains by adding them here, verifying them, and toggling Discoverable on. Personal email domains (like Gmail) and .edu domains can't be added to the allowed list.

Choose an approval mode

Admins select how join requests are handled:

Approve automatically: Users are added to the organization’s lowest available seat tier automatically when they ask to join. Billing begins as soon as a user joins—if the organization has no available seats, billing auto-expands and a new seat is purchased immediately.

Require admin approval: The admin reviews and approves each join request individually. Users aren't added to the organization until the admin approves. Billing begins when the request is approved—if no seats are available at that point, a new seat is purchased.

This approval mode also applies to invitations sent by existing members of your organization. For additional details, see Manage members on Team and Enterprise plans.


How to find and join an organization

When someone signs up for Claude with a work email address that matches a discoverable organization, they'll see the option to join during the signup flow. They can choose to join or continue with a personal account.

  • If the organization uses instant approval, they're added right away.

  • If the organization uses request + approve, a request is sent to the admin. The requester can choose to continue with a personal account (as long as "Restrict organization creation" is disabled) until the request is approved or denied.

If multiple organizations share the same email domain and are all discoverable, users will see all of them and can choose which one to join. You can be a member of multiple Team or Enterprise organizations at the same time.


Join when you already have a personal Claude account

If you have a Free, Pro, Max, or Ultra account on the same email address as the organization you're joining, you can choose what to do with it:

  • Keep both accounts. Your personal account stays active, and you switch between it and your organization account from your account menu.

  • Use your organization only. You choose "Bring what you can" or "Start fresh" (nothing moves). Then your personal account closes and will be deleted, per our data retention practices.

Even with "Bring what you can," not everything moves. For example, custom skills, Claude Docs, and your connected apps don't. Before you choose, review Move your personal Claude account to a Team or Enterprise organization.

On Team plans, you're prompted when you accept the invite. On Team and Enterprise plans, you can start the migration from Settings > Account at any time after joining. Start from your organization account rather than your personal one—if you're signed in to the personal account, switch first by clicking your initials or name in the lower left corner.


Other ways to join an organization

In addition to organization discovery, there are a few other ways to join a Team or Enterprise organization:

  • Invite link: Your admin may share an invite link that lets you join directly. See Join an organization via invite link.

    • Note: If the invite link has been disabled or regenerated by your admin, it will no longer work. Ask your admin to share a new link.

  • Email invitation: An admin or existing member of the organization may send you an email invitation to join.

  • Admin invitation: An admin can add you directly from admin settings. See Manage members on Team and Enterprise plans.


SSO and organization discovery

Organization discovery is not available for organizations with single sign-on enabled. If your organization uses SSO, the feature doesn't apply—your existing provisioning settings (including any just-in-time provisioning) remain unchanged.

If you'd like to enable organization discovery, SSO must be turned off first.

Did this answer your question?