Skip to main content

Visual and interactive content

Claude can respond with visual content when it’s clearer than plain text. Some visuals display real-world data—like weather and recipes. Others are custom-built by Claude for your specific question, like a diagram or an interactive chart. Claude can also ask you structured questions using interactive inputs instead of asking you to type.

Visual responses and interactive content are available to all Claude users. Data display widgets (weather and recipes) require web search to be enabled. For setup instructions, see Enabling and using web search.


Visual content

When you ask Claude about certain topics, it may respond with visual content instead of (or alongside) a text response. This content is designed for information that's easier to understand at a glance.

Weather

Note: Visual weather content is available on web and desktop. On mobile (iOS and Android), Claude provides weather information as text in the conversation.

Claude can show current weather conditions and forecasts when you ask about the weather in a specific location. You can ask directly — "What's the weather in Tokyo?" — or more casually, like "Should I bring an umbrella today?" or "What's it like in Denver this weekend?"

Claude automatically displays temperatures in Fahrenheit for US locations and Celsius for everywhere else.

Weather is powered by Google Maps (https://policies.google.com/privacy).

Recipes

When you ask about recipes, Claude can display formatted recipe cards that are easier to follow than a block of text. Within the recipe cards, you’ll see several ways to interact: change the number of servings or the units of measurement, or click “Get cooking” to launch a step-by-step interface walking you through the recipe.

Note: Visual recipe cards are available on web and desktop only. On mobile, Claude provides recipe information as text in the conversation.

Custom visuals

Note: Custom visuals are in beta and available on web and desktop only.

When a diagram, chart, or interactive element would explain something better than text, Claude can build one from scratch—right in the conversation. Ask how something works and you might get a flowchart. Upload a CSV and Claude can render a chart you can explore.

Unlike weather and recipes, custom visuals don’t pull from a fixed data source. Claude generates the layout, logic, and interactivity specific to your question.

For details and tips, see Custom visuals in chat.


Sports scores

Claude can provide current scores, standings, and detailed game stats when you ask about sports.

Claude can look up data for the following leagues and sports:

  • US professional leagues: NFL, NBA, NHL, MLB, WNBA, MLS

  • US college sports: NCAA football, NCAA men's basketball, NCAA women's basketball

  • International soccer: English Premier League, La Liga, Serie A, Bundesliga, Ligue 1, Champions League

  • Individual sports: Tennis, golf, NASCAR, cricket, MMA

Depending on what you ask, Claude can provide recent results and live scores, upcoming games, league standings and rankings, and detailed game stats including box scores and player stats.

Note: Detailed game stats are not available for golf or NASCAR. Sports data is currently displayed as text on all platforms, not as a visual widget.


Interactive inputs

Claude will sometimes request more information from you before it responds. Instead of asking you to type out a response, Claude may present interactive options you can click or tap — like multiple choice questions, multi-select options, or a ranking interface.

For example, if you ask Claude to help you plan a trip, it might ask you to:

  • Select your budget range from a set of options

  • Choose which activities interest you from a list

  • Rank your priorities (like cost vs. comfort vs. location)

This content appears at the bottom of the chat. You can still type a response if you prefer.


Limitations

  • Visual weather and recipe content doesn’t render on mobile (Claude for iOS and Android). You'll still see the same information, but it will be text-only.

  • Sports data is available as text only, not as visual content.

  • Interactive content availability may vary based on the type of question and the information available.

  • Data display content requires an active internet connection and may be affected by connectivity issues.


Privacy


Tips

  • You don't need to do anything special for visual content to appear. Claude decides when a visual response is appropriate based on your question. Just ask naturally.

  • You can always type instead. If Claude presents you with interactive content, you're not required to use it. You can type your response in the chat as usual.

  • Ask for what you need. If Claude gives you a text response where you'd prefer a visual, try rephrasing — for example, "Show me a recipe for chocolate chip cookies" instead of "Do you know any chocolate chip cookie recipes?"

Did this answer your question?