Skip to main content

Use visual and interactive content on Team and Enterprise plans

Updated over a month ago

Maps and image search results are enabled by default on Team plans. On Enterprise plans, these features are off by default — an Owner or Primary Owner can enable them in Organization settings > Capabilities.

When these features are active, some data is shared with third-party services. For more information, see Visual and interactive content.

How is your information processed by Google?

Maps and weather content is powered by Google Maps. Users’ prompts aren't sent to Google — instead, Claude transforms queries into generic search requests. Google also receives users’ IP addresses and, if they’ve consented, their location data to return relevant results. Data sent to Google is subject to Google's privacy policy.

How is your information processed by Bing?

Image results are powered by Bing Image Search. Users’ prompts aren’t sent to Bing — instead, Claude transforms queries into generic search requests. If users click a URL associated with an image, anonymized click data is also sent to Bing. Data sent to Bing is subject to Microsoft's privacy policy.

Interactive inputs don't involve third-party services.

Did this answer your question?