Skip to main content

Unauthorized Anthropic stock sales and investment scams

Originally published: February 11, 2026

We are sharing important information about investments in Anthropic to help protect individuals from potentially invalid transfers or investment fraud.

INVALID TRANSFERS

Transfer restrictions

Both our preferred stock and common stock are subject to transfer restrictions contained in our bylaws. Any sale or transfer of Anthropic stock, or any interest in Anthropic stock, that has not been approved by our Board of Directors is void and will not be recognized on our books and records. This means that if someone purports to sell Anthropic shares without proper board approval, that transaction is invalid. The purported buyer would not be recognized as a stockholder of Anthropic and you would have no stockholder rights.

SPVs and retail investment funds

We do not permit special purpose vehicles (SPVs) to acquire Anthropic stock and any transfer of shares to an SPV are void under our transfer restrictions. Offers to invest in Anthropic’s past or future financing rounds through an SPV are prohibited.

We are also aware of investment funds that claim to offer indirect access to Anthropic stock. These funds often market themselves by saying something like: "You can't invest in Anthropic directly, but invest with us and we'll get access for you." These funds are most likely relying on mechanisms that attempt to circumvent our transfer restrictions. Any third party claiming to sell Anthropic shares to the general public—whether through direct sales, "forward contracts," tokenized securities, or other mechanisms—is likely offering an investment that may have no value due to our transfer restrictions.

Invest at your own risk: if someone offers you a way to participate, even on an indirect basis, in an investment in Anthropic, assume that it is invalid.

Unauthorized firms

We are aware of individuals or investment firms purportedly offering access to Anthropic financing rounds, or offering to purchase your Anthropic shares in violation of our transfer restrictions. To be clear, the following firms are not authorized to buy or sell Anthropic shares:

  • Unicorns Exchange

Any sale or transfer of Anthropic stock, or any interest in Anthropic stock, offered by these firms is void and will not be recognized on our books and records.

We periodically update the website based on current information. Removing a firm does not mean Anthropic recognizes or approves any related investment vehicles. Investors should continue to independently validate any purported Anthropic investment, as we do not recognize unapproved transfers or SPV-based interests.

POTENTIAL SCAMS

In general, be especially cautious if someone:

  • Contacts you unsolicited via email, social media, or messaging apps offering Anthropic shares.

  • Claims to have "exclusive" or "limited-time" access to Anthropic stock.

  • Requests payment via cryptocurrency, wire transfer, or other hard-to-trace methods.

  • Pressures you to invest quickly.

  • Claims to have structured a transaction to avoid company restrictions.

  • Cannot provide documentation of board approval for the transfer.

Beware of stock scams

Scammers regularly attempt to carry out fraudulent investment schemes falsely claiming to provide access to prominent private technology companies and in some cases may even issue fake stock certificates evidencing your purported investment. Anthropic does not issue stock certificates to the general public and anyone providing you with stock certificates is very likely engaged in fraud. We encourage anyone who receives this type of outreach to exercise extreme caution.

REPORT CONCERNS

Before investing in any opportunity claiming to offer Anthropic stock, we strongly encourage individuals to verify the legitimacy of the offering through official regulatory databases and to seek independent legal and financial advice.

If you have concerns about someone claiming to sell Anthropic stock or marketing access to Anthropic equity, please email [email protected]. This inbox is only monitored for emails related to stock inquiries.

If you believe you have been targeted by a stock scam:

  • Consider contacting your local law enforcement or securities regulator

  • In the United States, you can report suspected fraud to the Securities and Exchange Commission (SEC) or review investor alerts on Investor.gov.

  • Consult with a qualified financial advisor or attorney before making any investment decision.


This article is intended to provide general information about Anthropic's stock transfer restrictions and to warn about potential investment scams. It does not constitute legal or financial advice.

Did this answer your question?