Skip to main content

Join an organization via invite link

Admins on Team and Enterprise plans can share an invite link that lets teammates join the organization directly—without requiring individual email invitations.

For admins: Set up and share an invite link

Who can manage invite links

Admins and above can generate, copy, disable, and regenerate the invite link for their organization.

Availability

  • Team plans: Invite links are enabled by default for new organizations.

  • Enterprise plans (non-SSO): Invite links are disabled by default. To enable them, Admins can navigate to Organization settings > Members, click "Add member," and turn on Invite link in the "By invite link" tab. Owners and Primary Owners can also enable them in Organization settings > Organization and access.

  • SSO organizations: Invite links are not available.

Find and share your invite link

  1. Navigate to Organization settings > Members and click "Add member."

  2. Select the "By invite link" tab. If the Invite link toggle is off, turn it on.

  3. Click the button to the right of the link to copy it.

  4. Share the link with the teammates you'd like to add—for example, in a Slack channel, email thread, or team wiki.

Important: Invite links expire automatically 90 days after creation, so you’ll need to regenerate the link when this happens so prospective members can use it.

Manage your invite link

Action

What it does

Disable the link

Immediately invalidates all existing links. No one can join via link until it's re-enabled.

Regenerate the link

Creates a new link and immediately invalidates the previous one.

How seat assignment works

Members who join via link are assigned to the lowest available seat tier. If no seats are available on a self-serve Team or Enterprise plan, a seat is purchased automatically and charged to your organization. On sales-assisted plans and plans purchased through AWS Marketplace, no seat is purchased, and the person's request waits for an admin to review it.

Security

Invite link joins respect your organization's existing security controls:

  • Allowed domains: Only users with an email address on your organization's allowed domains list can join. Anyone else will see an error.

  • Seat limits: If your organization has reached its seat limit, link joiners aren't added. They see a message that their request was sent to their admin, and an admin can approve it once a seat is free. On self-serve Team plans, the seat limit is the maximum number of seats the plan allows, not the number of seats you've purchased. On sales-assisted plans and plans purchased through AWS Marketplace, it's the number of seats you've purchased. Self-serve Enterprise plans have no seat limit once the plan is purchased.

Note: Members who join via invite link are added automatically, regardless of your organization's new member approval setting. Two exceptions: On some plans, people with a university email address (such as .edu or .ac.uk) follow that setting, so they may need admin approval first. And if your organization has reached its seat limit, requests from anyone who uses the link wait for an admin (see "Seat limits"). If you need to review members before they join, share individual email invitations instead of the invite link.


For members: Join via an invite link

  1. Click the invite link your admin shared.

  2. If you're not already logged in, you'll be prompted to sign up or log in.

  3. After authenticating, your email domain will be checked against your organization's allowed domains.

    • If your domain matches, you can proceed to join.

    • If your domain doesn't match, you'll see an error. Contact your admin if you believe this is incorrect.

  4. After your domain is verified, you'll be added to the organization automatically and assigned to the lowest available seat tier.

If you're already a member of the organization, you'll be redirected to the chat interface automatically.

If you already have a personal account on the same email address, you can keep both accounts (unless your organization has claimed your account) or close the personal one. See Move your personal Claude account to a Team or Enterprise organization.

Note: If the link has been disabled or regenerated by your admin, it will no longer work. Ask your admin to share a new link.

Did this answer your question?