Skip to main content

Migrate your organization from Team to Enterprise

When upgrading from a Team plan to an Enterprise plan, we recommend you keep the same Team organization and follow the upgrade path to change it to Enterprise. This will allow you to preserve your data (memberships/roles, conversations, and projects) and some of the settings from your Team plan organization. If you create a brand new Enterprise organization, then you'll need to set up everything from scratch.

There are two ways to upgrade: upgrade using the self-serve flow, or follow the sales-assisted flow if you’re working with an Anthropic account executive on an invoiced or contracted agreement. The steps and timing differ, so use the section that matches your situation.

What's retained (same organization upgrade)

  • All chat history and conversations

  • Projects and shared content

  • User memberships and roles

Before you migrate

If you previously set a spend limit on your Team plan, consider increasing it before your go-live date so users aren’t locked out. Once the org-level spend limit is reached, all users lose access immediately until the spend limit is raised or the new month begins.

Migrate from Team to self-serve Enterprise

You can migrate from a Team plan to a self-serve Enterprise plan by following these steps:

  1. Navigate to claude.ai/upgrade and click "Get Enterprise plan."

  2. When prompted, choose "Upgrade an existing organization" and select your Team plan organization.

  3. Add the number of seats needed for all your team members (Enterprise organizations have a 20 seat minimum).

  4. Set a per-user spend limit and a starting usage balance for the whole team.

  5. Your payment information will be saved from previous Team plan payments, but you can click the pencil icon to change it if needed.

    1. When you migrate from a Team to a self-serve Enterprise plan, we only support credit card payments. After you migrate to a self-serve Enterprise plan, you can choose to use a credit card, debit card, or bank transfer. For more information, see Self-serve vs. sales-assisted Enterprise.

  6. Review your order summary and click "Confirm upgrade."

Important: Migrating an organization from Team to Enterprise via this pathway is not reversible. Please ensure that an Enterprise plan is the right fit for your organization before initiating this change.

Migrate from Team to sales-assisted Enterprise

You can migrate from a Team plan to a sales-assisted Enterprise plan through the Anthropic sales team. If your organization is migrating to a sales-assisted Enterprise plan, review the following before your go-live date:

  • Plan your activation timing: Work with your account executive to agree on a go-live time before your contract is countersigned. Once your agreement is countersigned, your organization is provisioned on your contracted start date. Activation may not complete until later that day, so plan your internal rollout for the next business morning to avoid disruption mid-workday.

  • Expect a brief disruption at cutover: Your users won’t be able to access Claude while provisioning is in progress. After the migration is complete, all users, including admins and standard users, should log out and log back in to refresh their session and clear any cached legacy settings.

After you migrate

After your self-serve or sales-assisted migration is complete, we recommend reviewing the following settings.

Capabilities

Some features that are turned on by default on Team plans may be turned off by default on Enterprise plans, so it's worth checking that your configuration matches your preferences.

Your underlying data is preserved even when a capability is turned off. For example, if your Team plan had skills enabled and members had created custom skills, those skills are not deleted during the migration—they're retained in your organization. When an admin re-enables skills on the Enterprise plan, any previously created custom skills will be available again. The same applies to other default-off capabilities: turning the setting back on restores access to existing content rather than starting from scratch.

The following capabilities are default-off for Enterprise plans:

  • Skills and by dependency, Skill creation and Skill sharing (both public and within the organization)

  • Code execution and file creation

  • Claude Design, Claude Slides, and Claude Docs (in Organization settings > Artifacts)

  • Standalone Claude Design at claude.ai/design

  • Claude in Chrome

Per-user spend limits

Go to Organization settings > Usage and review per-user spend limits for all members. Clear or adjust any that are no longer appropriate for your Enterprise plan configuration.

Seat assignments

During migration, some users may appear as No seat assigned rather than being automatically mapped to seat tiers. Admins should verify all users have correct seat assignments after the cutover. Pay attention to your highest-usage members, and note that users without a seat won't have access until an admin corrects their seat assignment.

For detailed guidance, refer to Purchase and manage seats on Enterprise plans.

Role-based access controls

After migrating your organization from a Team plan to an Enterprise plan, an Owner or Primary Owner can follow the instructions to configure custom roles, groups, and group spend limits: Set up role-based permissions on Enterprise plans.

Read more about groups, group spend limits, and custom roles:


Additional information

SSO and identity setup timeline

  • Domain verification (DNS): Allow 24–48 hours for DNS changes to propagate globally, though many changes take effect within 10 minutes.

  • SCIM provisioning sync: Microsoft Entra ID pushes changes approximately every 40 minutes. Okta syncs more frequently.

For detailed setup instructions, refer to Set up single sign-on (SSO) and Set up JIT or SCIM provisioning.

Note: Once you turn on SSO, existing users will be forced to log out and log back in.

Billing and usage configuration

For usage-based Enterprise plans, usage is billed based on actual consumption. For more detailed information, refer to How am I billed for my Enterprise plan?

If you had purchased usage credits for your Team plan, any unused balance will roll over and become available on your new usage-based Enterprise plan.

Provisioning process

On the start date, you'll be provisioned and able to use the new features by the end of the day. After initial setup, Owners and Primary Owners can self-serve additional seats by navigating to Organization settings > Organization and access and clicking "Manage" under Total seats.


Helpful resources

Did this answer your question?