Skip to main content

Manage groups and group spend limits on Enterprise plans

Groups and group spend limits are available for Enterprise plan organizations. Owners, Primary Owners, and custom roles with the Identity & Access permission set to "Can manage" can go to Organization settings > Groups to manage groups. Owners, Primary Owners, and custom roles with the Billing permission set to "Can manage" can go to Organization settings > Usage to manage group spend limits.

What are groups?

Groups let you organize members into logical collections—by team, department, or any other grouping that fits your organization. Once groups are set up, you can:

  • Set spend limits for groups, so all members of a group share a per-user spend limit, and optionally give the group one shared monthly budget.

  • Control member access through group memberships and custom roles, so their capabilities and permissions are determined entirely by the groups they belong to. For additional details, see Manage custom roles on Enterprise plans.

  • Let members share resources with a group, so a project, skill, or plugin shared with the group is available to everyone in it, and access follows membership as it changes. For details, see Manage project visibility and sharing and Provision and manage skills for your organization.

Groups can be created manually or synced automatically from your identity provider via SCIM. Each organization can have up to 1000 groups. There's no limit on how many groups a member can belong to, though belonging to more than 250 can slow performance.

In addition to spend limits, Enterprise admins can use groups to control plugin access in chat, Cowork, and Claude Code. Each plugin in your organization's marketplace can have group-level overrides that set it to "Available to install," "Installed by default," "Required," or "Not available" for members of a specific group. For details, see Manage plugins for your organization.


Create a group

  1. Click "Add group."

  2. Enter a Group name.

  3. Optionally enter a Display name. The display name replaces the group name on in-product surfaces, like the project sharing picker. Leave it blank to use the group name.

  4. Select which custom roles to assign to this group (optional).

  5. Under Visibility settings, choose who can discover the group, share resources like projects with it, and see its members (optional).

  6. Search for and add members, or click "Add all members" to add everyone in your organization.

  7. Click "Add group."

Note: If SCIM directory sync is enabled, you’ll see a “SCIM Sync” button next to "Add group." Clicking this will manually refresh groups from your identity provider.

Edit a group

Click any group in the list to open its edit form. You can change the group name and display name, update custom role assignments, change visibility settings, and add or remove members.

To change settings for several groups at once, select them with the checkboxes in the groups list, then click the "Edit settings" button that appears.

Note: Groups synced from your identity provider via SCIM can't be renamed or deleted in Claude, and their members are managed in your identity provider.

Delete a group

Click the menu button to the right of any group and select "Delete." Deleting a group doesn't affect the custom roles that were assigned to it and doesn't remove any members from your organization. Deleting a group also removes its access to any projects shared with it. Members lose access to those projects unless they have access another way.


SCIM group sync

If your organization uses SCIM directory sync, groups from your identity provider are automatically synced to Claude. SCIM groups appear with a sync indicator in the groups list.

SCIM groups support custom role assignments and spend limits the same way as manually created groups.

To manually trigger a sync, click “SCIM Sync."

Note: Claude supports direct group memberships only. If your identity provider nests groups inside other groups, those relationships are ignored when memberships are pushed via SCIM, and only direct members appear in Claude. Some providers flatten nested memberships before pushing them, which makes members of child groups appear as direct members. Check your provider's SCIM behavior to confirm.


Group visibility

By default, groups appear only on admin surfaces. Visibility settings let you make a group discoverable to members so they can share resources (like projects, skills, or plugins) with it. You set them in the Visibility settings section when creating or editing a group.

There are three settings:

  • Discover this group: Members can find the group by name. This doesn't expose group members, spend limits, or role assignments.

  • Share resources with this group: Members can share resources, such as projects, skills, and plugins, with the group.

  • See group members: Members can see who belongs to the group, by name and email address.

For each setting, select Group members to grant it to members of that group, or Everyone to grant it to everyone in your organization. Leave both unchecked to keep the setting off.

Visibility settings don't affect admin access. Owners, Primary Owners, and custom roles with Identity & Access access always see every group.

The Visibility column in the groups list shows each group's current state. New visibility settings can take a few minutes to appear in-app.

Important: Visibility settings are configured per organization. Groups, group membership, and SCIM sync are managed at the parent organization level and shared across child organizations, but visibility settings aren't. An admin changing visibility settings in one organization doesn't affect any other organization.

Remove a group's access to shared projects, skills, and plugins

Turning off Share resources with this group blocks new shares. It doesn't revoke projects already shared with the group. To revoke those:

  1. Open the group's edit form.

  2. Under Visibility settings, select "Remove this group's access to all [number] projects."

  3. Save the group.

This revokes existing shares only. It doesn't block future sharing, so turn off Share resources with this group as well if you want both.

Note: Removing a group's access runs in the background. For groups with more than 1000 shared projects, it can take several minutes or longer.


Control member access with custom roles

You can control individual members' feature access entirely through groups and custom roles. When a member's role is set to Custom, they have no default capabilities or permissions—their access is determined entirely by the custom roles assigned to their groups. This is different from the User, Admin, or Owner roles, which include built-in permissions.

Set a member's role to Custom

  1. Find the member and click their role dropdown.

  2. Select "Custom."

Owners, Primary Owners, and custom roles with the User Management permission set to "Can manage" can change member roles. You can also assign “Custom” at scale by mapping an IdP group using group mappings.

Important: If your provisioning mode is SCIM directory sync and group mappings are enabled, each member’s role is set by your IdP group-to-role mapping and managed by the sync, not by the Members page. A role that was set to “Custom” before you enabled group mappings (or set another way) is recalculated on the next full sync and reverts to the mapped role. It works until that sync runs, and the reversion isn’t recorded in the audit log, so it can look like custom role permissions stopped applying for no reason.

To keep a member on “Custom,” add them to an IdP group that’s mapped to the “Custom” role in Organization settings > Organization and access, then run a sync. See Set up JIT or SCIM provisioning and How SCIM sync works for Enterprise organizations.

Recommended setup

  1. Create custom roles with the desired permissions in Organization settings > Roles. For details, see Manage custom roles on Enterprise plans.

  2. Create groups in Organization settings > Groups (or sync them from your identity provider).

  3. Assign custom roles to groups.

  4. Add members to the appropriate groups.

    1. Note: If a member set to a Custom role isn't in any groups, or their groups have no custom roles assigned, they have no permissions and can't access any products. They'll land on their settings page when they sign in.

  5. Set each member's organization role to Custom.

  6. Enable any features at the organization level that you want to control per-group.

The member's effective permissions are now determined by their group memberships and the custom roles assigned to those groups.

Important: Always complete steps 1–5 before enabling features at the organization level (step 6). If you enable a feature before changing members' roles to Custom and assigning appropriate custom roles, there's a brief window where some members could access the feature through their previous role. For a detailed walkthrough, see Set up role-based permissions on Enterprise plans.

Invite new members

When inviting a new member, Owners, Primary Owners, and custom roles with the User Management permission set to "Can manage" can select "Custom” as the role.The new member's access is determined by their group memberships after they join.


Group spend limits

Group spend limits let you control spending across your organization by assigning per-user monthly spend limits to groups. Instead of setting spend limits for each member individually, you can set a limit on a group and have it apply to every member of that group.

Group spend limits work alongside individual spend limits. If a member has an individual spend limit set, their individual limit takes precedence over any group limit.

A pooled budget only starts counting spend after it is created and resets each month.

Set a group spend limit

  1. Select the "By group/tier" tab.

  2. Find the group and click the menu button to the right, then "Edit limit."

  3. Select "No member limit" or "Member limit" and enter an amount.

  4. Click "Save."

The spend limit applies to all members of the group. Members who also have an individual spend limit set are governed by their individual limit instead.

Choose how multi-group spend limits resolve

If a member belongs to more than one group with a spend limit, the Multi-group spend limit setting controls which limit applies.

  1. Find Member limit from groups in the Spending defaults section.

  2. Select "Higher group limit" or "Lower group limit" from the dropdown.

Select "Lower group limit" to set a broad limit on a large group and create subgroups with tighter budgets. Select "Higher group limit" to set a conservative baseline on a large group and grant more headroom to specific teams.

How spend limits are resolved

When determining a member's effective spend limit, the system evaluates in this order:

  1. Individual limit—if the member has an individual spend limit set, that limit applies regardless of group membership.

  2. Group limit—if the member has no individual limit, the system checks their group memberships. If the member belongs to multiple groups with spend limits, your Multi-group spend limit setting determines whether the higher or lower limit applies.

  3. No limit—if the member has no individual limit and belongs to no groups with spend limits, no spend limit is applied.

For a view of how spend limits are affecting your organization, see the Blocked by a spend limit section at the top of Organization settings > Usage. Blocked by a spend limit is built for usage-based Enterprise plans. Orgs without usage-based seats only see how many members are blocked or near their limit right now. Learn more about monitoring usage and spend on Enterprise plans.

Did this answer your question?