Skip to main content

Manage plugins for your organization

Plugin marketplaces let Team and Enterprise plan owners distribute curated plugins to everyone in their organization. You create a marketplace, add plugins to it, and control exactly which plugins your team members can see and use. Plugins you distribute appear in chat (on the web and the Chat tab in Claude Desktop), in Claude Cowork, and in Claude Code sessions where members sign in with the same Claude account.

Owners and Primary Owners of Team and Enterprise plans can manage organization plugins in Organization settings > Plugins & skills. On Enterprise plans, members with a custom role that includes managing the organization's libraries can too.

Requirements: Cowork and Skills must both be enabled for your organization before you can use plugin marketplaces.

For a reference version of these controls, see Manage plugins for your organization in the Claude Code docs.

Note: Turning off Skills for your organization also stops skills and plugins from syncing to Claude Code, and removes the ones that already synced there. Turning off Cowork doesn't affect the sync to Claude Code. To keep skills and plugins in Claude but stop only the sync, set syncClaudeAiSkills and syncClaudeAiPlugins to false in Claude Code managed settings. Learn more about Claude Code admin setup.

Note: Marketplaces are how owners distribute plugins to their organization. Users can also share a plugin they built with specific colleagues or groups, or submit it to be published to your organization's library. Sharing and publishing are controlled by the settings in Organization settings > Plugins & skills in the “Policy” tab, and plugin submissions are reviewed there on the "Requests" tab. Learn more about using plugins in Claude and letting users publish skills and plugins to your organization.


See what's in your organization

The “Inventory” tab lists every skill and plugin your organization governs, including the ones users created for themselves. Skills and plugins now live on the same page, so you don't need to switch between settings.

For each item, the table shows its source, version, capabilities, audience, and how many people used it in the last 30 days.

To find an item, search by name or use the filters:

  • Source: Your organization, Organization library, or a specific marketplace

  • Audience: Who can use the item

  • Type: Skills or plugins

Skills your organization manages appear under Organization library. You manage plugin marketplaces in the Marketplaces tab.

To act on an item, click the menu button at the end of its row. You can view details and files, see version history, and change default and group access.

For skills and plugins that users created, the Inventory tab shows metadata and sharing status. It doesn't show the files themselves.


Use Anthropic-built marketplaces

Anthropic provides built-in marketplaces of plugins for different functions, such as legal and finance. A Knowledge Work marketplace is added to your organization by default.

To add an Anthropic-built marketplace:

  1. Go to Organization settings > Plugins & skills and click the “Marketplaces” tab.

  2. Click “Add,” then select “Add marketplace.”

  3. Select "Browse Anthropic sources."

  4. Click "Add" on each one you want to appear for everyone in your organization.

To remove the Knowledge Work marketplace if it isn't relevant to your teams:

  1. Go to Organization settings > Plugins & skills and click the “Marketplaces” tab.

  2. Find Knowledge Work.

  3. Click the menu button in the upper right corner.

  4. Select "Remove."

Anthropic-built marketplaces show readable names, like "Knowledge Work," instead of the underlying repository slug.


Create your own marketplace

Beyond the Anthropic-built marketplaces, you can create your own. There are two ways to add plugins to a marketplace you create:

  • Manual upload: Upload individual plugin ZIP files through the admin UI. Best for quick iteration, one-off tools, or teams that don't keep plugins in a Git repository.

  • Repository syncing: Connect a private GitHub or GitLab repository and Claude syncs plugins from it. Best when multiple developers collaborate on plugins or you want version-controlled updates.

You can use both approaches in parallel. For example, run a GitHub-synced marketplace for your core plugins and a separate manual marketplace for ad-hoc tools.

Set up a manual marketplace

  1. Click “Add,” then select “Upload a plugin.”

  2. If this is your first time setting up a marketplace, "Upload to a new marketplace" is auto-selected. You'll be able to choose "Add to an existing marketplace" when uploading plugins later.

  3. Enter a name for your marketplace.

  4. Either drag your files in, or click the upload prompt and select your file. The file must be a valid .zip under 200 MB.

  5. Repeat for each plugin you want to add.

  6. Click "Upload" to add your plugins to a new marketplace.

If you upload a plugin with the same name as an existing one, it's saved as a new version. You don't need to delete the old one first, and earlier versions aren't deleted. See Update and remove plugins.

Set up a GitHub-synced marketplace

GitHub syncing lets you manage plugins as code in a repository. When you push changes, you can trigger a sync to update your marketplace, either manually or automatically.

Prepare your repository

You can connect a repo hosted on github.com or on your organization's GitHub Enterprise host. On github.com, your repository must be private or internal—public repos aren't allowed for organization marketplaces. To sync from GitLab, see Set up a GitLab-synced marketplace.

GitHub-synced marketplaces support a narrower set of source types in marketplace.json than Claude Code does. Relative paths to plugin folders inside the marketplace repository (for example, "source": "./plugins/my-plugin") are fully supported, and are the simplest option. The github, url, and git-subdir source types are also supported. The npm, archive, and command source types are not supported.

A plugin source can be private in three cases:

  • A github.com source that shares your marketplace repository's owner, which organization sync fetches through the Claude GitHub App. If that owner is a personal GitHub account and the marketplace was added on or after December 10, 2026, the source must also be in the marketplace repository itself.

  • A source on your organization's GitHub Enterprise host with your organization's GitHub Enterprise App installed on that repository.

  • A url or git-subdir source on the same GitLab host as your marketplace repository. On gitlab.com, the source must also be under the same top-level group or user namespace as the marketplace repository.

Every other source is fetched without credentials, so it must be a public repository on github.com, gitlab.com, or bitbucket.org. Sources on any other host are rejected.

If your plugin code lives in a private repository that doesn't meet the criteria above, copy those plugin folders into the marketplace repository and change each plugin's source to a relative path (a git subtree or a CI step that vendors the files works well).

For details on plugin structure and formatting, see the plugin manifest reference.

Additional resources:

Connect the repository

  1. Make sure both Cowork and Skills are enabled for your organization.

  2. Go to Organization settings > Plugins & skills and click the “Marketplaces” tab.

  3. Click “Add plugins,” then select “Sync from GitHub.”

  4. Enter the repository in owner/repo format (for example, acme-corp/claude-plugins).

Your personal GitHub token is verified to confirm you have access, then Cowork uses its GitHub App installation token for sync operations.

Can't see your repo? Make sure the Claude GitHub App is installed in that repository.

How syncing works

An initial sync runs automatically when you connect a repository. In the GitHub creation flow, you can also turn off "Sync automatically," which is on by default. With it on, a sync runs when a pull request is merged into the branch the marketplace follows, or when someone pushes to that branch directly.

The person turning automatic sync on or off must have admin-level access to that repository on GitHub. This is checked through their personal GitHub connection, which is separate from the Claude GitHub App installation. Without admin access, the page shows "Cannot access repository. Ensure the repository exists and the Claude GitHub App is installed," even when the App is installed correctly and manual updates work.

The Claude GitHub App's Webhooks (Read & Write) permission must also be approved on the installation. On installations created before this permission was introduced, GitHub shows a "Claude is requesting updated permissions" prompt that a repository or organization admin needs to approve.

Once enabled, automatic sync for a GitHub repository runs whenever a pull request is merged into the repository's default branch, with or without a plugin version bump. A direct push to the default branch also triggers a sync once the repository's webhook is set up. If the marketplace still offers "Configure webhook," the webhook isn't set up yet. Changes pushed to other branches don't trigger a sync. You can always trigger a sync manually by clicking "Re-sync" on the marketplace.

During a sync, Cowork compares the latest commit in your repo against the last-synced commit. If nothing has changed, the sync is skipped. If there are changes, Cowork reads the manifest, validates each plugin, and updates the plugins in the marketplace to match the current state of the repo. Syncs can take up to 30 minutes depending on the number of plugins.

Important: If a sync fails, members keep the last synced version of each plugin. Check the failure message, fix the repo, and re-sync.

Set up a GitLab-synced marketplace

You can sync an organization marketplace from a repository on gitlab.com or on a self-managed GitLab instance. For supported plugin source types and which sources can be private, see Prepare your repository above.

GitLab support is in beta and applies to plugin marketplace sync only. Claude Code cloud sessions don't support GitLab repositories yet.

Before you start

  • Role. You need the Owner or Primary Owner role to add a GitLab configuration.

  • Project visibility. On gitlab.com, the marketplace project must be private or internal. On a self-managed instance, any visibility works.

  • Access token. Create a GitLab access token for Claude to read the marketplace project and any plugin source projects on the same host. Personal, group, and project access tokens all work. The token's user needs at least the Reporter role on those projects.

    • Legacy (scoped) token: at least the read_api scope.

    • Fine-grained personal access token: the Project: Read, Branch: Read, and Repository: Read permissions.

    • Optional, for automatic webhook setup (step 3): the Maintainer role on the marketplace project plus the api scope (legacy) or the Webhook: Create and Delete permission (fine-grained). Without these, you add the webhook by hand once (step 4).

  • Self-managed instances only.

    • The instance's hostname must resolve to a public IP address, and the instance must accept HTTPS connections from Anthropic's outbound IP addresses.

    • If a private certificate authority issued its TLS certificate, have the CA certificate (PEM) ready.

    • Webhook deliveries for automatic sync come from your instance to api.anthropic.com, so the instance must be able to make outbound HTTPS requests to that host.

Step 1: Add a GitLab configuration

To add a GitLab configuration:

  1. Find GitLab and click "Connect." If your organization already has a GitLab instance, click "Add instance."

  2. Enter a display name, the hostname (gitlab.com, or your instance's hostname such as gitlab.example.com), the access token, and, for a self-managed instance with a private CA, the CA certificate.

  3. Click "Add configuration." Claude runs a connection test right away and shows the results in a GitLab connection test dialog.

  4. (Optional) To check that the token can read your marketplace project, enter its path (for example, platform/claude-plugins) under Project path and click "Test sync access."

You can re-run the test at any time from the configuration's menu with Test connection. The hostname can't be changed later. If it changes, delete the configuration and add a new one.

Step 2: Add the marketplace

To add the marketplace:

  1. Go to Organization settings > Plugins & skills and click the "Marketplaces" tab.

  2. Click "Add," then select "Sync from GitLab."

  3. In GitLab repository URL, enter the project's HTTPS URL, for example https://gitlab.example.com/platform/claude-plugins. Projects in nested subgroups work.

  4. Leave Sync automatically on if you want pushes to trigger a sync (see Step 3).

  5. Choose the Default access for the plugins the marketplace contains.

  6. Click "Create."

Claude reads the project's default branch and validates the marketplace file before creating the marketplace, which is named after the project path.

Step 3: Automatic sync

With Sync automatically on, every push to the project's default branch triggers a sync through a webhook on the GitLab project. If your token can manage webhooks (see Before you start), Claude creates the webhook for you and there's nothing else to do.

You can turn Sync automatically on or off later from the marketplace's menu. Turning it on sets up the webhook the same way.

Step 4: If Claude can't create the webhook

If the token can't manage webhooks, Claude shows a Finish webhook setup in GitLab message on screen with a Webhook URL and a token. The token is shown only once, so finish this step before closing the message.

  1. In your GitLab project, open Settings > Webhooks and add a new webhook with the URL from the message.

  2. Paste the token into the field.

    1. If the message shows a Secret token, paste it into GitLab's Secret token field.

    2. If the message shows a Signing token (gitlab.com and self-managed versions 19.1 or later), select "Generate signing token" in GitLab and replace the generated value with the one from Claude.

  3. Enable Push events and save.

  4. (Optional) Use Test > Push events on the new webhook in GitLab and confirm it reports HTTP 200.

If you lose the token, open Configure webhook from the marketplace's menu, click "Remove webhook," then "Enable webhook" to get a new one. The old token will stop working.

Choose between manual upload and repository sync

Scenario

Recommended approach

Plugins are maintained in version control with CI/CD

GitHub or GitLab sync

Multiple developers collaborate on plugins

GitHub or GitLab sync

You want automatic update propagation

GitHub or GitLab sync

Quick prototyping or one-off tools

Manual upload

Plugins built by non-engineering teams

Manual upload

Environments without GitHub or GitLab access

Manual upload

Testing a plugin before adding it to a synced repo

Manual upload


Control plugin distribution

Once your marketplace has plugins, you control how they're distributed using installation preferences. For each plugin, you can set one of four options:

Preference

What it does

What members see

Installed by default

Pre-installs the plugin for all org members

The plugin appears in their list without any action. Members can turn it off if they choose.

Available to install

Listed on the Discover tab

Users see it on the Discover tab and can add it themselves.

Not available

Hidden entirely

Users can't see or add the plugin. Useful for staging or deprecating plugins.

Required

Pre-installs the plugin for all org members without the option to remove it

The plugin appears in their list without any action, marked "This plugin is required by your organization." Users can't turn it off or remove it. It also stays on in Claude Code sessions that sync the member's account plugins.

These settings apply to the whole plugin, not to one version. When you change a plugin from "Not available" to another setting, or give more groups access, the members who gain access can also open its earlier versions, including versions added while it was hidden.

Important: Plugins set to "Installed by default" or "Required" also install in Claude Code for users who sign in with their Claude account. In Claude Code, the plugin's hooks, sub-agents, and MCP servers run on the user's computer, and a "Required" plugin can't be disabled there. Review a plugin's hooks before you set it to "Required." Learn more about synced plugins in the Claude Code docs.

Set preferences

  1. In Organization settings > Plugins & skills, click the “Inventory” tab.

  2. Find the plugin and click the menu button at the end of its row.

  3. Click “Default access,” then select an option under Install.

  4. Changes take effect on each member's next session or plugin refresh.

What members experience

Members browse available plugins on the Discover tab in Customize > Plugins. Plugins you set to "Installed by default" or "Required" appear in their list automatically. Plugins you set to "Available to install" show up on Discover for members to add themselves.

Members can't edit organization-managed plugins, which prevents conflicting changes to shared tooling.


Customize plugin access by group

Enterprise admins can override a plugin's organization-wide installation preference for specific groups. For example, you can auto-install a plugin for the Engineering group, make it available for Legal to install on their own, and hide it from everyone else.

Group-level plugin access is available on Enterprise plans. You set it on the same Organization settings > Plugins & skills page, which requires an Owner or a custom role that includes managing the organization's libraries.

How group overrides work

Each plugin in your marketplace has an organization-wide installation preference (Installed by default, Available to install, Required, or Not available). By default, every group inherits that organization-wide setting.

When you set a group-level override for a plugin, it replaces the org-wide setting for members of that group. The resolution order is: group setting, then org-wide setting, then marketplace default.

Set plugin access for a group

  1. In Organization settings > Plugins & skills, click the “Inventory” tab.

  2. Find the plugin you want to customize and click the menu button at the end of its row.

  3. Click “Group access…”.

  4. Click “Add groups” next to Install targeting.

  5. Select the group and choose one of the installation preferences listed above.

Both manually created groups and SCIM-provisioned groups from your identity provider appear in the group picker and work the same way.

What happens when a member is in multiple groups

If a member belongs to two or more groups with different settings for the same plugin, the most permissive setting applies. The order from most to least permissive is: Required > Installed by default > Available to install > Not available.

For example, if Group A sets a plugin to "Not available" and Group B sets it to "Installed by default," a member in both groups gets the plugin installed by default.

Note: This differs from how group spend limits resolve. Spend limits apply either the highest or lowest group value depending on your When members have more than one limit setting (previously Member limit from groups). Plugin access applies the most permissive value, because groups here are meant to enable access for teams that need a tool, not to act as a security boundary. If you need to hard-block a plugin, set its org-wide preference to "Not available" and only grant access to the groups that should have it.

What happens when a group is deleted

If a group is removed (for example, deleted from your identity provider), its overrides are removed from every plugin. People who were in the group go back to the org-wide setting, unless another of their groups has its own.

Do group settings persist across marketplace re-syncs?

Yes. Group-level overrides persist when you re-sync a GitHub- or GitLab-connected marketplace. They're kept even when a sync removes the plugin, and they apply again if a plugin with the same name is later added to that marketplace.


Restrict which marketplaces users can add

An Owner or Primary Owner can limit which plugin marketplaces people in your organization can add, using an allow list, a block list, or both. You set these lists in Claude Code managed settings, but they also apply in Claude and Claude Cowork.

To set an allow list or block list:

  1. Find Managed settings.

  2. Click “Manage.”

  3. Add strictKnownMarketplaces (an allow list), blockedMarketplaces (a block list), or both to the JSON.

  4. Click “Add settings” or “Update settings.”

Enter your GitHub organization name exactly as GitHub shows it, because allow list matching is case-sensitive. If a source is on both lists, it’s blocked.

Once the lists are set, Claude checks them whenever someone in your organization adds a marketplace from a Git repository in Claude, Claude Desktop, or Cowork. This covers marketplaces users add for themselves in Customize and marketplaces added for the whole organization in Organization settings > Plugins & skills. Claude refuses any repository the lists don’t permit, except Anthropic-built marketplaces.

Keep in mind:

  • Set the lists in Organization settings. A managed-settings.json file or MDM policy deployed to computers applies only to Claude Code on those computers.

  • Existing marketplaces aren’t re-checked. Marketplaces added before you set the lists stay until someone removes them.

  • Uploaded plugins aren’t checked. To stop users from uploading plugin files, turn off User-created skills in Organization settings > Plugins & skills on the “Policy” tab.

For every source type the lists accept, see Restrict what users can install in the Claude Code docs.


Update and remove plugins

Manual marketplaces

To update a plugin, upload a new ZIP file with the same plugin name. It's saved as a new version. Members get it automatically, unless it hasn't passed your organization's security scan or someone already chose a specific version. Plugin names are the unique identifier, so uploading legal always updates legal.

Important: Uploading a new version doesn't delete the earlier ones. Members who can see the plugin can still open them and read their files. To take something out of every version, see Remove a file or sensitive information from all versions.

To change which version members get, open the plugin's version history and select "Revert to this version" or "Make this the current version." Neither one deletes anything, and you can't delete a single version. After you revert, members stay on the earlier version until you make another one current, even if you upload a new version.

To remove a plugin, delete it from your marketplace in Organization settings > Plugins & skills under the “Inventory” tab.

GitHub-synced marketplaces

Push your changes to the connected repository, then go to Organization settings > Plugins & skills and click the “Marketplaces” tab, find your marketplace, and click "Update" to trigger a sync. Each sync updates the plugins to match the current state of the repo. A changed plugin is saved as a new version, and earlier versions stay in its version history. If an owner has enabled "Sync automatically" for the marketplace, a sync also runs whenever a pull request is merged into the repository's default branch. With "Sync automatically" on, a direct push to that branch also triggers a sync once the repository's webhook is set up.

For GitLab-synced marketplaces, see Set up a GitLab-synced marketplace.

To remove a plugin, remove its entry from marketplace.json and trigger a sync. If it's the only plugin in the marketplace, the sync removes nothing. See Remove a file or sensitive information from all versions.

Remove a file or sensitive information from all versions

Uploading a fix or reverting doesn't remove a file, because every version is kept. To remove it, delete the plugin and add it again. If it contained a password or key, change that first, since people may already have a copy.

To replace a plugin in a manual marketplace:

  1. In Organization settings > Plugins & skills, delete the plugin from the "Inventory" tab.

  2. Upload the fixed plugin.

  3. Set its access again. Until you do, it uses the marketplace's default access.

To replace a plugin in a synced marketplace:

  1. Remove the plugin's entry from marketplace.json and sync.

  2. Check that it's gone from the "Inventory" tab.

  3. Add the fixed plugin back and sync again.

If it's the only plugin in the marketplace, select "Delete source" instead, then connect the fixed repository and set access again.

If you can't delete it yet, set it to "Not available" for everyone, including groups with their own setting. This hides it from members but doesn't delete anything.


Limits

Limit

Value

Notes

Max plugin ZIP size (upload)

200 MB

Enforced both client-side and server-side

Max plugins per marketplace (manual)

1000

Per marketplace

Max plugins per marketplace (GitHub or GitLab sync)

1000

Per marketplace

Max plugin name length

64 characters

Must use lowercase words separated by hyphens

Sync timeout

30 minutes

Per sync operation

Synced repository visibility

Private or internal only on github.com and gitlab.com

Hosted on github.com, GitHub Enterprise Server, gitlab.com, or a self-managed GitLab instance. GitLab hosts (including gitlab.com) require a GitLab configuration in Organization settings > Git providers.
​
Public repos aren't supported.


Naming rules

Plugin names must use lowercase words separated by hyphens (for example, deployment-tools, not Deployment Tools). The following marketplace names are reserved and can't be used:

  • claude-code-marketplace

  • claude-code-plugins

  • claude-plugins-official

  • anthropic-marketplace

  • anthropic-plugins

  • agent-skills

  • life-sciences

Names that impersonate official Anthropic marketplaces are also blocked.

Note: Plugin authors can set a displayName so a plugin shows a readable name in the catalog instead of its slug. If an author doesn't set one, the plugin shows its slug (for example, deployment-tools).


Troubleshooting

Upload rejected

Common causes: the file exceeds 200 MB, it isn't a valid ZIP file, or the marketplace has reached the 1000-plugin limit. Check the file size and format, and remove unused plugins if you're at capacity. If skill and plugin scanning is on, a plugin can also be rejected because it was flagged for malicious content. Review the reason, fix the issue, and upload the plugin again.

Plugin not appearing for members

Check the plugin's installation preference in your marketplace settings. If it's set to Not available, members won't see it. Also confirm that Cowork and Skills are both enabled for your organization.

Updated plugin not reflecting for members

Changes take effect on each member's next session or plugin refresh. In Claude Code, users get the change the next time they start Claude Code. If the update still isn't showing, confirm the upload succeeded by checking the plugin version in your marketplace.

GitHub sync fails with a content error

One or more plugins in your repo is likely formatted incorrectly. Fix the formatting issue, push the update to GitHub, and trigger the sync again. For plugin structure requirements, see the plugin manifest reference.

Sync fails with "External plugin source type is not supported. Supported types: git-subdir, github, url" or plugins are skipped with "Repository not found on gitlab.com. Check the URL and make sure the repository is public."

One or more plugin entries in your marketplace.json use a source that points outside the connected repository (a github, url, or git-subdir source), and organization sync can't fetch it. A private source only works in three cases: a github.com repository shares your marketplace repository's owner, a repository on your organization's GitHub Enterprise host with your GitHub Enterprise App installed on it, or a url or git-subdir source on the same GitLab host as your marketplace repository (on gitlab.com, also under the same top-level group or user namespace). If your marketplace is on a personal GitHub account and was added on or after December 10, 2026, a private github.com source must also be in the marketplace repository itself. Otherwise, the plugin is skipped with an error that begins "This plugin is in a private repository of a personal GitHub account."

For any other private source, move the plugin folders into the marketplace repository and change each entry's source to a relative path (for example, "./plugins/my-plugin"), then push and re-sync. Alternatively, upload the affected plugins individually via Organization settings > Plugins & skills Click “Add,” “Upload a plugin,” then select "Add to an existing marketplace." Plugins uploaded through a member's own Customize menu are installed only for that member and aren't distributed to your organization, although members can share plugins with specific colleagues or groups if sharing is turned on.

Can't see a GitHub repo when connecting

Make sure the Claude GitHub App is installed in that repository. Your personal GitHub token is checked first to confirm access, but the sync itself uses the GitHub App installation token.

"Cannot access repository" when turning on "Sync automatically"

If manual updates work but turning on "Sync automatically" shows "Cannot access repository. Ensure the repository exists and the Claude GitHub App is installed," there are two likely causes:

  • You don't have admin access to the repository. Turning on automatic sync creates a webhook, which requires admin-level access to the repo through your personal GitHub connection. Ask a repository admin to enable the toggle, or have your GitHub access upgraded.

  • The Claude GitHub App's Webhooks permission hasn't been approved. On older installations, GitHub shows a "Claude is requesting updated permissions" prompt. A repository or organization admin needs to approve the Webhooks (Read & Write) permission on the installation.

"No GitLab instance is configured for your organization yet. Add one in Organization settings > Git providers, then come back here" when adding a marketplace

If you see this message when adding a marketplace in GitLab, make sure you’ve added the GitLab configuration first. See Step 1: Add a GitLab configuration under Set up a GitLab-synced marketplace.

"This URL isn’t on a configured GitLab instance"

Make sure the URL's hostname matches a configured GitLab hostname exactly.

Adding a gitlab.com project fails with "Failed to create marketplace. Try again."

Check that the project's visibility is private or internal. Public gitlab.com projects can't be used as organization marketplaces.

The connection test fails at Reach host (for example "The hostname couldn’t be resolved," "The connection was refused," or "GitLab didn’t respond in time"), or adding a marketplace on a self-managed instance fails with a generic error

Confirm the instance is reachable from the public internet over HTTPS and that Anthropic's outbound IP addresses are allowed through your firewall. "A secure connection couldn’t be established" usually means the CA certificate is missing or wrong.

Errors that start with "Authentication to … failed" or "Access denied"

The token is expired, revoked, or missing a scope or role listed in the Before you start section under Set up a GitLab-synced marketplace. Create a new token and paste it into the configuration (Edit > Access token).

Did this answer your question?