Skip to main content

Use plugins in Claude

Plugins are available on all plans.

Plugins customize how Claude works for your role, team, and company. Each plugin bundles skills, connectors, and sub-agents into a single package, so you get a ready-to-go setup from your first conversation instead of configuring each piece yourself.

For a full reference on what each part of a plugin does in chat, Cowork, and Claude Code, see Plugins in the Claude docs.

Where you can use plugins

You can add and use plugins in chat on the web, the Chat tab in Claude Desktop, and Claude Cowork. Plugins you add are saved to your account, so they’re also available in Claude Code in your terminal when you sign in with the same account. The skills and commands bundled in a plugin work in all of these places. Hooks and sub-agents run in Cowork and Claude Code, not in chat, so they appear grayed out in chat.

Plugins can also bundle connectors, so the right services are set up for a workflow without you connecting each one. Claude connects to services like Google Drive, Gmail, Slack, DocuSign, and many more.

Note: In Cowork, connectors reach external services through Anthropic's cloud, not through your local network. A custom connector must point to a server that's reachable over the public internet from Anthropic's IP ranges. If your organization's servers are behind a firewall or on a private network, see Network requirements for custom connectors.

Use plugins in Claude Code

Plugins you've installed, and plugins your organization has distributed to you, sync to Claude Code when you sign in with your Claude account. This needs Claude Code v2.1.273 or later.

  • Plugins sync once each time Claude Code starts.

  • If you signed in on an older version, sync starts within a few hours, or right away if you run /login again.

  • In Claude Code, a plugin runs in full on your computer, including its skills, sub-agents, hooks, and MCP servers.

  • The sync is one-way. It reads from your Claude account and never changes anything in it.

  • Plugins don't sync when Claude Code is signed in with an API key or runs on a cloud provider such as Amazon Bedrock.

To stop plugins from syncing, set syncClaudeAiPlugins to false in your Claude Code settings. Learn more about synced plugins in the Claude Code docs.


Browse available plugins

Claude includes a growing library of plugins for common knowledge work—including sales, finance, legal, marketing, HR, engineering, design, operations, data analysis, and more. Each one comes pre-configured with the skills and connectors relevant to that function. Some plugins, like Salesforce in Claude and Intuit QuickBooks in Claude, are built by partners and bundle a partner's own connectors and skills.

We also provide Plugin Create, a plugin that helps you build custom plugins from scratch.

For the full collection of Anthropic-built plugins, visit GitHub.

Note: Plugins may include local MCP servers that run on your computer with the same permissions as any other program you run. A plugin's local MCP server runs in Cowork and Claude Code, not in chat. Only install plugins from sources you trust. If your organization is on an Enterprise plan, your admin may have restricted which plugins you can install, or disabled local MCP servers entirely.


Install a plugin

  1. In Claude, open the Customize menu in the left sidebar. On the web, you can also go to the Customize page (claude.ai/customize). Customize brings your plugins, skills, and connectors together in one place.

  2. Open the Plugins tab.

  3. Open the Discover tab to see the available options.

  4. Select the plugin you want, then click "Add."

If your message box shows "Chat" and "Cowork" options and you want to use Cowork, open the "Cowork" tab first, then open Customize. In the new Claude experience, open Customize directly.

You can also upload a custom plugin file if you built one yourself. On Team and Enterprise plans, a colleague can share a plugin with you directly instead of sending you the file. See Use a plugin shared with you below. Plugins you add in Claude on the web or in Claude Desktop are saved to your account, not to your computer, so they follow you to chat, Cowork, and Claude Code.

If you're on the Enterprise plan and your organization has skill scanning turned on, plugins are checked for malicious content when they're installed or updated. A plugin with malicious content is blocked, and one that may carry risk shows a caution banner. Learn more about skill and plugin scanning.


Use skills from plugins

Each plugin you add brings skills and commands you can use while working with Claude. Type "/" or click the "+" button to see the available skills from your plugins, in chat and in Cowork. In Cowork, you can also run a plugin's command by typing /plugin-name:command. Click any skill to see its details.


Customize a plugin

In Cowork, you can tailor an installed plugin to better fit your workflow:

  1. While viewing an installed plugin, click “Customize” in the upper right corner.

  2. This opens a new Cowork task with a prompt asking Claude to customize the plugin you chose.

  3. Click “Let's go” to start working with Claude to adjust the plugin's Skills and connectors to match how you work.


Build your own plugin

Want to create something from scratch? The "Plugin Create" plugin walks you through the process, and you can start from any Anthropic-built template and modify it. For details on plugin structure and formatting, see the Plugins reference in the Claude Code docs.


Turn on plugin sharing for your organization

Owners and Primary Owners of Team and Enterprise organizations can turn skill and plugin sharing on or off for members of the organization. Plugin sharing uses the same settings and toggles as skill sharing. Sharing with specific people is on by default for Team plans and for Enterprise organizations that haven't changed this setting. It's off by default for HIPAA-ready organizations. Sharing with groups (Enterprise plans) is off by default.

To enable plugin sharing:

  1. Navigate to Organization settings > Plugins & skills and click the “Policy” tab.

  2. To enable sharing between specific people, toggle on Skill sharing.

  3. To enable sharing with groups, toggle on Share with groups. If you have custom roles, you also need to enable the Share skills with groups capability in the custom role.

To let users publish plugins to the organization library, use the Publishing setting on the same "Policy" tab. Learn more about letting users publish skills and plugins to your organization.


Share a plugin

When plugin sharing is on for your organization, you can share a plugin you uploaded or created in Customize with specific colleagues (Team and Enterprise plans) or with a group (Enterprise plans). The people you share with get your current version, and you can stop sharing at any time. Plugins you added from a marketplace can't be shared.

Note: If you don't see the option to share, check with your organization owner.

To share a plugin:

  1. Navigate to Customize > Plugins.

  2. Find the plugin you created.

  3. Click the three-dot menu "..." next to it, then select "Share."

  4. Choose who to share with:

    1. Specific people: Enter names or emails to share directly. Sharing creates a link that opens the item for anyone it's shared with. The plugin appears in the Shared with you section of each recipient's Plugins tab, grayed out until they enable it, and shows your name as the owner.

    2. A group (Enterprise plans only): Share with a group your organization has already set up. The plugin appears in every group member's Plugins tab under Shared with you, grayed out until they enable it. Requires the Share with groups toggle.

  5. Click "Share."

The plugin appears in each recipient's Shared with you section, labeled with your name, and stays off until they turn it on. Shared plugins are view-only. Recipients can enable and use the plugin, but they can't edit the contents. If you update the plugin later, recipients automatically get the updated version at next use. You can remove someone's access at any time, and access is removed automatically if they leave the organization.

To copy a link to a shared plugin, click "Copy link" in the Share dialog. The link opens the plugin for people you've already shared it with; anyone else sees a message that it isn't available.

Stop sharing a plugin

  1. Click the "..." button next to the plugin, then select "Share."

  2. Click the "x" next to the person or group you want to remove.

The plugin is removed from their list right away. Deleting a plugin removes it for everyone you shared it with, and anything shared with a member is removed automatically when they leave your organization.

Publish a plugin to your organization

On Team and Enterprise plans, you can submit a plugin you uploaded or created in Customize to your organization's library, so anyone in your organization can install it. Sharing gives a plugin to specific people or groups, and you keep control of it. Publishing hands it to your organization.

To publish a plugin:

  1. Navigate to Customize > Plugins.

  2. Open the plugin you want to publish.

  3. Click "Publish to org."

  4. If your organization requires review, choose how you'd like the plugin offered: Available to install, Installed by default, or Required. Add release notes for the reviewer if you'd like, then submit.

If your organization requires review, an owner (or someone with permission to review requests) checks the plugin before it's published. Your choice of how it's offered is a proposal. The reviewer sees it preselected and can change it, and they also choose who gets the plugin: everyone or specific groups. You can keep using and editing your copy while you wait, and you can withdraw the submission. The plugin shows its status: pending, changes requested (with the reviewer's note), or published. You'll get an email when it's approved. If your organization doesn't require review, the plugin is published to the library and available to everyone in your organization to install. If your organization has security scanning turned on, the plugin isn't listed for others until it passes the scan, which usually takes a few minutes.

Once published, the plugin is managed by your organization. To update it, publish again. The new version goes through the same review, and everyone who uses the plugin stays on the approved version until the update is approved.

Note: If you don't see "Publish to org," your organization may have publishing turned off, or the plugin may not be one you created. You can't publish plugins that were shared with you or that you installed from a marketplace or your organization's library. Check with your organization owner if it's your own plugin.

Use a plugin shared with you

When a colleague shares a plugin with you, it appears in the Shared with you section of the Plugins tab in Customize. It's off until you turn it on. Once it's on, its skills work the same way as any other installed plugin.

You can't edit a plugin that's been shared with you. If you want to change how it works, ask the person who built it, or build your own version. If they stop sharing the plugin or delete it, it's removed from your list automatically.

Note: Review a plugin shared with you before turning it on, the same as you would for any plugin from outside Anthropic. Learn more about skill and plugin scanning.


Add or remove plugin marketplaces

Anthropic provides built-in marketplaces of plugins, including a Knowledge Work marketplace that's added by default. You can add other Anthropic-built marketplaces, like Financial Services or Legal, or add one from a Git repository.

To add a marketplace:

  1. Open the Customize menu and go to the Plugins tab. On the web, you can also go to the Customize page (claude.ai/customize).

  2. On the Plugins page, click "Add," then select "Add marketplace."

  3. Choose how to add it:

    • Browse Anthropic sources: Pick from marketplaces curated by Anthropic, such as Knowledge Work, Life Sciences, Financial Services, and Legal. Click "Add" next to the one you want, then click "Done."

    • Add from a repository: Enter a repository URL, or owner/repo for GitHub. Repositories on github.com work, and so do public repositories on gitlab.com and bitbucket.org.

If your organization limits which marketplaces can be added, Claude refuses a repository your organization doesn’t allow. Ask an Owner which sources are permitted.

To remove a marketplace, including the default Knowledge Work marketplace:

  1. Find the marketplace in the Plugins section.

  2. Click the menu button in the right corner and select "Remove."


Organization-managed plugins

If you're on a Team or Enterprise plan, an owner can distribute plugins across your organization through plugin marketplaces, or approve plugins that users publish to the organization library These are different from plugins a colleague shares with you, which show up under Shared with you. Organization-managed plugins work the same as any other plugin, with a couple of differences:

  • You can't edit organization-managed plugins. This keeps shared tooling consistent across your team.

  • Some plugins may be installed by default or required for you. You can turn off a plugin that was installed by default if you don't need it, but required plugins can't be turned off or removed. Required plugins can't be disabled in Claude Code either.

  • Available organization plugins show up on the Discover tab, and you can add them yourself.

On Enterprise plans, your admin may customize which plugins are available to your group. This means the plugins you see in the catalog may differ from what colleagues in other groups see. Plugins assigned to your group appear in chat, Cowork, and Claude Code sessions signed in with the same Claude account.

For guidance on setting up and managing plugins organization-wide, see Manage plugins for your organization.

Did this answer your question?