# Schedule recurring tasks in Claude Cowork

Scheduled tasks allow you to delegate work to Claude Cowork by creating tasks that run automatically on a recurring basis, or on demand. Instead of starting each task from scratch, you describe it once and Claude handles it on your schedule—delivering finished outputs like reports, briefings, and summaries every time.

## Availability

Scheduled tasks are available on all paid plans (Pro, Max, Ultra, Team, and Enterprise), in Claude Cowork and in the new Claude experience.

Claude Cowork is available on desktop on all paid plans (Pro, Max, Ultra, Team, and Enterprise). On web and mobile, it's available on Pro, Max, Ultra, and Team plans (in beta on Team), and on Enterprise plans when an owner enables it.

The new Claude experience, which combines chat and Cowork, is rolling out to Pro, Max, and Ultra plans. On Team and Enterprise plans, it's available where **Chat and Cowork unified** is turned on. If your message box no longer shows "Chat" and "Cowork" options, you have the new experience, and some steps in this article may look different. Learn more in **[Claude Cowork and chat are one Claude](https://support.claude.com/en/articles/16761823)**.

---

## What scheduled tasks can do

Scheduled tasks have access to the same capabilities as regular Cowork tasks, including connected tools, skills, and installed plugins. Common uses include:

- **Daily briefings:** Summarize Slack messages, emails, or calendar events from the past 24 hours.

- **Weekly reports:** Compile data from Google Drive, spreadsheets, or connected tools into a formatted summary.

- **Recurring research:** Track topics, competitors, or industry news on a regular cadence.

- **File organization:** Periodically sort, clean up, or process files in a designated folder.

- **Team updates:** Generate status updates or standup summaries from project management tools.

## How scheduled tasks work

When you create a scheduled task, Claude saves your prompt as the task's instructions and runs them at the cadence you choose. Tasks can search Slack, query files, run web research, generate reports, and more—using any connectors and plugins you've set up in Cowork.

Scheduled tasks can’t use your linked accounts in Personal Finance. Learn more in **[Use Personal Finance in Claude](https://support.claude.com/en/articles/18185620-use-personal-finance-with-claude)**.

Each scheduled task runs as its own Cowork session. You can review the results when they're ready, just like any other task.

If you've set a connector tool to "Always ask," a scheduled task that uses it may wait for your answer or finish without the tool. Learn more in **[Have Claude always ask before using a connector tool](https://support.claude.com/en/articles/13345190-get-started-with-claude-cowork#h_b24dec5b5a)**.

Scheduled tasks run remotely, so they run on their cadence even when your computer is asleep or the Claude Desktop app is closed. Review upcoming and past runs by clicking "Scheduled" in the left sidebar on any surface.

**Note:** Scheduled tasks use the built-in schedule options and work with your connectors and the files saved to your Claude account. On Pro, Max, and Ultra plans, and on Team and Enterprise plans with Cowork in the cloud turned on, scheduled tasks you created on your computer move to the cloud automatically. Scheduled tasks you created in Dispatch that are still on your computer stop running when Dispatch turns off for your account. Tasks that already moved to the cloud keep running, so check your scheduled tasks before you set one up again. Learn more in **[Assign tasks from anywhere in Claude Cowork](https://support.claude.com/en/articles/13947068)**.

For Team and Enterprise organizations, admins control Cowork access through the admin toggle. For more details, see **[Use Claude Cowork on Team and Enterprise plans](https://support.claude.com/en/articles/13455879)**.

---

## Create a scheduled task

### In the new Claude experience

If your message box doesn’t show “Chat” and “Cowork” options, you have the new Claude experience. Create a scheduled task from any conversation:

1. Describe the task and how often it should run, for example, "Every Monday at 9 AM, summarize last week's messages in my team's Slack channels."

2. Answer any questions Claude asks about the schedule or the task.

3. Review the task name, schedule, and instructions Claude proposes, then click "Schedule."

### In Claude Cowork

There are two ways to create a scheduled task in Cowork:

**Create with Claude**

1. Click “Scheduled” in the left sidebar to land on the **Scheduled tasks** page.

2. Click “New task” in the upper right, then choose "Create with Claude."

3. This creates a new task auto-filled with a prompt asking Claude to create a scheduled task.

4. Claude may ask you questions with **[multiple choice responses](https://support.claude.com/en/articles/13641943-visual-and-interactive-content#h_6bd6fbd2c3)** before creating the scheduled task.

5. Once Claude has all the necessary information, it will output the name of the task it’s creating, the schedule it will follow, and what the task actually does.

6. You can explicitly confirm you want to schedule the task when prompted by Claude by clicking “Schedule."

7. Claude will create and schedule your task, and it will be added to the **Scheduled tasks** page.

**Set up manually**

1. Click “Scheduled” in the left sidebar to land on the **Scheduled tasks** page.

2. Click “New task” in the upper right, then choose “Set up manually.”

3. In the **Create scheduled task** modal, enter the following information:

  1. Task name

  2. The prompt describing what your task does

  3. The approval mode

  4. How frequently the task will run (hourly, daily, weekly, on weekdays, or manually)

  5. The model you want to use (optional)

  6. Which folder Claude should work in (optional)

    1. **Note:** If you pick a folder, **Require this computer** turns on, and the task runs only while your computer is awake and Claude Desktop is open. The **Require this computer** option is only offered to organizations with Computer access turned on.

4. Click “Save” to add a new task to the **Scheduled tasks** page.

## Manage your scheduled tasks

To view and manage all your scheduled tasks, click “Scheduled” in the left sidebar. From here you can:

- View all the scheduled tasks you’ve created

- Review upcoming and past runs

- Click into individual tasks to manually edit the instructions, cadence, or approval mode (on the web and in Claude Desktop, if your account has modes to choose from)

- Pause a scheduled task

- Resume a paused task

- Delete a scheduled task

- Run a task on demand