Skip to main content

Google Workspace SSO/SCIM email mismatch

Claude uses email as the primary identifier to match SSO logins to provisioned seats. In Google Workspace, SCIM auto-provisioning and SAML SSO can send different email values—especially when people have email aliases—causing a mismatch that blocks access.

Applies to: Enterprise plans and Console organizations using SCIM provisioning. Team plans don't have SCIM provisioning, so this mismatch scenario doesn't apply — see Set up JIT or SCIM provisioning for what's available on each plan.


Symptoms

People may experience one or more of the following when attempting to access your organization via SSO:

  • "Account creation is blocked" — The person authenticates via SSO but Claude cannot find a matching provisioned account. If your organization has organization creation restricted (recommended), the person is blocked entirely.

  • Landing on a free personal account — If organization creation is not restricted, the person bypasses your organization entirely and creates or lands on a free personal account instead of their provisioned seat.

  • "Check which account you're signed in to" mismatch — The SSO callback shows a different email than the one the person entered at login.

  • Claude Code authentication failure — The Claude Code CLI shows an email mismatch error during the authentication flow, preventing the person from connecting to your organization.


How this happens

Google Workspace accounts have a primary email and may have multiple aliases. SCIM provisioning and SAML SSO are configured separately in the Google Admin console and can pull from different address fields:

Google attribute

Typical value

Commonly used by

primaryEmail

Recommended for both SCIM and SAML

Email aliases

Sometimes mapped by mistake in SCIM

Custom schema fields

Custom attributes defined per org

Advanced attribute mappings

Organization unit email

OU-derived address variants

Rarely, in complex org structures

The most common mismatch: SCIM is configured to send an alias address while SAML sends the primary email (or vice versa). Since aliases and primary emails are different strings, Claude cannot match them. Claude requires an exact string match.

Common confusion: In Google Admin, SCIM auto-provisioning settings and SAML attribute mapping are on separate tabs within the same app. Admins sometimes update one and miss the other. Verify both locations.


Diagnostic steps

Step 1 — Confirm the mismatch

  1. Check the SCIM email: In the Google Admin console, go to Apps → Web and mobile apps → [Claude app] → Auto-provisioning. Check which attribute is mapped to the email field being sent to Claude.

  2. Check the SAML email: In the same app, go to the SAML attribute mapping section. Find the attribute mapped to email and note its source.

  3. Check a specific person: In Directory → Users → [User], compare the Primary email with any listed Alias emails.

Step 2 — Identify the scope of the problem

  • If most or all provisioned people share the same email format mismatch, this is a systemic attribute mapping problem. The fix is in your IdP's SCIM attribute mapping.

  • If only one or two people are affected, the issue is likely specific to those accounts. Check their profile directly.

Step 3 — Check Name ID in SAML configuration

  1. In the app settings, go to SAML → Service provider details.

  2. Confirm that the Name ID is set to Basic Information → Primary email.

  3. If Name ID is set to a custom schema field or alias, it may send a different value than SCIM.


Resolution

Align both mappings to primaryEmail

Google Workspace's primaryEmail is the most reliable source for both SCIM and SAML.

  1. Update SCIM provisioning: In Apps → Web and mobile apps → [Claude app] → Auto-provisioning → Attribute mapping, ensure the email attribute maps to primaryEmail.

  2. Update SAML Name ID: In SAML → Service provider details, set Name ID to Basic Information → Primary email.

  3. Update SAML attribute mapping: In the Attribute mapping step, ensure the email attribute is mapped to Basic Information → Primary email.

  4. Save all changes.

Trigger a full re-sync

Critical — Full sync required: An incremental sync will not update existing records after you change an attribute mapping. You must trigger a full restart of the provisioning cycle.

  1. In the Google Admin console, go to the app's Auto-provisioning settings.

  2. Temporarily suspend provisioning, then re-enable it. This triggers a full sync of everyone assigned.

  3. Alternatively, remove and re-add affected people from the app assignment to force their individual records to re-provision.

  4. Monitor the provisioning logs for errors and confirm emails updated to match the SAML format before asking people to retry.


Post-fix cleanup

After correcting the attribute mapping and completing the full sync:

  • Rogue free accounts: If organization creation was not restricted before the fix, some people may have inadvertently created free personal Claude accounts. Contact our Support team to have these removed.

  • Ghost accounts (wrong-email seats): The originally provisioned accounts with the incorrect email may still exist in your organization, occupying seats. Contact our Support team to deprovision these.

  • Seat availability: If ghost accounts are occupying all contracted seats, new logins will fail with an out-of-seats error. Deprovisioning the ghost accounts frees those seats.

  • Re-adding affected people: After ghost accounts are removed, people with the corrected email may need to be re-invited or re-provisioned.

  • Prevent future occurrences: Enable "Restrict organization creation" in your organization's Identity and access settings. This prevents people who aren't yet provisioned from accidentally creating free personal accounts.


Verification

  1. Check a sample of provisioned people—confirm their email in the provisioning log matches the email format that SSO sends.

  2. Ask an affected person to clear browser cookies for claude.ai, then log in via SSO. They should land directly in your organization's workspace without any error.

  3. Confirm people aren't creating free accounts—with organization creation restricted, blocked people see a clear error rather than landing on a personal account.

  4. If Claude Code was affected, have the person re-run claude auth login --sso (or, for a Console organization, claude auth login --console --sso) and confirm the email matches their provisioned seat.


Common issues

Issue

Solution

SCIM sends an alias while SAML sends the primary email

Always use primaryEmail for both.

Name ID in SAML settings was not checked

The Name ID field determines the email sent at login. This is separate from the attribute mapping section. Check both.

Custom schema field is blank for some people

Stick to standard Google attributes like primaryEmail.

Reprovisioning doesn't trigger automatically after mapping change

You may need to manually suspend and re-enable provisioning to force a full sync.

Someone's primary email changed but the old email still appears in Claude

A full re-sync is needed after primary email changes.

Emails updated in SCIM but person still can't log in

Check for rogue free orgs or ghost accounts. Clear browser cookies and retry.


When to contact Support

Contact our Support team with your organization's domain, the affected person's email, and screenshots of your attribute mappings when:

  • SCIM and SSO attributes appear identical but people still cannot access their seats.

  • You need confirmation of the email Claude recorded during SCIM provisioning for specific people.

  • You need help cleaning up ghost accounts or rogue free orgs.

  • People are hitting an out-of-seats error despite available contracted seats.

Did this answer your question?