Skip to main content

Microsoft Entra ID SSO/SCIM email mismatch

Claude uses email as the primary identifier to match SSO logins to provisioned seats. In Microsoft Entra ID, SCIM provisioning and SSO authentication are configured in separate places and can pull email from different user attributes—causing a mismatch that blocks access. This guide walks through how to identify the problem, fix the attribute mapping, and clean up any side effects.

Applies to: Enterprise plans and Console organizations using SCIM provisioning. Team plans don't have SCIM provisioning, so this mismatch scenario doesn't apply — see Set up JIT or SCIM provisioning for what's available on each plan.


Symptoms

People may experience one or more of the following when attempting to access your organization via SSO:

  • "Account creation is blocked" — The person authenticates via SSO but Claude cannot find a matching provisioned account. If organization creation is restricted (recommended), the person is blocked entirely.

  • Landing on a free personal account — If organization creation is not restricted, the person bypasses your organization and creates or lands on a free personal account.

  • "Check which account you're signed in to" mismatch — The SSO callback shows a different email than the one the person entered at login.

  • Claude Code authentication failure — The Claude Code CLI shows an email mismatch error during the authentication flow.


How this happens

Microsoft Entra ID user accounts have multiple email-like attributes that can hold different values. SCIM provisioning and SSO authentication are configured in separate admin areas and each can pull from a different attribute:

Entra attribute

Typical value

Commonly used by

userPrincipalName

[email protected] (may be employee ID format)

Default SCIM userName mapping

mail

[email protected] (standard email)

OIDC / SAML email claim

proxyAddresses

Exchange / M365 primary address

otherMails

May contain aliases or secondary addresses

Alternative contact emails

The mismatch occurs when SCIM pulls email from one attribute while SSO sends the email from another. Even a subtle difference blocks access—Claude requires an exact string match.

Common confusion: Entra has two separate admin areas. The SCIM provisioning app lives under Enterprise applications (Microsoft's term for integrated apps—unrelated to your Claude plan). The SSO/OIDC app lives under App registrations. IT admins frequently navigate to the wrong location.


Diagnostic steps

Step 1 — Confirm the mismatch

  1. Check the SCIM email: In Entra Admin Center → Enterprise applications → [Claude SCIM app] → Provisioning → Provisioning logs, find a recently provisioned person and inspect Modified attributes. The value mapped to emails[type eq "work"].value is what SCIM sent to Claude.

  2. Check the SSO email: In Enterprise applications → [Claude app] → Single sign-on → Attributes & Claims, find the email claim. For OIDC apps, check App registrations → [Claude app] → Token configuration.

  3. If the two source attributes point to different fields, you've confirmed the mismatch.

Step 2 — Identify the scope

  • If most or all provisioned people share the same format mismatch, this is a systemic attribute mapping problem. The fix is in the SCIM attribute mapping config.

  • If only one or two people are affected, check their user profile directly in Entra.

Step 3 — Check the OIDC token claims (OIDC apps only)

  1. In Entra Admin Center, go to App registrations (not Enterprise applications).

  2. Find the Claude OIDC app and click "Token configuration."

  3. Check the email optional claim.

  4. Cross-reference with your SCIM attribute mapping to confirm whether they match.


Resolution

Fix the SCIM attribute mapping

Navigate to the SCIM provisioning app — not the SSO/OIDC app:

  1. Go to Entra Admin Center → Enterprise applications.

  2. Search for the Claude SCIM app. Look for the app with a Provisioning section.

  3. Click Provisioning → Edit provisioning → Attribute mappings.

  4. Find the row where the SCIM attribute is emails[type eq "work"].value. Click it to edit.

  5. Change the Source attribute to match what SSO sends — typically mail.

  6. Also check the userName mapping and update if needed.

  7. Click "Save."

Trigger a full provisioning sync

Full sync required — incremental won't work. You must trigger a full restart of the provisioning cycle.

  1. Go to the Provisioning overview page.

  2. Click Restart provisioning.

  3. Wait for the sync to complete.

  4. Verify in provisioning logs that emails have updated to the correct format.


Post-fix cleanup

After correcting the attribute mapping and completing the full sync:

  • Rogue free accounts: If organization creation wasn't restricted before the fix, some people may have created free personal Claude accounts. Contact our Support team for removal.

  • Ghost accounts (wrong-email seats): The originally provisioned accounts with the incorrect email may still exist in your organization, occupying seats that can never be used. Contact our Support team to deprovision these.

  • Seat availability: If ghost accounts are occupying all contracted seats, new logins will fail with an out-of-seats error even after the mapping is fixed.

  • Re-adding affected people: After ghost accounts are removed, people with the corrected email may need to be re-invited or re-provisioned.

  • Prevent future occurrences: Enable "Restrict organization creation" in your organization's Identity and access settings.


Verification

  1. Check a sample of provisioned people—confirm their email in the provisioning log matches the email format that SSO sends.

  2. Ask an affected person to clear browser cookies for claude.ai, then log in via SSO. They should land directly in your organization's workspace.

  3. Confirm people aren't creating free accounts—with organization creation restricted, blocked people see a clear error instead of landing on a personal account.

  4. If Claude Code was affected, have the person re-run claude auth login --sso (or, for a Console organization, claude auth login --console --sso) and confirm the email matches their provisioned seat.


Common issues

Issue

Solution

SCIM mapping updated but SSO claim not checked (or vice versa)

Both must be updated. SCIM under Enterprise applications → Provisioning; SSO claims under Single sign-on → Attributes & Claims or App registrations → Token configuration.

userPrincipalName is in employee-ID format, not a real email

Switch SCIM to use the mail attribute instead.

Incremental sync runs but emails don't update

Restart provisioning is required after an attribute mapping change.

OIDC app email claim not configured as an optional claim

Add email under App registrations → Token configuration.

Emails updated but person still can't log in

Look for rogue free orgs or ghost accounts. Clear browser cookies and retry.


When to contact Support

Contact our Support team with your organization's domain, the affected person's email, and attribute mapping screenshots when:

  • SCIM and SSO attributes appear identical but people still cannot access their seats.

  • You need confirmation of the email Claude recorded during SCIM provisioning for specific people.

  • You need help cleaning up ghost accounts or rogue free orgs.

  • People are hitting an out-of-seats error despite available contracted seats.

Did this answer your question?