Skip to main content

Okta SSO/SCIM email mismatch

Claude uses email as the primary identifier to match SSO logins to provisioned seats. In Okta, SCIM provisioning and SSO are configured separately and can pull email from different user profile fields. This guide explains how to identify and resolve the mismatch.

Applies to: Enterprise plans and Console organizations using SCIM provisioning. Team plans don't have SCIM provisioning, so this mismatch scenario doesn't apply—see Set up JIT or SCIM provisioning for what's available on each plan.


Symptoms

People may experience one or more of the following when attempting to access your organization via SSO:

  • "Account creation is blocked" — SSO authentication succeeds but Claude cannot locate a matching provisioned account. If your organization has organization creation restricted (recommended), the person is blocked entirely.

  • Landing on a free personal account — If organization creation is not restricted, the person bypasses your organization entirely and creates or lands on a free personal account instead of their provisioned seat.

  • "Check which account you're signed in to" mismatch — The SSO callback shows a different email than the one the person entered at login.

  • Claude Code authentication failure — The Claude Code CLI shows an email mismatch error during the authentication flow.


How this happens

Okta user profiles contain multiple fields that represent identity. SCIM provisioning (under Provisioning → To App) and SAML/OIDC SSO (under Sign On) are configured independently.

Okta attribute

Typical value

Commonly used by

user.login

testuser1 or [email protected]

Default SCIM userName mapping; sometimes NameID

user.email

SAML/OIDC email claim (recommended)

appuser.email

App-level override of user email

Custom app-level attribute mapping

A common mismatch: SCIM uses user.login while SAML sends user.email. Claude requires an exact string match.

Common confusion: Okta's SCIM attribute mappings and SAML attribute statements live in two different tabs — Provisioning → To App for SCIM, and Sign On for SSO.


Diagnostic steps

Step 1 — Confirm the mismatch

  1. Check SCIM email: Navigate to Applications → [Claude App] → Provisioning → To App → Attribute Mappings. Locate the email (or userName) row. The Value column shows the Okta expression being sent.

  2. Check SSO email (SAML): Go to Applications → [Claude App] → Sign On → SAML Settings → Edit → Attribute Statements. Find the email attribute. The Value column indicates which Okta field is asserted.

  3. Check SSO email (OIDC): Go to Applications → [Claude App] → Sign On → OpenID Connect ID Token and review the Claims section for email.

  4. If SCIM and SSO values reference different Okta fields, the mismatch is confirmed.

Step 2 — Identify the scope of the problem

  • Most or all provisioned people affected: This is a systemic attribute mapping problem. The fix is in your IdP's SCIM attribute mapping.

  • One or two people affected: The issue is specific to those accounts. Check their user profile directly.

Step 3 — Verify Okta user profiles directly

  1. Go to Directory → People → [User] → Profile.

  2. Compare the Login and Email field values. Differences between these fields will produce mapping mismatches.


Resolution

Align both mappings to the same Okta field

The safest fix is to use user.email for both SCIM and SSO, as this field contains the canonical email address in Okta.

  1. Update SCIM mapping: In Provisioning → To App → Attribute Mappings, change the email (or userName) source to user.email.

  2. Update SSO claim (SAML): In Sign On → SAML Settings → Attribute Statements, change the email attribute value to user.email.

  3. Update SSO claim (OIDC): In Sign On → OpenID Connect ID Token → Claims, update the email claim to map to user.email.

  4. Click “Save.”

Force a full re-sync

Critical — Full sync required: An incremental sync will not update existing records after you change an attribute mapping.

  1. In Provisioning → To App, click “Force Sync” to trigger a full re-evaluation of everyone assigned.

  2. Alternatively, for specific people: Provisioning → Push Users → select affected people → Push Now.

  3. Check Okta System Log (Reports → System Log) for provisioning errors.

  4. Verify updated email values appear in provisioning logs before people retry login.


Post-fix cleanup

After correcting the attribute mapping and completing the full sync:

  • Rogue free accounts: If organization creation wasn't restricted before the fix, some people may have created free personal Claude accounts. Contact our Support team for removal.

  • Ghost accounts (wrong-email seats): The originally provisioned accounts with the incorrect email may still exist in your organization, occupying seats that can never be used. Contact our Support team for deprovisioning.

  • Seat availability: If ghost accounts are occupying all contracted seats, new logins will fail with an out-of-seats error even after the mapping is fixed.

  • Re-adding affected people: After ghost account removal, people with the corrected email may need to be re-invited or re-provisioned.

  • Prevent future occurrences: Enable "Restrict organization creation" in your organization's Identity and access settings to prevent unprovisioned people from creating free accounts.


Verification

After completing the fix and any cleanup:

  1. Check a sample of provisioned people—confirm their email in the provisioning log matches the email format that SSO sends.

  2. Ask an affected person to clear browser cookies for claude.ai, then log in via SSO. They should land directly in your organization's workspace without error.

  3. Confirm people aren't creating free accounts—with organization creation restricted, blocked people see a clear error instead of landing on a personal account.

  4. If Claude Code was affected, have the person re-run claude auth login --sso (or, for a Console organization, claude auth login --console --sso) and confirm the email matches their provisioned seat.


Common issues

Issue

Solution

Admin updates SAML claims but forgets SCIM attribute mappings (or vice versa)

Both must be updated. SCIM mappings under Provisioning → To App; SAML claims under Sign On → SAML Settings.

user.login contains a username (not email) for some people

Switch both to user.email and verify email fields are populated for everyone.

Incremental sync runs but emails don't update

Force Sync or Push Users is required after an attribute mapping change.

App-level profile attribute (appuser.email) differs from user profile (user.email)

Check if app-level attribute mappings override user profile values.

Emails updated but person still can't log in

Look for rogue free orgs or ghost accounts. Clear browser cookies and retry. Contact Support if it persists.

OIDC and SAML apps are separate Okta apps for Claude

Some organizations configure both. Ensure attribute alignment in both apps.


When to contact Support

Contact our Support team with your organization's domain, the affected person's email, and attribute mapping screenshots when:

  • SCIM and SSO attributes appear identical but people still cannot access their seats.

  • You need confirmation of the email Claude recorded during SCIM provisioning for specific people.

  • You need help cleaning up ghost accounts or rogue free organizations.

  • People are hitting an out-of-seats error despite available contracted seats.

Did this answer your question?