Claude uses email as the primary identifier to match SSO logins to provisioned seats. In OneLogin, SCIM provisioning and SAML SSO are configured in separate tabs of the app and can reference different user profile fields, causing a mismatch that blocks access.
Applies to: Enterprise plans and Console organizations using SCIM provisioning. Team plans don't have SCIM provisioning, so this mismatch scenario doesn't apply—see Set up JIT or SCIM provisioning for what's available on each plan.
Symptoms
People may experience one or more of the following when attempting to access your organization via SSO:
"Account creation is blocked" — The person authenticates via SSO but Claude cannot find a matching provisioned account. If your organization has organization creation restricted (recommended), the person is blocked entirely.
Landing on a free personal account — If organization creation is not restricted, the person bypasses your organization entirely and creates or lands on a free personal account instead of their provisioned seat.
"Please confirm your email" mismatch — The SSO callback shows a different email than the one the person entered at login.
Claude Code authentication failure — The Claude Code CLI shows an email mismatch error during the authentication flow.
How this happens
OneLogin user profiles contain distinct fields for username and email, which may hold different values. SCIM provisioning parameters and SAML attribute statements are configured independently and can each pull from a different field:
OneLogin field | Typical value | Commonly used by |
|
| Sometimes used in SCIM userName mapping |
| Recommended for both SCIM and SAML | |
| May differ from email if SSO is used for non-email logins | Legacy or custom configurations |
Custom user fields | Custom attributes defined per org | Advanced attribute mappings |
A common mismatch: the SCIM parameters tab maps the email attribute to Username (which may be an employee ID or short name) while the SAML attribute statement sends the Email field. Claude requires an exact string match.
Common confusion: OneLogin's SCIM parameters and SAML attribute statements are in different tabs of the same app — Parameters for SCIM and SSO (or Parameters with SAML-specific fields) for SSO. Both must be checked and aligned.
Diagnostic steps
Step 1 — Confirm the mismatch
Check the SCIM email: In the OneLogin Admin portal, go to Applications → [Claude app] → Parameters. Find the field mapped to the email Claude receives. Note the OneLogin value column — this shows which user field is sent.
Check the SAML email: In the same app, go to the SSO tab. Click More Actions → Edit SAML Response or check the SAML Attribute Statements section. Find the attribute for email and note its source field.
Check a specific person: In Users → [User], compare the Username and Email fields. If they differ, any mapping using one vs. the other will cause a mismatch.
Step 2 — Identify the scope of the problem
If most or all provisioned people share the same email format mismatch, this is a systemic attribute mapping problem. The fix is in your IdP's SCIM attribute mapping.
If only one or two people are affected, the issue is likely specific to those accounts. Check their profile directly.
Step 3 — Review user field values
Go to Users → [Affected User] → User Info.
Check both the Username and Email fields.
If Username is in a format that doesn't match a valid email, SCIM may be sending an invalid or non-matching value.
Resolution
Align both mappings to the Email field
OneLogin's Email field is the most reliable source for both SCIM and SAML, as it's designed to hold a valid email address.
Update SCIM parameter: In Applications → [Claude app] → Parameters, find the row for the email attribute Claude receives. Change the Value to Email (the OneLogin Email field).
Update SAML attribute statement: In the SSO tab (or Parameters for SAML attributes), update the email attribute value to use the same Email field.
Click "Save."
Trigger a full re-sync
Critical — Full sync required: An incremental sync will not update existing records after you change an attribute mapping. You must trigger a full restart of the provisioning cycle.
In the app's Provisioning tab, look for a Re-sync or Sync All option and run it.
To reprovision individual people: Go to Users → [User] → Applications, find the Claude app, and use Re-provision.
Check the OneLogin provisioning activity log for errors.
Verify updated email values appear in the log before asking people to retry login.
Post-fix cleanup
After correcting the attribute mapping and completing the full sync:
Rogue free accounts: If organization creation was not restricted before the fix, some people may have inadvertently created free personal Claude accounts. Contact our Support team to have these removed.
Ghost accounts (wrong-email seats): The originally provisioned accounts with the incorrect email may still exist in your organization, occupying seats that can never be used. Contact our Support team to deprovision these.
Seat availability: If ghost accounts are occupying all contracted seats, new logins will fail with an out-of-seats error even after the mapping is fixed.
Re-adding affected people: After ghost accounts are removed, people with the corrected email may need to be re-invited or re-provisioned.
Prevent future occurrences: Enable "Restrict organization creation" in your organization's Identity and access settings.
Verification
Check a sample of provisioned people—confirm their email in the provisioning log matches the email format that SSO sends.
Ask an affected person to clear browser cookies for claude.ai, then log in via SSO.
Confirm people aren't creating free accounts.
If Claude Code was affected, have the person re-run
claude auth login --enterpriseand confirm the email matches their provisioned seat.
Common issues
Issue | Solution |
Username field holds a short name or employee ID, not an email | Switch SCIM to use the Email field. |
SAML attributes updated but SCIM parameters were not changed | Both the Parameters tab (for SCIM) and the SSO/SAML attributes must be updated independently. |
Re-sync doesn't appear to trigger | Try removing and re-assigning affected people from the app. |
Custom user fields are mapped but blank for some people | Switch to the standard Email field. |
Emails updated in SCIM but person still can't log in | Check for rogue free orgs or ghost accounts. Clear browser cookies and retry. |
"Invite domain not allowed" when trying to re-add people | Your organization's domain may not be verified in Claude. Contact Support. |
When to contact Support
Contact our Support team with your organization's domain, the affected person's email, and screenshots of your attribute mappings when:
SCIM and SSO attributes appear identical but people still cannot access their seats.
You need confirmation of the email Claude recorded during SCIM provisioning for specific people.
You need help cleaning up ghost accounts or rogue free orgs.
People are hitting an out-of-seats error despite available contracted seats.
