Skip to main content

Ping Identity SSO/SCIM email mismatch

Claude uses email as the primary identifier to match SSO logins to provisioned seats. Ping Identity products (PingOne and PingFederate) have flexible, layered attribute configuration. When SCIM provisioning and SAML/OIDC SSO pull from different user attributes, a mismatch blocks access.

Applies to: Enterprise plans and Console organizations using SCIM provisioning. Team plans don't have SCIM provisioning, so this mismatch scenario doesn't apply—see Set up JIT or SCIM provisioning for what's available on each plan.


Symptoms

People may experience one or more of the following when attempting to access your organization via SSO:

  • "Account creation is blocked" — The person authenticates via SSO but Claude cannot find a matching provisioned account.

  • Landing on a free personal account — If organization creation is not restricted, the person bypasses your organization entirely.

  • "Check which account you're signed in to" mismatch — The SSO callback shows a different email than the one the person entered at login.

  • Claude Code authentication failure — The Claude Code CLI shows an email mismatch error during the authentication flow.


How this happens

Ping Identity products allow granular attribute mapping at multiple levels (directory, IdP adapter, SP connector, application). SCIM and SSO can each traverse different paths through these layers, resulting in different email values reaching Claude:

Ping attribute

Typical value

Commonly used by

email (PingOne)

Recommended for both SCIM and SAML/OIDC

username (PingOne)

testuser1 or [email protected]

Default login identifier; may differ from email

IdP adapter attribute (PingFederate)

Varies by adapter type (LDAP, HTML Form, etc.)

PingFederate identity sources

LDAP mail attribute

Directory-sourced email in PingFederate

LDAP sAMAccountName or uid

May be employee ID or short username

Sometimes mapped to email by mistake

Custom population attributes

Custom fields defined per environment

Advanced PingOne configurations

Claude requires an exact string match between the SCIM-provisioned email and the SSO-asserted email.

PingFederate note: PingFederate's attribute contract system is especially complex—email can pass through multiple layers (LDAP → IdP adapter → adapter contract → SP connector → assertion). A mismatch at any layer will cause the wrong value to reach Claude. Trace the value end-to-end.


Diagnostic steps

Step 1 — Confirm the mismatch (PingOne)

  1. Check SCIM attribute mapping: In PingOne Admin, go to Connections → Applications → [Claude app] → Attribute Mappings. Find the attribute mapped to emails[primary].value or email. Note the PingOne user attribute used as the source.

  2. Check SSO attribute mapping: In the same app, go to the SAML or OIDC tab and find the attribute or claim mapped to email. Note its source attribute.

  3. If SCIM and SSO reference different PingOne attributes, you've confirmed the mismatch.

Step 1 (alternate) — Confirm the mismatch (PingFederate)

  1. In the PingFederate Admin console, locate the SP Connection for Claude.

  2. In Attribute Contract Fulfillment, find the email attribute and trace its source back to the IdP adapter or LDAP data store.

  3. Separately, check the SCIM provisioning connector or outbound provisioning channel for Claude and trace the source of the email attribute being sent.

  4. If the two traces lead to different directory attributes, you've confirmed the mismatch.

Step 2 — Identify the scope of the problem

  • If most or all provisioned people share the same email format mismatch, this is a systemic attribute mapping problem. The fix is in your IdP's SCIM attribute mapping.

  • If only one or two people are affected, the issue is likely specific to those accounts. Check their profile directly.

Step 3 — Check attribute values for a specific person

  1. PingOne: Go to Identities → Users → [User] and compare the Username and Email field values.

  2. PingFederate with LDAP: Check the person's LDAP record and compare mail, userPrincipalName, sAMAccountName, and any other attributes being used in your adapter mapping.


Resolution

PingOne — Align both mappings to the email attribute

  1. In Connections → Applications → [Claude app], open Attribute Mappings.

  2. For SCIM: Ensure emails[primary].value maps to PingOne's Email Address attribute.

  3. For SAML/OIDC: Ensure the email attribute or claim also maps to PingOne's Email Address attribute.

  4. Save changes.

PingFederate — Align attribute contract across all layers

  1. In the SP Connection for Claude, go to Attribute Contract Fulfillment.

  2. Find the email attribute. Ensure its source is the same LDAP or data store attribute used in your SCIM outbound provisioning channel.

  3. If using a custom IdP adapter, ensure the adapter's contract includes the canonical email attribute and that it's correctly mapped through to the SP connection.

  4. Update SCIM provisioning to use the same source attribute.

Trigger a full re-sync

Critical — Full sync required: An incremental sync will not update existing records after you change an attribute mapping. You must trigger a full restart of the provisioning cycle.

  1. PingOne: In the app's provisioning settings, trigger a full provisioning cycle. You may need to disable and re-enable provisioning to force a complete re-push.

  2. PingFederate: Trigger a full sync in your outbound provisioning channel. Check your provisioning logs to confirm the updated email values are being sent.

  3. Verify that updated email values appear in provisioning logs before asking people to retry login.


Post-fix cleanup

After correcting the attribute mapping and completing the full sync:

  • Rogue free accounts: If organization creation was not restricted before the fix, some people may have inadvertently created free personal Claude accounts. Contact our Support team to have these removed.

  • Ghost accounts (wrong-email seats): Contact our Support team to deprovision these.

  • Seat availability: If ghost accounts are occupying all contracted seats, new logins will fail. Contact our Support team.

  • Re-adding affected people: After ghost accounts are removed, people may need to be re-invited or re-provisioned.

  • Prevent future occurrences: Enable "Restrict organization creation" in your organization's Identity and access settings.


Verification

  1. Check a sample of provisioned people—confirm their email in the provisioning log matches the email format that SSO sends.

  2. Ask an affected person to clear browser cookies for claude.ai, then log in via SSO.

  3. Confirm people aren't creating free accounts.

  4. If Claude Code was affected, have the person re-run claude auth login --sso (or, for a Console organization, claude auth login --console --sso) and confirm the email matches their provisioned seat.


Common issues

Issue

Solution

PingOne username field used instead of email

Switch the SCIM mapping to PingOne's Email Address attribute.

PingFederate attribute mismatch across contract layers

Trace the email attribute end-to-end: LDAP source → IdP adapter → adapter contract → SP connector → assertion.

LDAP sAMAccountName or uid mapped as email source

Use the LDAP mail attribute instead.

Incremental provisioning sync doesn't update existing records

A full re-sync is required after changing attribute mappings.

Attribute contract updated in PingFederate but SCIM connector not updated

Both SP connection and outbound SCIM provisioning channel must be updated independently.

Emails updated in SCIM but person still can't log in

Check for rogue free orgs or ghost accounts. Clear browser cookies and retry.


When to contact Support

Contact our Support team with your organization's domain, the affected person's email, and screenshots of your attribute mappings when:

  • SCIM and SSO attributes appear identical but people still cannot access their seats.

  • You need confirmation of the email Claude recorded during SCIM provisioning for specific people.

  • You need help cleaning up ghost accounts or rogue free orgs.

  • People are hitting an out-of-seats error despite available contracted seats.

Did this answer your question?