Skip to main content

Google Workspace SSO setup

This guide helps you configure Claude to use Google Workspace as your identity provider for SSO and automated user provisioning. It applies to Team plans, Enterprise plans, and Console organizations.

Prerequisites

  • A Claude Team plan, Enterprise plan, or Console organization with a parent organization (see Important considerations before enabling SSO for Console parent org requirements)

  • Owner or Primary Owner role (Team and Enterprise) or Admin role (Console)

  • Google Workspace Super Admin access

  • Your domain verified in your organization's settings—see Set up single sign-on for the full setup path including domain verification

Where to find your configuration values

The ACS URL, Entity ID, and SCIM credentials referenced below are provided in the WorkOS setup flow within your organization's settings—not by contacting Support.

Start the SSO setup flow there and keep it open alongside the Google Admin console as you work through the steps below.


Step 1 — Add a custom SAML app in Google Admin

  1. In the Google Admin console, go to Apps → Web and mobile apps → Add app → Add custom SAML app.

  2. Name it "Claude" and click "Next."

  3. Download the IdP metadata XML. You'll upload this in the WorkOS setup flow when prompted.

  4. Click "Next."

Step 2 — Enter service provider details

  1. Enter the values from the WorkOS setup flow: ACS URL and Entity ID.

  2. Set Name ID format to EMAIL and Name ID to Basic Information > Primary email.

  3. Click "Next."

Step 3 — Configure attribute mapping

  1. In the Attribute mapping step, add: Google Directory attribute: Primary email → App attribute: email.

  2. Click "Finish."

Step 4 — Enable auto-provisioning (SCIM)

Note: SCIM provisioning is available on Enterprise plans and eligible Console organizations only. If you're on a Team plan, skip this step—you can use JIT provisioning instead. See Set up JIT or SCIM provisioning.

  1. In the app's settings, go to the Autoprovisioning section and click "Configure autoprovisioning" (may require enabling in Google Workspace admin settings).

  2. Enter the Endpoint URL and Access token from the WorkOS setup flow.

  3. Map the primaryEmail attribute to the Claude email field.

  4. Enable provisioning and save.

Critical: Both SAML and SCIM must use primaryEmail. If someone has aliases, ensure their primary Google email matches what SCIM sends. For troubleshooting, see Google Workspace SSO/SCIM email mismatch.

Step 5 — Assign the app to people or OUs

  1. In the app settings, click "User access."

  2. Enable the app for the relevant Organizational Units or groups.

  3. Click "Save."

Step 6 — Verify

  1. If you enabled SCIM, check that provisioned people appear in your organization's member list.

  2. Have a test user log in via SSO and confirm they land in your organization's workspace.


Change your email domain

When someone signs in with SSO, Google sends the email address from your Claude SAML app's email attribute, and that address determines which Claude account they land in. You can't change the email address on an existing Claude account, so if Google starts sending new addresses, users land in new, empty accounts.

To keep users on their existing accounts, set up Google to keep sending Claude their current addresses.

Important: This doesn't work with Google directory sync (SCIM), which always sends the primary email. If you use directory sync, keep the old domain as the primary email for Claude users and add the new domain as an alias.

  1. Verify your new domain in Claude, and keep your old domain verified.

  2. In Google Workspace, create a custom user attribute and fill it in for everyone assigned to the Claude app. Enter the email address on their Claude account, or their own address if they don't have an account yet. Anyone left blank may not be able to sign in.

  3. In your Claude SAML app, change both of these from Primary email to your custom attribute: the source of the email attribute (under Attribute mapping) and Name ID (under Service provider details). Both values need to stay the same for each user when their primary email changes.

  4. Change the primary email for two or three test users. Have them sign in with SSO and confirm their chats are there.

  5. Turn on Require SSO for both domains. Without it, users who sign in another way with their new address land in a new, empty account.

  6. Change the primary email for everyone else, and keep their old addresses as aliases. Claude still sends account emails, such as data export codes, to the old address.

Keep both settings in place, and fill in the attribute for each new user you assign to the app. For help with custom attributes, contact Google Workspace support.


Need help?

See Set up single sign-on for the full end-to-end flow including domain verification and choosing a provisioning approach. If you run into issues, contact our Support team with your organization's domain and a screenshot of your SAML configuration.

Did this answer your question?