# Okta SSO setup

This guide covers configuring SSO and SCIM provisioning for Claude with Okta as your identity provider. It applies to Team plans, Enterprise plans, and Console organizations.

## Prerequisites

- A Claude Team plan, Enterprise plan, or Console organization with a parent organization (see **[Important considerations before enabling SSO](https://support.claude.com/en/articles/10276682)** for Console parent org requirements)

- Owner or Primary Owner role (Team and Enterprise) or Admin role (Console)

- Okta administrator access

- Your domain verified in Claude's Identity and access settings—see **[Set up single sign-on](https://support.claude.com/en/articles/13132885)** for the full setup path including domain verification

## Where to find your configuration values

The ACS URL, Entity ID, and SCIM credentials referenced below are provided in the WorkOS setup flow within your Identity and access settings.

- **Team and Enterprise plans:** go to **[claude.ai/admin-settings/identity](https://claude.ai/admin-settings/identity)**

- **Console organizations:** go to **[platform.claude.com/settings/identity](https://platform.claude.com/settings/identity)**

Start the SSO setup flow there and keep it open alongside the Okta Admin console as you work through the steps below.

---

## Step 1 — Create the Okta application

1. In the Okta Admin console, go to **Applications → Applications → Create App Integration**.

2. For the SSO method, choose "SAML 2.0" (recommended) or "OIDC."

3. Name the app "Claude" and click "Next."

## Step 2 — Configure SAML

1. In the **Configure SAML** tab, enter: **Single sign-on URL (ACS URL)** from the WorkOS setup flow, **Audience URI (Entity ID)** from the WorkOS setup flow, **Name ID format:** EmailAddress, and **Application username:** Email.

2. Under **Attribute Statements**, add an attribute named email with value user.email.

  1. If you use group mappings (JIT or SCIM provisioning with **Enable group mappings** turned on), also add a Group Attribute Statement named "groups" with a filter that includes every Okta group you map to a Claude role or seat type. Without it, sign-ins arrive with no group information: users can’t be assigned a mapped role, and under JIT with group mappings, a user whose sign-in includes no mapped group is removed from the organization at their next login. See **[Set up JIT or SCIM provisioning](https://support.claude.com/en/articles/13133195-set-up-jit-or-scim-provisioning)**.

3. Download the **Identity Provider metadata** XML and upload it in the WorkOS setup flow when prompted.

## Step 3 — Enable SCIM provisioning

**Note:** SCIM provisioning is available on Enterprise plans and eligible Console organizations only. If you're on a Team plan, skip this step—you can use JIT provisioning instead. See **[Set up JIT or SCIM provisioning](https://support.claude.com/en/articles/13133195)**.

1. In the app, go to the **Provisioning** tab and click “Configure API Integration.”

2. Check **Enable API integration** and enter the SCIM Base URL and API Token from the WorkOS setup flow.

3. Click “Test API credentials” to verify, then save.

4. Under **To App**, enable **Create Users**, **Update User Attributes**, and **Deactivate Users**.

5. In **Attribute Mappings → To App**, confirm the email attribute maps to user.email — the same field as your SAML assertion.

**Important:** SCIM and SAML must use the same Okta field for email. A common issue is SCIM using user.login while SAML uses user.email. See **[Okta SSO/SCIM email mismatch](https://support.claude.com/en/articles/13917840)** if people can't log in after provisioning.

## Step 4 — Assign people or groups

1. In the **Assignments** tab, assign the people or Okta groups that should access Claude.

2. If you enable SCIM, Okta will automatically provision assigned people. If you're using JIT, people will be provisioned on their first SSO login.

## Step 5 — Verify

1. If you enabled SCIM, check provisioning logs to confirm people were successfully created in Claude.

2. Have a test user complete SSO and verify they land in your organization's workspace.

---

## Need help?

For the full end-to-end flow including domain verification and choosing a provisioning approach, see **[Set up single sign-on](https://support.claude.com/en/articles/13132885)**. If you run into issues, contact **[our Support team](https://support.claude.com/en/articles/9015913-how-to-get-support)** with your organization's domain and a screenshot of your Okta SAML configuration.