Skip to main content

OneLogin SSO setup

This guide walks through configuring SSO and SCIM for Claude with OneLogin as your identity provider. It applies to Team plans, Enterprise plans, and Console organizations.

Prerequisites

  • A Claude Team plan, Enterprise plan, or Console organization with a parent organization (see Important considerations before enabling SSO for Console parent org requirements)

  • Owner or Primary Owner role (Team and Enterprise) or Admin role (Console)

  • OneLogin Super User access

  • Your domain verified in your organization's settings—see Set up single sign-on for the full setup path including domain verification

Where to find your configuration values

The Audience (Entity ID), ACS URL, and SCIM credentials referenced below are provided in the WorkOS setup flow within your organization's settings—not by contacting Support.

Start the SSO setup flow there and keep it open alongside the OneLogin Admin portal as you work through the steps below.


Step 1 — Create a new application in OneLogin

  1. In the OneLogin Admin portal, go to Applications → Applications → Add App.

  2. Search for "SAML Custom Connector" and select "SAML Custom Connector (Advanced)."

  3. Name it "Claude" and click "Save."

Step 2 — Configure SAML settings

  1. In the Configuration tab, enter the values from the WorkOS setup flow: Audience (EntityID), ACS (Consumer) URL, and ACS URL Validator (regex or exact match of the ACS URL).

  2. Set SAML initiator to Service Provider.

  3. Set SAML nameID format to Email.

  4. In the SSO tab, download the Issuer URL metadata and upload it in the WorkOS setup flow when prompted.

Step 3 — Map attributes

  1. In the Parameters tab, add a field: Field name: email, Value: Email (OneLogin's Email field for the person).

  2. Ensure this same Email field is used for SCIM provisioning in the next step.

Step 4 — Enable SCIM provisioning

Note: SCIM provisioning is available on Enterprise plans and eligible Console organizations only. If you're on a Team plan, skip this step—you can use JIT provisioning instead. See Set up JIT or SCIM provisioning.

  1. In the Provisioning tab, enable Enable provisioning.

  2. Enter the SCIM Base URL and Bearer Token from the WorkOS setup flow.

  3. Enable Create user, Delete user, and Update user.

  4. In Entitlements, map the email attribute to the same OneLogin field as SAML.

  5. Click "Save."

Critical: SAML and SCIM must send the same email value. If people experience login failures after provisioning, see OneLogin SSO/SCIM email mismatch.

Step 5 — Assign people

In the Users tab, assign individual people or use Rules to automatically assign based on role or group.

Step 6 — Verify

  1. If you enabled SCIM, check the OneLogin provisioning activity log to confirm people were created in Claude.

  2. Have a test user complete SSO login and verify they land in your organization's workspace.


Need help?

See Set up single sign-on for the full end-to-end flow including domain verification and choosing a provisioning approach. If you run into issues, contact our Support team with your OneLogin domain and a screenshot of your SAML configuration.

Did this answer your question?