# Ping Identity SSO setup

This guide covers configuring Claude with PingOne or PingFederate as your identity provider. It applies to Team plans, Enterprise plans, and Console organizations.

## Prerequisites

- A Claude Team plan, Enterprise plan, or Console organization with a parent organization (see **[Important considerations before enabling SSO](https://support.claude.com/en/articles/10276682)** for Console parent org requirements)

- Owner or Primary Owner role (Team and Enterprise) or Admin role (Console)

- PingOne Environment Admin or PingFederate Admin access

- Your domain verified in Claude's Identity and access settings—see **[Set up single sign-on](https://support.claude.com/en/articles/13132885)** for the full setup path including domain verification

## Where to find your configuration values

The ACS URL, Entity ID, and SCIM credentials referenced below are provided in the WorkOS setup flow within your Identity and access settings—not by contacting Support.

- **Team and Enterprise plans:** go to **[claude.ai/admin-settings/identity](https://claude.ai/admin-settings/identity)**

- **Console organizations:** go to **[platform.claude.com/settings/identity](https://platform.claude.com/settings/identity)**

Start the SSO setup flow there and keep it open alongside your Ping admin console as you work through the steps below.

---

## PingOne setup

### Step 1 — Create an application connection

1. In the PingOne admin console, go to **Connections → Applications → + Add Application**.

2. Select "SAML Application."

3. Name it "Claude" and click "Configure."

### Step 2 — Configure SAML

1. Choose "Manually Enter" and provide the SP details from the WorkOS setup flow: **ACS URL** and **Entity ID**.

2. Download the PingOne **IdP metadata** and upload it in the WorkOS setup flow when prompted.

3. In **Attribute Mappings**, map `email` to the PingOne **Email Address** attribute.

### Step 3 — Enable SCIM provisioning

**Note:** SCIM provisioning is available on Enterprise plans and eligible Console organizations only. If you're on a Team plan, skip this step—you can use JIT provisioning instead. See **[Set up JIT or SCIM provisioning](https://support.claude.com/en/articles/13133195)**.

1. In the application settings, go to the **Provisioning** tab.

2. Enable **Outbound Provisioning** and enter the SCIM endpoint URL and access token from the WorkOS setup flow.

3. Map `emails[primary].value` to the PingOne **Email Address** attribute—the same attribute used in SAML.

**Critical:** Ensure SAML and SCIM use identical attribute sources. See **[Ping Identity SSO/SCIM email mismatch](https://support.claude.com/en/articles/13917875)** for troubleshooting.

### Step 4 — Assign population

1. Under **Populations**, assign the user population that should access Claude.

2. Enable the application and click "Save."

---

## PingFederate setup

PingFederate configurations vary significantly by version and deployment. The general approach is:

1. Create a new **SP Connection** using the SP metadata from the WorkOS setup flow.

2. Configure the **Attribute Contract** to include `email`.

3. Map the email attribute in the **Adapter Mapping** to the person's primary email field.

4. For SCIM (Enterprise plans and eligible Console organizations only), configure an outbound provisioning channel targeting the SCIM endpoint from the WorkOS setup flow.

Contact **[our Support team](https://support.claude.com/en/articles/9015913)** for PingFederate-specific guidance.

---

## Need help?

See **[Set up single sign-on](https://support.claude.com/en/articles/13132885)** for the full end-to-end flow including domain verification and choosing a provisioning approach. If you run into issues, contact **[our Support team](https://support.claude.com/en/articles/9015913)** with your Ping environment details.