Custom roles are available for Enterprise plan organizations. Owners, Primary Owners, and custom roles with the Identity & Access permission set to "Can manage" can go to Organization settings > Roles to manage custom roles.
What are custom roles?
Custom roles let you define which features your members can access. Each custom role contains a set of permissions that grant or restrict access to specific capabilities like chat, Claude Cowork, unified Claude, Claude Code, and web search, plus the connectors your organization has added, such as Slack or Google Drive.
Custom roles can also grant admin permissions, which give members access to specific administrative areas like billing, identity, or privacy without making them Owners. A custom role can also grant all of an Owner's admin permissions with the Owner access permission.
Custom roles work alongside groups. The typical workflow is: create custom roles, assign them to groups, and then set members' roles to “Custom” so their access is governed entirely by the custom roles assigned to their groups.
Note: Custom roles only affect members whose role is set to “Custom.” Members with the User, Admin, or Owner roles get their permissions from those roles directly, not from custom roles.
Note: With SCIM directory sync and group mappings enabled, each member’s role is owned by the sync. A member whose role was set to “Custom” before group mappings were enabled reverts to their mapped role on the next full sync unless they’re in an IdP group mapped to “Custom.” See Manage groups and group spend limits on Enterprise plans.
How feature access works
Feature access is determined by a four-level precedence chain, where the most restrictive level wins:
Platform-level overrides: Some features may be force-enabled or force-disabled for your organization by Anthropic as part of your contract. These can't be changed in organization settings.
Organization-level setting: An Owner or Primary Owner can toggle a feature on or off for the entire organization. If a feature is disabled at the organization level, no custom role can grant access to it.
Custom role permissions: If the feature is enabled at the organization level, the member's custom roles determine whether they can access it. If any of the member's custom roles grant the feature, they have it.
User-level setting: If the feature is granted at the role level, it's available unless the member has disabled it in their own settings.
The key takeaway: the organization-level toggle is a main switch. Custom roles are the per-member switches underneath it. A feature must be enabled at the organization level before custom roles can control who gets access.
Note: This precedence chain applies to capabilities. Admin permissions aren't gated by an organization-level toggle or a member's own settings. If a member's custom role grants an admin permission, they have that access.
Available capabilities
Each custom role can grant or restrict access to the following capabilities:
Capability | Description |
Chat | Access to chat on web, desktop, and mobile apps. |
Code execution and file creation | Ability to run code and create files in conversations. |
Memory | Ability to use memory across conversations. |
Web search | Ability to use web search in conversations. |
Share projects | Ability to share projects with other users, groups, or your organization. Turning this off doesn't change existing shares. The new version of projects (beta) can't be shared. |
Projects (beta) | Ability to use the new version of projects, where Claude coordinates work across threads. |
Public projects | Ability to share projects with everyone in your organization. |
Create skills | Ability to create or upload custom skills. |
Share skills and plugins with org members | Ability to share skills and plugins with specific people in your organization. |
Share skills with the full organization | Ability to share skills with everyone in your organization at once. |
Share skills and plugins with groups | Ability to share skills and plugins with a group in your organization. |
Skill and plugin security scanning | Ability to run a scan on skills and plugins when they’re uploaded to catch possible security concerns. |
Claude Code | Access to Claude Code. |
Claud Code cloud sessions | Ability to run Claude Code sessions in the cloud. When this is off, users also can't use Claude Code remote control or start fixes in Claude Security. |
Claude Code remote control | Ability to control Claude Code sessions running on their own computer from claude.ai/code or Claude Mobile. Requires Claude Code cloud sessions. |
Fast mode | Access to faster model options for Claude Code. |
Claude Code dynamic workflows* | Access to dynamic workflows in Claude Code, which let Claude run large engineering tasks—migrations, audits, codebase-wide bug hunts—from start to finish in a single session. These runs can last for hours and use more tokens than a typical session. |
Claude Security | Find and fix security vulnerabilities in your code with Claude. |
Artifacts | Ability to create and publish artifacts from Claude Code and Cowork, and share artifacts within your organization. Users without it can still open artifacts shared with them, comment on them, and change their data, up to Contributor access. They can't create, edit, publish, or share artifacts. |
Design | Ability to create designs with Claude Design in conversations and the Artifacts tab. Users without it can still open, comment on, and use designs shared with them. |
Docs | Ability to create docs with Claude Docs. Users without it can still open docs shared with them. |
Slides | Ability to create slide decks with Claude Slides. Users without it can still open decks shared with them. |
Design systems | Ability to create and edit design systems. |
Motion | Ability to make short motion pieces that play in place and export as video. |
Claude Design [standalone] | Access to standalone Claude Design at claude.ai/design. This doesn't control Claude Design in conversations and the Artifacts tab, which has its own capability, Design (under Artifacts). |
Cowork | Access to Claude Cowork. |
Cowork in the cloud | Lets members run Cowork tasks on Anthropic's infrastructure instead of their own computer, so tasks can keep running across desktop, web, and mobile. |
Chat and Cowork unified | Let members use the new unified Claude experience, which combines chat and Cowork. |
Claude Meetings (beta) | Let org members with this role add Claude to their meetings to take notes, create artifacts, and delegate tasks. |
Meetings with external guests | Let org members with this role add Claude to meetings with external guests. |
Claude in Chrome | Access to Claude in Chrome, the browser extension that lets Claude browse and act on web pages on the user's behalf. |
Computer access | Ability to access their computer’s files, apps, and browser from scheduled tasks, Claude on the web, or Claude Mobile. This also applies to chats in the new unified Claude experience that connect to a user’s computer. Sessions run from Claude Desktop on that computer aren’t affected. Claude Code remote control is a separate capability and isn’t affected. |
Computer use (beta) | Access to computer use in Chat and Cowork unified and in Claude Code (the Code tab in Claude Desktop, and the terminal on a Mac), which lets Claude see the screen and use the apps the user allows. This is rolling out to organizations gradually. |
Scheduled tasks (Was Routines) | Ability to create scheduled and webhook-triggered routines that run Claude Code autonomously in the cloud. Turning this off also turns off scheduled tasks for Cowork in the cloud and scheduled routines in the new unified Claude experience. |
*Claude Code dynamic workflows are on for your whole organization by default. Because a single run can last for hours and use more tokens than a typical session, decide which roles should have access. For members on custom roles, this capability follows the additive model like any other—a role must grant it for those members to use it. To restrict a specific group, leave this capability off in their role.
This can be disabled organization-wide via managed-settings.json by adding "disableWorkflows": true to your managed settings.
An owner can turn it off across your entire organization by going to Organization settings > Claude Code and toggling Workflows off.
Note: If your organization has a deprecation date for the separate chat and Cowork experience, Cowork, Cowork in the cloud, and Chat and Cowork unified will no longer be separate role capabilities after that date. Custom role members with Chat in any of their roles will have unified Claude, including its agentic capabilities, even if Chat and Cowork unified or Code execution and file creation was turned off. To keep a member off unified Claude after that date, remove Chat from all their custom roles, which removes their chat access entirely. You can still use custom roles to limit connectors, scheduled tasks, Computer access, and Claude in Chrome. Find your date in the email sent to your organization's admins.
Custom roles also govern admin permissions, connectors, and model access, which are configured on separate Permissions, Connectors, and Models tabs in the role editor. See Admin permissions, Connector permissions, and Model access below.
Note: Chat is enabled by default for all custom roles, including ones created before this capability was added. If you want to restrict chat for a specific role, toggle it off when editing the role.
Custom roles that already granted Claude Code have Claude Code cloud sessions and Claude Code remote control turned on, so users' access doesn't change. To restrict either one, turn it off under Claude Code on the role's Capabilities tab.
If Computer access or Routines is on for your organization, custom roles that include Chat, Claude Code, Cowork, Chat and Cowork unified, or Claude in Chrome have that capability turned on, so users’ access doesn’t change. Roles set to “All capabilities” or “All generally available” include both automatically. To restrict either one, turn it off under Remote sessions on the role’s Capabilities tab.
Grant all capabilities at once
Instead of toggling capabilities individually, you can grant a role every capability. When creating or editing a role, choose an option on the Capabilities tab for Capability access:
All capabilities: Grants the role every capability, including capabilities in beta and research preview.
All generally available: Grants the role every generally available capability.
Roles set to either option pick up new capabilities automatically as they launch. Roles set to “Only selected” only include the capabilities you select. Roles set to “All capabilities” include computer use. Roles set to “All generally available” don't include it, unless they're left selected when you turn computer use on.
Create a custom role
Navigate to Organization settings > Roles.
Click “Add role.”
Enter a name for the role (for example, “Developer,” “Standard Access,” or “Restricted”).
Select the groups you want to assign to the role.
Toggle each capability on or off to define what this role grants, or choose "All capabilities" or "All generally available" to grant every capability at once.
Configure permissions. You can choose No access, Can view, and Can manage for each admin setting.
Configure connectors. You can choose Always allow, Always ask (previously Needs approval), or Blocked for all connectors, or customize per connector or connector tool.
Configure models. Select which models this role can use, optionally set a maximum effort level per model, and optionally choose a default model and default effort level for the role.
Click “Save role.”
Edit a custom role
Navigate to Organization settings > Roles.
Click the role you want to edit.
Update the name and groups, or toggle capabilities, permissions, connectors, and models as needed.
Click “Save role” to save your changes.
Role changes may take up to 15 minutes to take effect, and members may need to refresh their browser. All members in groups assigned to this role are affected.
Delete a custom role
Click the menu button on any custom role and select “Delete role.” Deleting a role removes its permissions from all groups it was assigned to. Members in those groups lose the permissions the role granted, unless another role in their chain also grants them.
Assign groups to custom roles
Custom roles are assigned to groups, not directly to individual members. To assign a group to a role:
Navigate to Organization settings > Roles.
Click the role you want to assign.
In the groups selector, select one or more groups.
Click "Save role."
You can also assign custom roles when creating or editing a group in Organization settings > Groups. See Manage groups and group spend limits on Enterprise plans.
How permissions combine across multiple roles
If a member belongs to multiple groups with different custom roles, their permissions are additive—they get the union of all permissions from all roles in their chain. If any role grants a feature, the member has access to it.
This means you can't use one role to remove a permission granted by another role. This is by design — it enables a layered approach where a base role covers common features and additional roles layer on specific capabilities and admin permissions. Mobile app restrictions work differently: if any of a member's custom roles restricts mobile apps, that restriction applies. Learn more about restricting access to Claude Mobile apps.
Example: A member is in two groups. The "All Users" group is assigned a "Standard Access" role with web search and memory. The "Engineering" group is assigned a "Developer" role with Cowork and Claude Code. The member gets all four: web search, memory, Cowork, and Claude Code.
See a member or group's effective role
When a member belongs to several groups whose roles grant different capabilities, it can be hard to tell what they can actually do. The "View effective role" option shows the combined result: every capability, admin permission, and connector the member has, with the role that grants each one.
Navigate to Organization settings > Members (or Organization settings > Groups).
Find the member or group and open the "⋮" menu on the right side of their row.
Select "View effective role."
The modal lists the member's assigned roles and three tabs:
Capabilities: each capability with a "Granted by [role name]" label showing which role turned it on.
Permissions: each admin permission area with its effective level (No access, Can view, or Can manage) and which role grants it.
Connectors: each connector's effective permission level and which role grants it.
This view is read-only. To change what a member can do, edit the roles assigned to their groups.
Note: "View effective role" appears only for members whose role is set to "Custom" and who have at least one custom role assigned through a group. Members with a built-in role (User, Admin, Owner, or Primary Owner) get their permissions from that role directly, so there's nothing to compute.
Admin permissions
Custom roles can grant admin permissions in addition to capabilities and connector permissions. Admin permissions give members access to specific administrative areas, like billing or privacy, without making them Owners. You can configure admin permissions in the Permissions tab of the role editor.
Note: Admin permissions only apply to members whose role is set to "Custom." Members with the User, Admin, Owner, or Primary Owner roles keep the access those roles grant.
Admin permission levels
On the Permissions tab, you set each permission area to one of three levels:
No access: The member doesn't see this area in their organization settings.
Can view: View grants read-only access. The member sees the same pages and settings as someone who can manage that area, but every control is disabled or shown as read-only. Use this permission level for compliance reviewers, finance auditors, security teams, or anyone who needs to see the configuration without changing it.
Can manage: Manage grants full read and write access to the area and includes view access.
Within an area, you grant all of View or all of Manage. You can't grant or restrict individual pages or settings.
Available admin permissions
There are eight admin permission areas:
Area | View | Manage |
Identity & Access | SSO and SAML configuration, verified domains, domain memberships, IP allowlist, session settings, group definitions, role definitions, and provisioning settings | Edit SSO, manage domains, edit the IP allowlist, edit session settings, create and edit groups and roles, and configure provisioning |
Billing | Plan details, seat counts, invoices, billing addresses, and usage spend | Change seats, update payment methods, edit billing addresses, and configure spend limits and extra usage |
Analytics | Usage analytics, Claude Code analytics, feature adoption metrics, and surveys (create and view) | Not available |
Privacy | Data retention settings, export configuration, sharing settings, geolocation settings, US-only inference setting, and encryption-key status | Edit retention periods, run data exports, change sharing settings, and configure geolocation, US-only inference, and encryption |
User Management | Not available | Invite members, change member roles, remove members, and manage pending invitations |
Libraries | Organization plugins and skills, marketplaces, publish requests, and connectors | Add, edit, and remove organization-shared skills, plugins, and connectors. Also includes directory management. |
Directory management | Not available | Submit and manage directory listings, and view observability for listings your organization has published |
Claude Design Admin | Not available | Publish design systems, set the organization's default design system, and delete design systems |
Note: A role with Identity & Access set to "Can manage" can create and edit groups and roles, including its own role definition, and can turn on Owner access. Members with this permission can expand their own access, so reserve it for trusted security and IT administrators.
Owner access (beta)
The Owner access permission gives a custom role all the admin permissions of an Owner. Owners get their permissions from the Owner role directly and skip custom roles, so until now you had to choose between making someone an Owner and managing their access with custom roles. With Owner access, a user can have full admin access while their capabilities, connectors, and models are still governed by the custom roles assigned to their groups.
Owners, Primary Owners, and custom roles with Identity & Access set to "Can manage" can turn on Owner access. It matches the Owner role, not the Primary Owner role.
To give a role Owner access:
Navigate to Organization settings > Roles.
Open the role you want to edit, or click "Add role" to create one.
On the Permissions tab, turn on Owner access.
Click "Save role."
Owner access applies only to users whose role is set to "Custom" and who are in a group assigned to the role. Changing an Owner's role to "Custom" removes their built-in Owner access, so add them to the group before you change their role. If roles come from directory sync with group mappings, map the user's identity provider group to "Custom" rather than Owner.
Available organization settings pages for each permission
Organization settings page | Required permission | Notes |
Billing | Billing (View or Manage) | Plan, seats, addresses, and invoices |
Usage | Billing (View or Manage) | Spend limits, credits, and extra usage |
Members | User Management (Manage) | No view-only mode |
Groups | Identity & Access (View or Manage) |
|
Roles | Identity & Access (View or Manage) |
|
Models | Identity & Access (View or Manage) | Default model and model access |
Organization and access (partial) | Identity & Access (View or Manage) | Unlocks single sign-on (SSO/SAML, group mappings, provisioning), verified domains and domain memberships, IP allowlist, session settings, restrict organization creation, and organization merger requests. Other sections on this page, like the organization name, default capability settings, and the organization-wide system prompt, still require the Owner role |
Data and privacy | Privacy (View or Manage) |
|
Analytics | Analytics (View) | Reached through Analytics in the user menu, not organization settings |
Plugins & skills | Libraries (View or Manage) | With View, the page is read-only: no Add menu, no availability settings, and no approving or denying publish requests |
Projects | Owner access (Manage) | Turn the new version of projects on or off, and choose which roles can use it. Admins and custom roles that can manage members see this page as read-only. |
Connectors | Libraries (View or Manage) |
|
Directory | Directory management (Manage) |
|
Claude Meetings (beta) | Owner access (Manage) | The built-in Admin role can't open this page. |
What admin permissions don't cover
The following remain available only to Owners and Primary Owners, even for members with admin permissions:
Managing Owners and Admins. Admin permissions can't grant or revoke the Owner, Admin, or Primary Owner built-in roles. Only Owners can manage other Owners.
API keys and workspaces. API key management, workspace settings, and Claude Console administration aren't covered by admin permissions.
Compliance and security keys. Compliance API settings and security-key administration remain Owner-only.
Sensitivity labels. Connecting a Microsoft Entra tenant and choosing labels to block remain Owner-only. The Privacy permission doesn't cover them.
Organization-level capability settings. Which capabilities are enabled at the organization level is governed separately and isn't part of admin permissions.
What members see when admin permissions are restricted
If a member doesn’t have access to a specific admin permission, the section doesn't appear in their organization settings. Only sections their permissions cover are shown.
Connector permissions
Custom roles also control which connectors, and which tools on those connectors, a role can use. Where capabilities cover Claude’s built-in features, connector permissions cover the apps and services you’ve connected to your organization, such as Slack, Google Drive, or Jira. You set them on the Connectors tab of the role editor, next to the Capabilities and Permissions tabs.
Note: Connector permissions apply only to members whose role is set to “Custom.” Members with the User, Admin, or Owner roles see every connector enabled for your organization, subject to your organization-wide tool policies per connector. Owners and Admins always see every connector so they can configure it, regardless of any role’s connector permissions.
Permission levels
On the Connectors tab, you set all connectors, each connector, or each tool on a connector, to one of three levels:
Always allow: Every tool on the connector is available, and members can set their own approval to “Always allow” to skip the per-call confirmation.
Always ask: Every tool is available, but members confirm each call. The “Always allow” option is removed from their personal approval menu for these tools. Scheduled tasks in the cloud may wait for approval or finish without tools on Always ask. Scheduled tasks on a member's computer, other than Claude Code routines, do the same once Claude Desktop is up to date.
Blocked: The connector or tool is hidden. Claude can’t see it or call it.
A connector can also be set to Custom, which lets you set each of its tools individually. For the full setup, see Set up role-based permissions on Enterprise plans.
How connector access is determined
A connector or tool passes through several layers before a member can use it, evaluated in this order:
Role grant. Each connector or tool on a role is set to “Always allow,” “Always ask,” or “Blocked.”
Across the member’s roles. If a member’s groups give them more than one role, the most permissive grant for each tool applies. Connector permissions are additive across roles, the same as capabilities.
Organization-wide tool policy. The per-tool policy you set under Organization settings > Connectors per connector is the ceiling. For each tool, Claude compares the member’s role grant to this policy and applies the stricter of the two. Role grants narrow access within the policy; they can’t widen past it. Learn more about setting tool access in Use connectors to extend Claude’s capabilities.
The member’s own setting. The result of the steps above is the member’s effective ceiling. It limits the options in their personal per-tool approval menu (“Always allow,” “Needs approval,” or “Blocked,” plus “Always ask” if that option is available). A ceiling of “Always ask” removes “Always allow” and that option. A ceiling of “Blocked” grays the tool out.
For members using Claude Code, one more layer applies: Managed Settings policies and connector permissions compose by most-restrictive. A tool is callable without a prompt only when both allow it. For more information, see Claude Code settings.
For members using Claude Cowork, write-capable connector tools pass through one more gate. See Cowork approval setting for write tools below.
This table shows how the organization-wide tool policy and a member’s role grant combine:
Organization-wide tool policy | Highest role grant across the member’s roles | Effective ceiling | Member’s personal options |
Always allow | Always allow | Always allow | Always allow, Needs approval, Blocked, and Always ask if available |
Always allow | Always ask | Always ask | Needs approval, Blocked |
Always allow | Blocked | Blocked | Tool grayed out |
Always ask | Always allow | Always ask | Needs approval, Blocked |
Always ask | Blocked | Blocked | Tool grayed out |
Blocked | Any | Blocked | Tool grayed out |
Cowork approval setting for write tools
Claude Cowork has a separate organization setting, Allow "Always allow" for connector tools, that gates write-capable connector tools. It's off by default, and custom role grants can't override it: even when the organization-wide tool policy and every role grant are set to "Always allow," members approve these tools per task in Cowork until the setting is turned on. Learn more about connector tool approvals in Cowork.
Where connector permissions apply
Connector permissions are enforced on Anthropic’s servers, so they apply across every Claude surface that routes connector traffic through Anthropic:
Surface | Coverage |
Claude on web and desktop | Full enforcement. Blocked connectors are hidden, blocked tools are grayed out, and the personal approval menu is limited to what the ceiling allows. |
Claude Mobile (iOS and Android) | Enforced. Blocked tools are stripped from Claude’s view and calls to them are rejected. A blocked tool may still look active in mobile connector settings until interface updates ship, but it can’t be used. |
Claude Cowork (cloud and desktop) | Same as web. |
Claude Code | Enforced. Blocked tools are rejected and appear as disabled. See Claude Code settings. |
Connector permissions govern connectors your organization has added under Organization settings > Connectors. They don’t govern connectors a member runs locally on their own machine, and they don’t govern Claude Cowork when it’s deployed on a third-party platform. For third-party Cowork deployments, use MDM instead. See Cowork on 3P: MCP, plugins, skills, and hooks.
What members see when a connector is restricted
Restriction | What the member sees |
A connector is blocked for their role | The connector doesn’t appear in their connector menu. |
A tool is blocked on a visible connector | The tool is grayed out in their connector settings, with the message “This tool is not enabled for your role. Contact your administrator.” |
A tool is capped at “Always ask” | The tool works and shows a lock icon. The personal approval menu offers only “Needs approval” and “Blocked,” and Claude asks before each call in chats and in tasks the member starts. |
The Cowork “Allow “Always allow” for connector tools” setting is off | In Cowork, write-capable tools work, but "Allow for all tasks" is grayed out and members approve each task. |
Connector permissions can’t load briefly | A banner reports that connectors couldn’t load, with a retry. No blocked tool ever reaches the connected service. Access fails toward denying, never toward granting. |
Members can’t tell which layer restricted a tool. The message is the same whether the limit comes from the organization-wide tool policy, a role grant, or both. To find the source, compare the organization-wide policy with the member’s role grants.
Model access
Custom roles also control which Claude models a role can use and the maximum effort level members can select on each one. You set these on the Models tab of the role editor, alongside the role's default model and default effort level.
The organization-level model setting is the ceiling. A role can't grant a model that's disabled at the organization level. Across a member's roles, model access is additive and effort limits take the highest cap any role allows. Haiku models are always available and can't be disabled.
For setup steps and what members see, see Manage model access for your organization. For default model behavior, see Set a default model for your organization.
What members see when capability access is restricted
When a capability is restricted, here’s what members see. For connector and tool restrictions, see Connector permissions above.
Reason | What the member sees |
Feature is disabled at the organization level | The feature appears greyed out or hidden, with the message "This feature is disabled for your organization." |
Member's roles don't grant the feature | The feature appears greyed out or hidden, with the message "Contact your admin to request access to this feature." |
Member's roles don't grant any product access | The member lands on their settings page when they sign in, with no products available to use. |
