Custom roles are available for Enterprise plan organizations. Owners, Primary Owners, and custom roles with the Identity & Access permission set to "Can manage" can go to Organization settings > Roles to manage custom roles.
What are custom roles?
Custom roles let you define which features your members can access. Each custom role contains a set of permissions that grant or restrict access to specific capabilities like chat, Claude Cowork, unified Claude, Claude Code, and web search, plus the connectors your organization has added, such as Slack or Google Drive.
Custom roles can also grant admin permissions, which give members access to specific administrative areas like billing, identity, or privacy without making them Owners. A custom role can also grant all of an Owner's admin permissions with the Owner access permission.
Custom roles work alongside groups. The typical workflow is: create custom roles, assign them to groups, and then set members' roles to “Custom” so their access is governed entirely by the custom roles assigned to their groups.
Note: Custom roles only affect members whose role is set to “Custom.” Members with the User, Admin, or Owner roles get their permissions from those roles directly, not from custom roles.
Note: With SCIM directory sync and group mappings enabled, each member’s role is owned by the sync. A member whose role was set to “Custom” before group mappings were enabled reverts to their mapped role on the next full sync unless they’re in an IdP group mapped to “Custom.” See Manage groups and group spend limits on Enterprise plans.
How feature access works
Feature access is determined by a four-level precedence chain, where the most restrictive level wins:
Platform-level overrides: Some features may be force-enabled or force-disabled for your organization by Anthropic as part of your contract. These can't be changed in organization settings.
Organization-level setting: An Owner or Primary Owner can toggle a feature on or off for the entire organization. If a feature is disabled at the organization level, no custom role can grant access to it.
Custom role permissions: If the feature is enabled at the organization level, the member's custom roles determine whether they can access it. If any of the member's custom roles grant the feature, they have it.
User-level setting: If the feature is granted at the role level, it's available unless the member has disabled it in their own settings.
The key takeaway: the organization-level toggle is a main switch. Custom roles are the per-member switches underneath it. A feature must be enabled at the organization level before custom roles can control who gets access.
Note: This precedence chain applies to capabilities. Admin permissions aren't gated by an organization-level toggle or a member's own settings. If a member's custom role grants an admin permission, they have that access.
Available capabilities
Each custom role can grant or restrict access to the following capabilities:
Capability | Description |
Chat | Access to chat on web, desktop, and mobile apps. |
Code execution and file creation | Ability to run code and create files in conversations. |
Memory | Ability to use memory across conversations. |
Web search | Ability to use web search in conversations. |
Share projects | Ability to share projects with other users, groups, or your organization. Turning this off doesn't change existing shares. The new version of projects (beta) can't be shared. |
Projects (beta) | Ability to use the new version of projects, where Claude coordinates work across threads. |
Public projects | Ability to share projects with everyone in your organization. |
Create skills | Ability to create or upload custom skills. |
Share skills and plugins with org members | Ability to share skills and plugins with specific people in your organization. |
Share skills with the full organization | Ability to share skills with everyone in your organization at once. |
Share skills and plugins with groups | Ability to share skills and plugins with a group in your organization. |
Skill and plugin security scanning | Ability to run a scan on skills and plugins when they’re uploaded to catch possible security concerns. |
Claude Code | Access to Claude Code. |
Claude Code cloud sessions | Ability to run Claude Code sessions in the cloud. When this is off, users also can't use Claude Code remote control or start fixes in Claude Security. |
Claude Code remote control | Ability to control Claude Code sessions running on their own computer from claude.ai/code or Claude Mobile. Requires Claude Code cloud sessions. |
Fast mode | Access to faster model options for Claude Code. |
Claude Code dynamic workflows* | Access to dynamic workflows in Claude Code, which let Claude run large engineering tasks—migrations, audits, codebase-wide bug hunts—from start to finish in a single session. These runs can last for hours and use more tokens than a typical session. |
Claude Security | Find and fix security vulnerabilities in your code with Claude. |
Artifacts | Ability to create and publish artifacts from Claude Code and Cowork, and share artifacts within your organization. Users without it can still open artifacts shared with them, comment on them, and change their data, up to Contributor access. They can't create, edit, publish, or share artifacts. |
Design | Ability to create designs with Claude Design in conversations and the Artifacts tab. Users without it can still open, comment on, and use designs shared with them. |
Docs | Ability to create docs with Claude Docs. Users without it can still open docs shared with them. |
Slides | Ability to create slide decks with Claude Slides. Users without it can still open decks shared with them. |
Organization artifacts in Explore (beta) | Ability to browse artifacts shared across your organization on Explore. Requires Artifacts. Users without this capability can still open artifacts shared with them by link. |
Design systems | Ability to create and edit design systems. |
Motion | Ability to make short motion pieces that play in place and export as video. |
Claude Design [standalone] | Ability to move or download projects from the standalone version of Claude Design, which closed on December 14, 2026. This doesn't control Claude Design in conversations and the Artifacts tab, which has its own capability, Design (under Artifacts). |
Cowork | Access to Claude Cowork. |
Cowork in the cloud | Lets members run Cowork tasks on Anthropic's infrastructure instead of their own computer, so tasks can keep running across desktop, web, and mobile. |
Chat and Cowork unified | Let members use the new unified Claude experience, which combines chat and Cowork. |
Claude Meetings (beta) | Let org members with this role add Claude to their meetings to take notes, create artifacts, and delegate tasks. |
Meetings with external guests | Let org members with this role add Claude to meetings with external guests. |
Claude in Chrome | Access to Claude in Chrome, the browser extension that lets Claude browse and act on web pages on the user's behalf. |
CAPTCHAs and other human checks | Ability to let Claude try a CAPTCHA or another check that the user is human in the built-in browser and Claude in Chrome. Claude asks the user for permission first. |
Computer access | Ability to access their computer’s files, apps, and browser from scheduled tasks, Claude on the web, or Claude Mobile. This also applies to chats in the new unified Claude experience that connect to a user’s computer. Sessions run from Claude Desktop on that computer aren’t affected. Claude Code remote control is a separate capability and isn’t affected. |
Computer use (beta) | Access to computer use in Chat and Cowork unified, in Claude Code (the Code tab in Claude Desktop, and the terminal on a Mac), and in Claude Duet for Mac, which lets Claude see the screen and use the apps the user allows. This is rolling out to organizations gradually. |
Scheduled tasks (Was Routines) | Ability to create scheduled and webhook-triggered routines that run Claude Code autonomously in the cloud. Turning this off also turns off scheduled tasks for Cowork in the cloud and scheduled routines in the new unified Claude experience. |
*Claude Code dynamic workflows are on for your whole organization by default. Because a single run can last for hours and use more tokens than a typical session, decide which roles should have access. For members on custom roles, this capability follows the additive model like any other—a role must grant it for those members to use it. To restrict a specific group, leave this capability off in their role.
This can be disabled organization-wide via managed-settings.json by adding "disableWorkflows": true to your managed settings.
An owner can turn it off across your entire organization by going to Organization settings > Claude Code and toggling Workflows off.
Note: If your organization has a deprecation date for the separate chat and Cowork experience, Cowork, Cowork in the cloud, and Chat and Cowork unified will no longer be separate role capabilities after that date. Custom role members with Chat in any of their roles will have unified Claude, including its agentic capabilities, even if Chat and Cowork unified or Code execution and file creation was turned off. To keep a member off unified Claude after that date, remove Chat from all their custom roles, which removes their chat access entirely. You can still use custom roles to limit connectors, scheduled tasks, Computer access, and Claude in Chrome. Find your date in the email sent to your organization's admins.
Custom roles also govern admin permissions, connectors, and model access, which are configured on separate Permissions, Connectors, and Models tabs in the role editor. See Admin permissions, Connector permissions, and Model access below.
Note: Chat is enabled by default for all custom roles, including ones created before this capability was added. If you want to restrict chat for a specific role, toggle it off when editing the role.
Custom roles that already granted Claude Code have Claude Code cloud sessions and Claude Code remote control turned on, so users' access doesn't change. To restrict either one, turn it off under Claude Code on the role's Capabilities tab.
If Computer access or Routines is on for your organization, custom roles that include Chat, Claude Code, Cowork, Chat and Cowork unified, or Claude in Chrome have that capability turned on, so users’ access doesn’t change. Roles set to “All capabilities” or “All generally available” include both automatically. To restrict either one, turn it off under Remote sessions on the role’s Capabilities tab.
Grant all capabilities at once
Instead of toggling capabilities individually, you can grant a role every capability. When creating or editing a role, choose an option on the Capabilities tab for Capability access:
All capabilities: Grants the role every capability, including capabilities in beta and research preview.
All generally available: Grants the role every generally available capability.
Roles set to either option pick up new capabilities automatically as they launch. Roles set to “Only selected” only include the capabilities you select. Roles set to “All capabilities” include computer use. Roles set to “All generally available” don't include it, unless they're left selected when you turn computer use on.
Create a custom role
Navigate to Organization settings > Roles.
Click “Add role.”
Enter a name for the role (for example, “Developer,” “Standard Access,” or “Restricted”).
Select the groups you want to assign to the role.
Toggle each capability on or off to define what this role grants, or choose "All capabilities" or "All generally available" to grant every capability at once.
Configure permissions. You can choose No access, Can view, and Can manage for each admin setting.
Configure connectors. You can choose Always allow, Always ask (previously Needs approval), or Blocked for all connectors, or customize per connector or connector tool.
Configure models. Select which models this role can use, optionally set a maximum effort level per model, and optionally choose a default model and default effort level for the role.
Click “Save role.”
Edit a custom role
Navigate to Organization settings > Roles.
Click the role you want to edit.
Update the name and groups, or toggle capabilities, permissions, connectors, and models as needed.
Click “Save role” to save your changes.
Role changes may take up to 15 minutes to take effect, and members may need to refresh their browser. All members in groups assigned to this role are affected.
Delete a custom role
Click the menu button on any custom role and select “Delete role.” Deleting a role removes its permissions from all groups it was assigned to. Members in those groups lose the permissions the role granted, unless another role in their chain also grants them.
Assign groups to custom roles
Custom roles are assigned to groups, not directly to individual members. To assign a group to a role:
Navigate to Organization settings > Roles.
Click the role you want to assign.
In the groups selector, select one or more groups.
Click "Save role."
You can also assign custom roles when creating or editing a group in Organization settings > Groups. See Manage groups and group spend limits on Enterprise plans.
How permissions combine across multiple roles
If a member belongs to multiple groups with different custom roles, their permissions are additive—they get the union of all permissions from all roles in their chain. If any role grants a feature, the member has access to it.
This means you can't use one role to remove a permission granted by another role. This is by design — it enables a layered approach where a base role covers common features and additional roles layer on specific capabilities and admin permissions. Mobile app restrictions work differently: if any of a member's custom roles restricts mobile apps, that restriction applies. Learn more about restricting access to Claude Mobile apps.
Example: A member is in two groups. The "All Users" group is assigned a "Standard Access" role with web search and memory. The "Engineering" group is assigned a "Developer" role with Cowork and Claude Code. The member gets all four: web search, memory, Cowork, and Claude Code.
See a member or group's effective role
When a member belongs to several groups whose roles grant different capabilities, it can be hard to tell what they can actually do. The "View effective role" option shows the combined result: every capability, admin permission, and connector the member has, with the role that grants each one.
Navigate to Organization settings > Members (or Organization settings > Groups).
Find the member or group and open the "⋮" menu on the right side of their row.
Select "View effective role."
The modal lists the member's assigned roles and three tabs:
Capabilities: each capability with a "Granted by [role name]" label showing which role turned it on.
Permissions: each admin permission area with its effective level (No access, Can view, or Can manage) and which role grants it.
Connectors: each connector's effective permission level and which role grants it.
This view is read-only. To change what a member can do, edit the roles assigned to their groups.
Note: "View effective role" appears only for members whose role is set to "Custom" and who have at least one custom role assigned through a group. Members with a built-in role (User, Admin, Owner, or Primary Owner) get their permissions from that role directly, so there's nothing to compute.
Admin permissions
Custom roles can grant admin permissions in addition to capabilities and connector permissions. Admin permissions give members access to specific administrative areas, like billing or privacy, without making them Owners. You can configure admin permissions in the Permissions tab of the role editor.
Note: Admin permissions only apply to members whose role is set to "Custom." Members with the User, Admin, Owner, or Primary Owner roles keep the access those roles grant.
Admin permission levels
On the Permissions tab, you set each permission area to one of three levels:
No access: The member doesn't see this area in their organization settings.
Can view: View grants read-only access. The member sees the same pages and settings as someone who can manage that area, but every control is disabled or shown as read-only. Use this permission level for compliance reviewers, finance auditors, security teams, or anyone who needs to see the configuration without changing it.
Analytics is an exception: It has no "Can manage" level, and "Can view" isn't read-only.
Where surveys are available, the member can create, close, and delete surveys, and export responses with each respondent's email.
Where smart reports are turned on, the member can also create, share, and delete them.
Where Smart Reports MCP (beta) is turned on, the member can also ask Claude about usage and spend across the whole organization and, if an owner allows it, about individual sessions. To break down answers by group, the role also needs permission to view Identity & Access.
Can manage: Manage grants full read and write access to the area and includes view access.
Within an area, you grant all of View or all of Manage. You can't grant or restrict individual pages or settings.
Available admin permissions
These are the admin permission areas:
Area | View | Manage |
Identity & Access | SSO and SAML configuration, verified domains, domain memberships, IP allowlist, session settings, group definitions, role definitions, and provisioning settings | Edit SSO, manage domains, edit the IP allowlist, edit session settings, create and edit groups and roles, and configure provisioning |
Billing | Plan details, seat counts, invoices, billing addresses, and usage spend | Change seats, update payment methods, edit billing addresses, and configure spend limits and extra usage |
Analytics | Usage analytics, Claude Code analytics, feature adoption metrics, and surveys (create and view) | Not available |
Privacy | Data retention settings, export configuration, sharing settings, geolocation settings, and US-only inference setting | Edit retention periods, run data exports, change sharing settings, and configure geolocation and US-only inference |
User Management | The Members page, read-only | Invite members, change member roles, remove members, and manage pending invitations |
Libraries | Organization plugins and skills, marketplaces, publish requests, and connectors | Add, edit, and remove organization-shared skills, plugins, and connectors. Also includes directory management. |
Directory management | Not available | Submit and manage directory listings, and view observability for listings your organization has published |
Note: A role with Identity & Access set to "Can manage" can create and edit groups and roles, including its own role definition, and can turn on Owner access. Members with this permission can expand their own access, so reserve it for trusted security and IT administrators.
Owner access (beta)
The Owner access permission gives a custom role all the admin permissions of an Owner. Owners get their permissions from the Owner role directly and skip custom roles, so until now you had to choose between making someone an Owner and managing their access with custom roles. With Owner access, a user can have full admin access while their capabilities, connectors, and models are still governed by the custom roles assigned to their groups.
Owners, Primary Owners, and custom roles with Identity & Access set to "Can manage" can turn on Owner access. It matches the Owner role, not the Primary Owner role.
To give a role Owner access:
Navigate to Organization settings > Roles.
Open the role you want to edit, or click "Add role" to create one.
On the Permissions tab, turn on Owner access.
Click "Save role."
Owner access applies only to users whose role is set to "Custom" and who are in a group assigned to the role. Changing an Owner's role to "Custom" removes their built-in Owner access, so add them to the group before you change their role. If roles come from directory sync with group mappings, map the user's identity provider group to "Custom" rather than Owner.
Available organization settings pages for each permission
Organization settings page | Required permission | Notes |
Billing | Billing (View or Manage) | Plan, seats, addresses, and invoices |
Usage | Billing (View or Manage) | Spend limits, credits, and extra usage |
Members | User Management (View or Manage) | With View, the page is read-only: no adding, editing, or removing members |
Groups | Identity & Access (View or Manage) |
|
Roles | Identity & Access (View or Manage) |
|
Models | Identity & Access (View or Manage) | Default model and model access |
Organization and access (partial) | Identity & Access (View or Manage) | Unlocks single sign-on (SSO/SAML, group mappings, provisioning), verified domains and domain memberships, IP allowlist, session settings, restrict organization creation, and organization merger requests. Other sections on this page, like the organization name, default capability settings, and the organization-wide system prompt, still require the Owner role |
Data and privacy | Privacy (View or Manage) |
|
Analytics | Analytics (View) | Reached through Analytics in the user menu, not organization settings |
Plugins & skills | Libraries (View or Manage) | With View, the page is read-only: no Add menu, no availability settings, and no approving or denying publish requests |
Projects | Owner access (Manage) | Turn the new version of projects on or off, and choose which roles can use it. Admins and custom roles that can manage members see this page as read-only. |
Connectors | Libraries (View or Manage) |
|
Directory | Directory management (Manage) |
|
Claude Meetings (beta) | Owner access (Manage) | The built-in Admin role can't open this page. |
What admin permissions don't cover
The following remain available only to Owners and Primary Owners, even for members with admin permissions, except where noted:
Managing Owners and Admins. Admin permissions can't grant or revoke the Owner, Admin, or Primary Owner built-in roles. Owner access is an exception: it can grant or revoke the Owner and Admin roles. On the Members page, only Owners, Primary Owners, and members with Owner access can change another Owner's role or remove them.
API keys and workspaces. API key management, workspace settings, and Claude Console administration aren't covered by admin permissions.
Compliance and security keys. Compliance API settings and security-key administration remain Owner-only.
Sensitivity labels. Connecting a Microsoft Entra tenant and choosing labels to block remain Owner-only. The Privacy permission doesn't cover them.
Organization-level capability settings. Which capabilities are enabled at the organization level is governed separately and isn't part of admin permissions.
What members see when admin permissions are restricted
If a member doesn’t have access to a specific admin permission, the section doesn't appear in their organization settings. Only sections their permissions cover are shown.
Connector permissions
Custom roles also control which connectors, and which tools on those connectors, a role can use. Where capabilities cover Claude’s built-in features, connector permissions cover the apps and services you’ve connected to your organization, such as Slack, Google Drive, or Jira. You set them on the Connectors tab of the role editor, next to the Capabilities and Permissions tabs.
Note: Connector permissions apply only to members whose role is set to “Custom.” Members with the User, Admin, or Owner roles see every connector enabled for your organization, subject to your organization-wide tool policies per connector. Owners and Admins always see every connector so they can configure it, regardless of any role’s connector permissions.
Permission levels
On the Connectors tab, you set all connectors, each connector, or each tool on a connector, to one of three levels:
Always allow: Every tool on the connector is available, and members can set their own approval to “Always allow” to skip the per-call confirmation.
Always ask: Every tool is available, but members confirm each call. The "Always allow" option is removed from their personal approval menu for these tools. This level adds no confirmation in Claude Code sessions in Claude Desktop that run locally or over SSH. Unless your organization-wide tool policy is also "Always ask," Claude Code's own permission mode and saved rules decide, so a tool can run without asking. Scheduled tasks in the cloud may wait for approval or finish without tools on Always ask. Scheduled tasks on a member's computer, other than Claude Code routines, do the same once Claude Desktop is up to date.
Blocked: The connector or tool is hidden. Claude can’t see it or call it.
A connector can also be set to Custom, which lets you set each of its tools individually. For the full setup, see Set up role-based permissions on Enterprise plans.
How connector access is determined
A connector or tool passes through several layers before a member can use it, evaluated in this order:
Role grant. Each connector or tool on a role is set to “Always allow,” “Always ask,” or “Blocked.”
Across the member’s roles. If a member’s groups give them more than one role, the most permissive grant for each tool applies. Connector permissions are additive across roles, the same as capabilities.
Organization-wide tool policy. The per-tool policy you set under Organization settings > Connectors per connector is the ceiling. For each tool, Claude compares the member’s role grant to this policy and applies the stricter of the two. Role grants narrow access within the policy; they can’t widen past it. Learn more about setting tool access in Use connectors to extend Claude’s capabilities.
The member’s own setting. The result of the steps above is the member’s effective ceiling. It limits the options in their personal per-tool approval menu (“Always allow,” “Needs approval,” or “Blocked,” plus “Always ask” if that option is available). A ceiling of “Always ask” removes “Always allow” and that option. A ceiling of “Blocked” grays the tool out.
For members using Claude Code, one more layer applies: Managed Settings policies and connector permissions compose by most-restrictive. A tool is callable without a prompt only when both allow it. In Claude Code sessions in Claude Desktop that run locally or over SSH, a role's "Always ask" adds no confirmation, as described in Permission levels. For more information, see Claude Code settings.
For members using Claude Cowork, write-capable connector tools pass through one more gate. See Cowork approval setting for write tools below.
This table shows how the organization-wide tool policy and a member’s role grant combine:
Organization-wide tool policy | Highest role grant across the member’s roles | Effective ceiling | Member’s personal options |
Always allow | Always allow | Always allow | Always allow, Needs approval, Blocked, and Always ask if available |
Always allow | Always ask | Always ask | Needs approval, Blocked |
Always allow | Blocked | Blocked | Tool grayed out |
Always ask | Always allow | Always ask | Needs approval, Blocked |
Always ask | Blocked | Blocked | Tool grayed out |
Blocked | Any | Blocked | Tool grayed out |
Cowork approval setting for write tools
Claude Cowork has a separate organization setting, Allow "Always allow" for connector tools, that gates write-capable connector tools. It's off by default, and custom role grants can't override it: even when the organization-wide tool policy and every role grant are set to "Always allow," members approve these tools per task in Cowork until the setting is turned on. Learn more about connector tool approvals in Cowork.
Where connector permissions apply
Connector permissions are enforced on Anthropic’s servers, so they apply across every Claude surface that routes connector traffic through Anthropic:
Surface | Coverage |
Claude on web and desktop | Full enforcement. Blocked connectors are hidden, blocked tools are grayed out, and the personal approval menu is limited to what the ceiling allows. |
Claude Mobile (iOS and Android) | Enforced. Blocked tools are stripped from Claude’s view and calls to them are rejected. A blocked tool may still look active in mobile connector settings until interface updates ship, but it can’t be used. |
Claude Cowork (cloud and desktop) | Same as web. |
Claude Code | Enforced. Blocked tools are rejected and appear as disabled. See Claude Code settings. |
Connector permissions govern connectors your organization has added under Organization settings > Connectors. They don’t govern connectors a member runs locally on their own machine, and they don’t govern Claude Cowork when it’s deployed on a third-party platform. For third-party Cowork deployments, use MDM instead. See Cowork on 3P: MCP, plugins, skills, and hooks.
What members see when a connector is restricted
Restriction | What the member sees |
A connector is blocked for their role | The connector doesn’t appear in their connector menu. |
A tool is blocked on a visible connector | The tool is grayed out in their connector settings, with the message “This tool is not enabled for your role. Contact your administrator.” |
A tool is capped at “Always ask” | The tool works and shows a lock icon. The personal approval menu offers only “Needs approval” and “Blocked,” and Claude asks before each call in chats and in tasks the member starts. |
The Cowork “Allow “Always allow” for connector tools” setting is off | In Cowork, write-capable tools work, but "Allow for all tasks" is grayed out and members approve each task. |
Connector permissions can’t load briefly | A banner reports that connectors couldn’t load, with a retry. No blocked tool ever reaches the connected service. Access fails toward denying, never toward granting. |
Members can’t tell which layer restricted a tool. The message is the same whether the limit comes from the organization-wide tool policy, a role grant, or both. To find the source, compare the organization-wide policy with the member’s role grants.
Model access
Custom roles also control which Claude models a role can use and the maximum effort level members can select on each one. You set these on the Models tab of the role editor, alongside the role's default model and default effort level.
The organization-level model setting is the ceiling. A role can't grant a model that's disabled at the organization level. Across a member's roles, model access is additive and effort limits take the highest cap any role allows. Haiku models are always available and can't be disabled. If you turn on the model router (beta), it overrides model access and effort limits for Haiku 5.5, Sonnet 5.5, and Opus 5.5 in the unified Claude experience for members who have Auto.
For setup steps and what members see, see Manage model access for your organization. For default model behavior, see Set a default model for your organization.
What members see when capability access is restricted
When a capability is restricted, here’s what members see. For connector and tool restrictions, see Connector permissions above.
Reason | What the member sees |
Feature is disabled at the organization level | The feature appears greyed out or hidden, with the message "This feature is disabled for your organization." |
Member's roles don't grant the feature | The feature appears greyed out or hidden, with the message "Contact your admin to request access to this feature." |
Member's roles don't grant any product access | The member lands on their settings page when they sign in, with no products available to use. |
