This guide walks you through setting up role-based permissions for your Enterprise organization. This lets you control which features and connectors specific teams or groups of members can access, and delegate specific admin access like billing or user management, rather than giving everyone the same permissions.
Before you start, make sure you're familiar with:
Manage groups and group spend limits on Enterprise plans — how to create and manage groups
Manage custom roles on Enterprise plans — how custom roles and capabilities work
Before you begin
You'll need Owner or Primary Owner access to your Enterprise organization, or a custom role with Identity & Access set to Manage.
Note: Some of these steps require more than the Identity & Access custom role: enabling features at the organization level requires the Owner role, and changing member roles requires User Management set to Manage.
Check which capabilities are enabled at the org level. Go to Organization settings and ensure you know which capabilities members can access currently. For settings managed by RBAC, both the org setting and role setting are required to be on for users to get access.
Back up your member list. Export a CSV of your current members from Organization settings > Members before making any changes. If something goes wrong during migration, this gives you a reference to restore access. See Manage members on Team and Enterprise plans.
Determine which teams or functions need each capability. For example, Engineering gets Claude Code + Fast Mode and Marketing gets Cowork + Web Search. From here, define your custom roles.
Dual-seat plans. If your organization is on a dual-seat Enterprise plan (with Chat and Chat + Claude Code seats), custom roles don't override seat-level restrictions. A member assigned to a Chat-only seat can't access Claude Code even if their custom role grants it. The same applies in reverse: if a member's custom role doesn't grant the chat capability, they won't have chat access regardless of their seat type. Plan your role structure with seat assignments in mind.
Note: "Chat + Claude Code" refers to a seat type on legacy dual-seat plans. The "chat" capability in custom roles is separate—it governs chat access for any member whose role is set to "Custom" on any plan.
Decide how you'll create groups. You can create groups manually in Claude, or sync them from your identity provider (IdP) via SCIM. You can also use both methods simultaneously. If you plan to use IdP groups from Okta, Entra ID, or another provider, make sure SCIM directory sync is configured. See Set up JIT or SCIM provisioning.
Add the connectors you plan to govern. Connector permissions only cover connectors that an Owner or Primary Owner has already added under Organization settings > Connectors and connected with admin credentials. Review your organization-wide tool policy there as well, since role grants narrow within it and can’t widen past it. See Use connectors to extend Claude’s capabilities.
Planning your role structure
Before creating anything, decide which features each team or group of members should have access to. Here are four common patterns:
Base plus additive roles
This is the recommended approach for most organizations. Create a "Standard Access" role for everyone with common features like web search, memory, and projects. Then create additive roles that grant specific capabilities — for example, a "Cowork Enabled" role that only adds Cowork. Assign all members to the base role through an "All Users" group, and add specific members to additional groups that layer on extra features.
This pattern is flexible because permissions are additive — combining a base role with additive roles composes cleanly without conflicts.
Tier-based roles
Create distinct tiers: "Full Access" with all features, "Standard Access" with most features, and "Restricted Access" with minimal features. Each member goes into exactly one group assigned to one tier.
Department-based roles
Create roles that map to departments: "Engineering" with chat, Cowork, Claude Code, and code execution; "Research" with chat, web search, memory, and projects; "Business" with chat, web search and projects only. Assign each department group to its corresponding role.
Admin delegation roles
Create roles that delegate parts of administration without granting the Owner role. A custom role with admin permissions does not need any user capabilities, and vice versa. You could create a "Finance" role that grants Billing access but no chat or Claude Code capability, or an "Engineering Lead" role that grants Claude Code plus Analytics view access. Learn more about admin permissions for custom roles.
Step 1: Audit your current settings
Review which features are currently enabled or disabled at the organization level in Organization settings > Capabilities.
Go to Organization settings > Members to export or review your member list.
Note each member's current built-in role (User, Admin, or Owner).
For each team or department, decide which features they need access to.
Remember: any feature you want to control per-group must be enabled at the organization level. If a feature is toggled off at the organization level, no custom role can grant access to it.
Important: Unlike members with the User role, members assigned to custom roles don't automatically inherit organization-enabled capabilities. Every capability a "Custom" role member needs must be explicitly granted by a custom role assigned to one of their groups.
Step 2: Create custom roles
Create your custom roles before enabling any features or migrating members. This ensures your roles are ready to enforce access the moment features turn on.
Navigate to Organization settings > Roles.
Click "Add role."
Name the role and enable the appropriate capabilities on the Capabilities tab, or choose "All capabilities" or "All generally available" to grant everything at once:
On the Permissions tab, set admin permissions for the role. See Step 3.
On the Connectors tab, set connector permissions for the role. See Step 4.
On the Models tab, set model access and a default model for the role. See Step 5.
Click "Save."
Repeat for each role in your plan.
Role changes may take up to 15 minutes to take effect. Members may need to refresh their browser to see updated access.
See Manage custom roles on Enterprise plans for details on available capabilities, admin permissions, and connectors.
Step 3: Configure admin permissions (optional)
Set admin permissions on each role to delegate access to admin settings, like billing, user management, or privacy, without granting the Owner role. This step is optional. If you don't configure it, roles grant no admin access and administration stays with Owners and Primary Owners. For what each permission area covers, see Manage custom roles on Enterprise plans.
Locate the Permissions tab
Navigate to Organization settings > Roles.
Open an existing role, or click “Add role” to create one.
Select the Permissions tab, between Capabilities and Connectors.
Set admin permissions
The Permissions tab lists each admin area: Identity & Access, Billing, Analytics, Privacy, User Management, Libraries, and Directory. Set each admin area to one of the following options:
No access: The member doesn't see this area in their organization settings.
Can view: View grants read-only access. The member sees the same pages and settings as someone who can manage that area, but every control is disabled or shown as read-only. Use this permission level for compliance reviewers, finance auditors, security teams, or anyone who needs to see the configuration without changing it.
Can manage: Manage grants full read and write access to the area and includes view access.
Within an area, you grant all of View or all of Manage. You can't grant or restrict individual pages or settings.
Note: A role with Identity & Access set to Manage can create and edit groups and roles, including its own role definition. Members with this permission can expand their own access, so reserve it for trusted security and IT administrators.
Verify enforcement
Verify admin permissions after you’ve migrated members to "Custom" roles (Step 7). See Step 11: Verify and monitor.
Step 4: Configure connector permissions (optional)
Set connector permissions on each role to control which connectors, and which tools on those connectors, the role can use. This step is optional. If you don’t configure it, your roles fall back to the default behavior described below. For how the permission model works end to end, see Manage custom roles on Enterprise plans.
Important: When Anthropic enables connector permissions for your organization, every existing custom role is seeded with the “All connectors” grant at “Always allow.” Because “Always allow” is the most permissive grant, your organization-wide tool policy alone determines each member’s effective ceiling at enablement. Members neither gain nor lose access at enablement. Your first configuration pass narrows from that baseline.
Note: A newly created role defaults to “Needs approval” on every connector. The create-role flow steps through the Connectors tab so you see this default before saving. Raise a connector to “Always allow” or lower it to “Blocked” as needed.
Locate the Connectors tab
Navigate to Organization settings > Roles.
Open an existing role, or click “Add role” to create one.
Select the Connectors tab, next to Permissions.
The default settings for new roles are permissive. When creating or modifying a role, confirm the settings on each tab to avoid granting unintended permissions.
Set connector-level permissions
The Connectors tab lists an All connectors row at the top, followed by every connector your organization has added. Each row has a dropdown with four options:
Always allow: Every tool on the connector is available, and members can set their own approval to “Always allow.”
Needs approval: Every tool is available, but members confirm each call.
Blocked: The connector is hidden from members with this role.
Custom: Set each tool on the connector individually. See “Set per-tool permissions” below.
Choosing “Always allow,” “Needs approval,” or “Blocked” applies that level to every tool on the connector. The All connectors row works the same way one level up: it sets a baseline for every connector at once, including any connector you add later. Use it to set a role’s default, then override individual connectors.
Set how members connect
The How members connect dropdown controls whether the role's members sign in to connectors with their own accounts or connect automatically through your identity provider:
Individually: Members sign in to each connector with their own account.
Managed authorization (beta): Members connect through your identity provider automatically, without signing in themselves.
Set per connector: Choose Individually or Managed authorization separately for each connector, instead of one setting for all of them.
If a connector has both Individually and Managed authorization turned on, Claude tries managed authorization first. If that fails, members can still sign in individually with their own account, so they're not locked out of the connector while an identity provider issue gets resolved.
Choosing Individually or Managed authorization in the All connectors row sets a baseline for every connector at once, including any connector you add later. Use it to set a role’s default, then override individual connectors.
Set per-tool permissions
Set a connector to Custom to reveal its tools as individual rows. You can choose "Always allow," "Needs approval," or "Blocked" for each tool.
Per-tool permissions let a role reach part of a connector. For example, with Jira set to Custom, its search_issues tool set to “Needs approval,” and every other Jira tool set to “Blocked,” members with the role can search Jira but nothing else. Claude only sees the tools you’ve granted, so asking it to create a ticket returns “I don’t have a tool for that” rather than an error.
Review cross-role conflicts
Because connector permissions are additive across roles, blocking a connector in one role has no effect on a member who also holds another role that grants it. Each connector row shows a warning when other roles grant the same connector at a different level. The warning names those roles and links to them, and the most permissive grant is the one that applies.
If you have unsaved edits when you open a linked role, you’re asked to discard them first.
Verify enforcement
Verify connector permissions after you’ve migrated members to "Custom" roles (Step 7). See Step 11: Verify and monitor.
Important: If your organization uses Claude Code, enabling connector permissions also applies your organization-wide tool policy to Claude Code. This can only narrow tool access there, never widen it, and it affects all members. Review your organization-wide tool policy before enablement if Claude Code is widely deployed. Connector permissions and Claude Code Managed Settings compose by most-restrictive. See Claude Code settings.
Note: Whether members can set "Always allow" on write-capable connector tools in Cowork is additionally controlled by the organization setting Allow "Always allow" for connector tools, which is off by default. Role grants can't override it. Learn more about the Cowork approval setting for write tools.
Step 5: Configure model access (optional)
Set model access on each role to control which Claude models the role can use, cap the maximum effort level per model, and choose the model new conversations start on. This step is optional; if you don't configure it, new roles can use every model that's enabled at the organization level, at any effort level, and start on the organization default model.
For how the model access and default model settings work end to end, see Manage model access for your organization and Set a default model for your organization.
Locate the Models tab
Navigate to Organization settings > Roles.
Open an existing role, or click "Add role" to create one.
Select the Models tab, next to Connectors.
Set model access
Under Model access, turn each model on or off for this role. Models disabled at the organization level appear but can't be enabled here until you turn them on for the organization in Organization settings > Models. Haiku models are always on and can't be disabled.
To cap the effort level a role can select on a model, click the gear icon next to the model and choose a level.
Under Default model, optionally select the model new conversations start on for this role. Only models the role has access to can be selected.
Verify enforcement
Verify model access after you've migrated members to "Custom" roles. See Step 11: Verify and monitor.
Step 6: Create groups and assign roles
Navigate to Organization settings > Groups.
Click “Add group” to create a group for each team or tier in your plan.
Assign each group to the custom roles you created in step 2.
Add members to the appropriate groups.
If you use SCIM directory sync, you can sync groups from your identity provider instead of creating them manually. For details on SCIM group sync, see Manage groups and group spend limits on Enterprise plans.
Multiple organizations under the same parent organization: Groups are managed at the parent organization level and propagate to all child organizations. You may see members from other organizations listed in a group—this doesn't mean they have access to your organization. Custom roles assigned to a group only grant capabilities to members who are part of your specific organization.
If you request to move an organization from one parent to another (this is rare in practice), groups and roles will become undefined and you will need to re-create them.
Important: If your organization uses Invite only or JIT provisioning, you can only use manually created groups for RBAC. SCIM-synced groups aren't supported in these modes.
Step 7: Verify group and role assignments
Before migrating members to custom roles, confirm that every member you plan to migrate is in at least one group assigned to a custom role. Members who are migrated without group or role coverage will lose access to all governed features.
Navigate to Organization settings > Members.
Use the Role and Group filters to identify members who aren't assigned to any group.
Alternatively, click "Export CSV" to download the full member list with role and group columns for review.
Add any unassigned members to the appropriate groups before continuing.
Step 8: Migrate members to custom roles
For custom role capabilities to take effect, members must have their role set to "Custom." Members with the User, Admin, or Owner roles get their permissions from those roles directly, not from custom roles.
Important: Complete this step only after you’ve created your custom roles, configured admin and connector permissions if you’re using them, created your groups, and verified all members are assigned to groups. Members moved to custom roles before setup is complete will immediately lose access to all governed features and their previous role. Switching an Owner or Admin to custom roles removes their Owner or Admin access, so don't migrate Owners or Admins unless you intend to replace that access with custom role permissions.
Choose the migration path based on whether your organization already enabled group mappings:
Path A: Enable group mappings (only if already in use)
Use this path only if your organization already enabled group mappings for role assignment. If you aren't already using this setting, skip to Path B.
Navigate to Organization settings > Organization and access.
In the role mappings section, assign the IdP groups you want governed by custom roles to the "Custom" role.
Save your changes. Members in those IdP groups are migrated to "Custom" roles on the next sync.
Members in IdP groups mapped to "Custom" roles follow the permissions of the custom roles assigned to their groups in Claude. Members in IdP groups mapped to User follow the organization-level capability settings. If a member is in groups across both mappings, "Custom" roles take precedence.
Path B: Bulk assignment tool
Use this path if your organization hasn’t enabled group mappings.
Warning: If you didn’t already enable group mappings, do not enable it during RBAC setup. Enabling it without first assigning all members to mapped groups can result in members losing access to your organization.
Navigate to Organization settings > Members.
Use the Role and Group filters to select the members you want to migrate.
Click "Update # selected."
Under Action, select "Change role."
Under Role, select "Custom."
Click "Update members."
We recommend migrating a pilot group first—one team or department—and verifying their access is correct before expanding to the rest of the organization.
Gradual rollout
Whichever path you use, we recommend migrating in stages:
Start with a pilot group of one team or department.
After migration, verify the pilot group has the correct feature access based on their group and role assignments.
If something isn't right, switch the affected members back to their previous role while you adjust.
Expand to more members once you've confirmed the setup works.
Step 9: Enable features at the organization level
Only enable organization-level features after roles, groups, and member migration are complete. This ensures custom role capabilities are already in place, with no window where unauthorized members could access a feature.
For any feature you want to control per-group:
Navigate to the feature's settings page in Organization settings (for example, Organization settings > Cowork).
Enable the feature at the organization level.
Enabling a feature at the organization level doesn't mean everyone gets it—custom role permissions are already in place to control who can use it. Think of the organization-level toggle as making the feature "available for role-based assignment" rather than "on for everyone."
Step 10: Apply a group spend limit (usage-based orgs only)
To assign a per-user monthly spend limit to a group:
Navigate to the Organization settings > Usage.
Select the "By group/tier" tab under Spend limits.
Click "+."
Select a group then add a custom limit.
When you’re done, click "Add spend limit."
Note the following precedence rules:
Individual limits always override group limits, regardless of which is higher.
If a user belongs to multiple groups with different limits, the Multi-group spend limit setting under Spending defaults controls whether the higher or lower limit applies.
Org-wide limits remain the hard ceiling.
Membership changes take effect automatically—users inherit or lose limits as soon as their group membership changes. Relevant only for usage-based billing orgs.
Step 11: Verify and monitor
Spot-check access: Open the "⋮" menu on a the right side of a member's row in Organization settings > Members and select "View effective role." The modal shows every capability, admin permission, and connector the member has across all their roles, with a "Granted by" label naming which role provides each one. You can do the same for a group from Organization settings > Groups. For details, see Manage custom roles on Enterprise plans.
Test the restricted state: Log in as (or ask) a member who should not have a feature like Cowork. They should see it greyed out with the message "Contact your admin to request access to this feature."
Test the granted state: Confirm a member who should have the feature sees it working normally.
Check edge cases: Test members in multiple groups, members with no group, and new members joining via SSO.
If you configured admin permissions, also check:
Group and role assignments: Owners can verify a member's access by checking their group assignments on the Members page and the roles those groups are assigned to on the Roles page.
Organization settings: In organization settings, the member only sees the sections their admin permissions cover. Everything else is hidden from their settings. Members with view access see pages as read-only, with controls disabled.
Analytics access: Members with Analytics access will view analytics in Settings > Analytics, not organization settings.
If you configured connector permissions, also check:
Connector menu: blocked connectors don’t appear, and connectors with at least one granted tool do.
Connector settings: blocked tools are grayed out with “This tool is not enabled for your role. Contact your administrator.” Tools capped at “Needs approval” show a personal approval menu limited to “Ask” and “Never.”
In a conversation: ask Claude to use a blocked tool, and it reports it has no tool for the task. Ask it to use a “Needs approval” tool, and the approval prompt appears without an “Always allow” option.
If you configured model access, also check:
Model picker: disabled models don't appear, and the effort menu stops at the role's cap.
In a conversation: ask the member to switch to a disabled model. It shouldn't be listed, and in Claude Code CLI, /model <disabled-model> returns an error.
Role changes may take up to 15 minutes to take effect across the platform. Members may need to refresh their browser to see updated access.
Using SCIM with role-based capabilities
SCIM connects to your role-based capabilities through two mechanisms that work together.
IdP group-to-role mapping
This controls which built-in role a member gets when they're provisioned. Map your IdP groups to "Custom" roles so that new members' access is automatically governed by custom role capabilities.
Navigate to Organization settings > Organization and access.
In the role mappings table, map your IdP groups to "Custom" roles.
Group sync
This pulls your IdP groups into Claude so they can be assigned to custom roles.
Navigate to Organization settings > Groups
Click “Check for updates” in the SCIM sync section.
When prompted to sync Groups, Members, or Both, select Groups only. Syncing Members can affect provisioning and member access.
Your IdP groups appear as SCIM-sourced groups in the list.
Assign SCIM groups to custom roles just like manually created groups.
In your IdP, only push the groups you actually intend to use for RBAC or spend limits. Syncing all IdP groups can slow page loads in the Groups section.
Note: Custom role permissions only apply to members with "Custom" roles selected in Organization settings > Members. If you map an IdP group to a different role (like User) through the group-to-role mapping but assign that same SCIM group to a custom role, the custom role's permissions have no effect—the member gets their permissions from their assigned role instead. To use custom roles, make sure the IdP group is mapped to "Custom."
Ongoing management with SCIM
To grant a member access to a feature, add them to the appropriate IdP group. On the next sync, they pick up the custom role assigned to that group.
To revoke access, remove them from the IdP group. On the next sync, the permission is removed.
Click “SCIM sync” in the Groups section to force an immediate sync rather than waiting for the next scheduled sync.
Rollback plan
If you notice your role structure is misconfigured after migration:
Turn off any organization-level features that were enabled as part of the migration.
Change affected members back to their previous built-in role (for example, User).
They immediately regain the static permissions from that role, and custom role permissions stop applying.
Adjust roles and groups as needed, then re-migrate.
If you enabled group mappings during setup and lost admin access, follow the recovery steps in Set up JIT or SCIM provisioning under "I lost Admin/Owner access after enabling group mappings."
Frequently asked questions
Do I need to enable a feature at the organization level if I only want some members to have it?
Yes. The organization-level toggle must be on for custom roles to control per-member access. If a feature is off at the organization level, no one can access it regardless of their role. Think of it as a main switch—custom roles control who gets access underneath it.
What happens if a member whose role is set to "Custom" isn't in any groups?
They have no custom role permissions, so all features that require permissions are greyed out or hidden. Make sure every member whose roles is set to "Custom" is in at least one group that's assigned to a custom role.
A model is missing from a member's model picker.
Either the model is disabled at the organization level (Organization settings > Models) or none of the member's custom roles grant it. Org-level disables affect everyone, including Owners and Admins.
What if a custom role doesn't grant chat access?
Members in that role won't see Claude's chat interface. They'll land on their settings page when they sign in. If their role grants other products like Cowork or Claude Code, those remain accessible from their settings page and from the relevant apps.
Chat is enabled by default in all custom roles, so you only need to worry about this if you intentionally toggled chat off for a role.
Can I use both built-in and custom roles?
Yes. Members with the User, Admin, or Owner roles are unaffected by custom role permissions because they get their permissions from those roles directly. Only members with a role set to "Custom" are controlled by the group-and-role system. This allows gradual migration.
What if a member is in two groups with different roles?
Permissions are additive. If any role in a member's chain grants a feature, they have it. You can't use a role to remove a permission granted by another role.
Can I use SCIM groups and manual groups together?
Yes. Both types can be assigned to custom roles. The difference is that SCIM group membership is managed in your identity provider, while manual group membership is managed in Claude's organization settings.
Are Owners and Primary Owners affected by custom role permissions?
No. Owners and Primary Owners always have full access to all features.
How does this work across parent and child organizations?
Groups and SCIM sync are managed at the parent organization level and shared across all child organizations. Role and spend limit assignments are configured independently in each child organization—changes in one child organization don't affect others. Group membership changes and SCIM resyncs propagate across all child organizations under the same parent.
What happens to my existing custom roles when connector permissions are enabled?
Each existing role is seeded with the “All connectors” grant at “Always allow,” so members’ access doesn’t change at enablement. You narrow access from there.
What’s the default connector permission on a new role?
“Needs approval” on every connector. The create-role flow steps through the Connectors tab so you see this before saving.
What happens when I add a new connector after my roles exist?
A role whose “All connectors” row is set to “Always allow,” “Needs approval,” or “Blocked” covers the new connector at that level automatically. A role whose “All connectors” row is set to “Custom” treats the new connector as “Blocked” until you set it.
I blocked a connector in a role, but a member with that role can still use it. Why?
Check whether the member holds another role that grants it, since the most permissive grant wins across roles. The conflict warning on the connector row lists those roles. Also confirm the member’s role is set to "Custom."
My organization-wide tool policy already blocks a tool. Do I need to block it in every role?
No. The organization-wide policy is the ceiling. A tool blocked there is blocked for everyone, regardless of role grants.
A member's role and the organization-wide policy are both set to "Always allow," but "Allow for all tasks" is grayed out in Cowork. Why?
Cowork has a separate organization setting, Allow "Always allow" for connector tools, that gates write-capable connector tools. It's off by default. Until it's turned on, "Allow for all tasks" stays grayed out regardless of role grants and tool policies, and previously saved always-allow preferences aren't honored. Read-only tools are exempt only when the connector annotates them as read-only, which most custom connectors don't. For more information, see Connector tool approvals.
Can a role grant a tool that the organization-wide policy sets to “Needs approval”?
The role can grant it, but the stricter setting wins, so members see it capped at “Needs approval.” To let members set “Always allow,” raise the organization-wide policy to “Always allow” first.
Can I grant one tool on a connector without granting the whole connector?
Yes. Set the connector to “Custom,” set the one tool to “Always allow” or “Needs approval,” and leave the rest “Blocked.”
Do connector permissions apply to built-in tools like web search or code execution?
No. Built-in features are governed on the Capabilities tab. The Connectors tab governs connectors your organization has added.
How quickly do connector permission changes take effect?
Role changes may take up to 15 minutes to take effect. Members may need to refresh their browser.
Can someone in a custom role with permissions give themselves more access?
Only if their role includes Identity & Access set to Manage, which covers editing roles and groups. Reserve that permission for trusted security and IT administrators, since it can be used to change role definitions including their own.
Can I give admin permissions to a member on the User, Admin, Owner, or Primary Owner role?
No. Admin permissions only apply to members in a custom role. Members on a built-in role keep the access that role grants. To give someone specific admin permissions, change the member to a custom role and add them to a group assigned to a role with the permissions they need. Keep in mind this removes their previous built-in role access.
What does someone see when they don’t have permissions for a certain setting?
Organization settings only shows the sections their permissions cover. Sections they don’t have access to are hidden entirely from their organization settings.
How do I audit who has admin access?
Organization settings > Roles shows the admin permissions each custom role grants, and Organization settings > Groups shows which groups are assigned to each role and who belongs to them. To check a specific member, look up their groups on Organization settings > Members, then the roles those groups are assigned to.
What if someone needs permissions across multiple areas?
Create one role that grants access to multiple areas, or add the member to multiple groups whose roles cover the areas they need. Permissions combine additively.
