Skip to main content

What happened to Dispatch in Claude Cowork

Dispatch was a limited beta feature that let you message Claude from your phone and have it work on your computer. Dispatch has been retired. This article explains how to keep your Dispatch memory and chats, what stopped, and where to work next.

Keep your memory and chats

For at least 30 days after your notice appeared in Dispatch, you can copy your Dispatch data to a project, download it, or do both, depending on your plan and your organization's restrictions. Neither option changes or deletes the data in Dispatch, and your memory and chats don't move unless you choose to move them.

To copy or download Dispatch data:

  1. Open Claude Desktop on the computer you used with Dispatch, and sign in to the same Claude account.

  2. Go to Settings > Desktop app and find the Dispatch is going away card.

  3. Click "Copy to project" or "Download files."

Both options keep the same three things: your Dispatch memory, your chat history, and a list of your scheduled tasks.

  • Copy to project (Pro, Max, and Ultra plans): Creates a private project called "Claude Dispatch." This uploads the data from your computer to your Claude account. You don't need to have the new version of projects already. Copying turns it on for you, which can take a few minutes.

  • Download files (all plans, except organizations with the HIPAA configuration applied): Saves a zip file to your Downloads folder.

On Team, Enterprise, and Free plans, and for accounts with zero data retention or other compliance restrictions, only "Download files" is available. Organizations with the HIPAA configuration applied can't use either option.

Both options stay in Settings > Desktop app for at least 30 days after your notice appears.

What happens when you copy to a project

  • Memory: Your preferences, your ongoing work, and the notes Claude kept are copied into the project's memory and its Library. A note over 100 KB goes to the Library only.

  • Chat history: Your chat history is added to the project's Library as a file that Claude can read, so you can continue where you left off. Very long chats keep the newest messages, up to 20 MiB when you copy and 64 MiB when you download.

  • Scheduled tasks: A file lists what each task does, when it runs, and which folders it uses. One-time tasks aren't listed. The file is only a list, so it doesn't run the tasks.

Where your data stays

After these options are removed, the Dispatch files on your computer stay there, but you can't copy or download them from Claude Desktop.

To find them, open ~/Library/Application Support/Claude on macOS or ~/.config/Claude on Linux, and then open the local-agent-mode-sessions folder. On Windows, search for local-agent-mode-sessions. Inside that folder, open the folder named with your account ID, then the one named with your organization ID, then agent. Your memory notes are in memory, and your chat logs are raw files in folders that start with local_ditto_. Copy the files out instead of moving or deleting them. Your list of scheduled tasks usually isn't in this folder.

What stops when Dispatch turns off

  • You can't send messages to Dispatch or pair a new phone.

  • Dispatch notifications stop.

  • Scheduled tasks you created in Dispatch that are still on your computer stop running when Dispatch turns off for your account. Tasks that already moved to the cloud keep running, so check your scheduled tasks before you set one up again. Learn more in Schedule recurring tasks in Claude Cowork.

  • Dispatch no longer appears in Claude Desktop or on the web.

  • In Claude Mobile, the Dispatch tab becomes read-only if you have chat history. You can read past chats there for now, so save what you want to keep.

Where to work next

  • Projects (beta): The new version of projects is rolling out gradually. If you have it, start a project to continue your work. You can message Claude from your phone, and Claude can work with files on your computer while it's awake and connected. To use your files, connect a folder on your computer, then ask Claude to run a thread there. Learn more in What are projects?

  • Cowork in the cloud: Start a task on the web, in Claude Desktop, or in Claude Mobile, and Claude keeps working even when your computer is off. Each task is its own session. Tasks that use files, apps, or a browser on your computer need Claude Desktop open. When you start a task in Claude Mobile, you can choose your computer under "Devices," and Claude asks before using a folder. Your computer must be awake with Claude Desktop open. On Team and Enterprise plans, Computer access (also called Remote control) must also be turned on for your organization. Organizations with the HIPAA configuration applied can't use Cowork in the cloud. Learn more in Use Claude Cowork on web, desktop, and mobile.

  • Claude Code: Remote Control for Claude Code isn't affected by this change.

Note: Projects and Cowork don't match Dispatch feature for feature.

Did this answer your question?