# Custom visuals in chat and Cowork

Claude can generate custom diagrams, charts, and interactive visuals directly in your conversation. When a visual would explain something better than text, Claude builds one from scratch—shaped to your specific question, rendered inline as part of the response.

**Note:** Custom visuals are currently in beta and available to all Claude users on web and desktop, in both chat and Cowork.

## How it works

You don’t need to turn anything on. Claude decides when a visual would help based on what you’re asking. You can also ask directly—try phrases like “draw this as a diagram,” “show me how this changes over time,” or “chart this data.”

Once a visual appears, you can interact with it—click buttons, adjust sliders, expand it to full screen—and keep asking follow-up questions. Claude can update or rebuild the visual as the conversation continues.

Here are a few examples of what Claude might generate:

- “Show me how this process works” → Claude shows you by creating a flowchart.

- Upload a CSV and ask “What does the data show?”→ Claude generates an interactive chart.

- “Help me decide between two different options” → Claude outputs a side-by-side comparison.

- “Visualize this system or concept” → Claude builds a diagram alongside its explanation.

### Custom visuals in Cowork

Custom visuals work the same way in Cowork sessions, except for a couple of differences:

- **No sharing.** Cowork sessions run locally, so visuals don't render for others via a share link.

- **No click-to-follow-up.** In chat, clicking inside a visual sends a follow-up prompt to Claude (for example, "drill into Q3"). That shortcut isn't available in Cowork yet, but you can still ask follow-up questions by typing them.

## Keep a visual

Custom visuals are ephemeral by default. They live inline as part of Claude's response and aren't saved separately when the conversation moves on. Think of them less like a finished file and more like a whiteboard sketch.

However, if you do want to keep a visual, you have a few options:

- **Copy as image** — grab a static snapshot for notes, slides, or a quick paste.

- **Download** — save the visual as an .svg or .html file.

- **Save as artifact** — convert it into an artifact you can keep, publish, and iterate on over time.

This is the main practical difference from artifacts: artifacts are persistent and shareable from the start, while custom visuals help you think in the moment and only stick around if you choose to keep them. If you want to build something persistent—a tool, an app, a document to share—ask Claude to create an artifact instead. For more information, see **[What are artifacts and how do I use them?](https://support.claude.com/en/articles/9487310-what-are-artifacts-and-how-do-i-use-them)**

## How are custom visuals built?

Custom visuals aren’t photos or illustrations. Claude builds them using HTML—the same building blocks as web pages—so they’re interactive and specific to your question rather than static images.

---

## Limitations

- Custom visuals are available in chats on Claude web and desktop apps only. They don’t render on Claude for iOS or Claude for Android.

- If you share a chat, the visual renders for the recipient on web and desktop only and they must be logged in to view.

- Visuals aren't saved automatically. To keep one, use one of the options described above.

- This feature is in beta. Visual quality and complexity will vary, and Claude may not always choose to generate a visual when you expect one.

---

## Tips

- **Ask for what you want.** If Claude gives a text output when you’d prefer a visual, try rephrasing—“show me a diagram of how this works” or “chart this for me.”

- **Smarter is better.** Opus performs the best at visualization tasks, so if you’re going for something complex, we’d recommend choosing a more intelligent model.

- **Personalize your visuals.** If you tell Claude “make all my visualizations pink”, Claude will remember.

- **Iterate in the conversation.** You can ask Claude to adjust a visual the same way you’d ask it to revise text—“make the chart show monthly instead of yearly” or “add a third option to the comparison.”