Skip to main content

Notice regarding consumption tax (JCT) for Japanese customers

Updated over a month ago

Consumption tax

Effective April 1, 2026, Anthropic will be levying a separate consumption tax (JCT) of 10% on services provided to Japanese customers in accordance with Japanese consumption tax law. Anthropic has completed registration as a qualified invoice issuing business.

Price impact

Starting April 1, 2026, 10% consumption tax will be added to all plan prices.

Frequently asked questions

Why is sales tax added?

Under Japan's Consumption Tax Act, digital service providers from overseas are required to tax Japanese customers. Anthropic has complied with this legal obligation and has completed registration as a qualified invoice issuing business. This allows corporate customers to claim input tax credits.

I am a corporation. Can I collect consumption tax?

Yes. Corporate customers who are subject to consumption tax can receive input tax credits by using qualified invoices issued by Anthropic. Please contact your tax representative for details.

What is Anthropic's Qualified Billing Business Registration Number?

The registration number is T7700150134388. You can check it on the National Tax Agency's "Qualified Invoice Issuer Publication Site."

Will the billing currency change?

No. Your billing currency remains unchanged. The JCT amount will be shown in Japanese Yen (JPY) on your Tax Qualified Invoice.

What if it is for personal use?

Individual customers cannot receive input tax credits. They will be responsible for the consumption tax. This is the same as other services in Japan.

When will this be applied?

Starting April 1, 2026. Consumption tax will be applied to all invoices from that date onwards.

Who should I contact for inquiries?

Please contact us using the details below depending on the nature of your inquiry.

Inquiry details

Contact

Regarding Tax Qualified Invoices (TQI)

Consumption tax treatment

Your company's tax officer or accountant

Did this answer your question?