Skip to main content

Organize your tasks with projects in Claude Cowork

Projects in Claude Cowork let you group related tasks into dedicated workspaces with their own files, context, instructions, and memory. Projects work the same way in Cowork and in Claude. New projects you create in Cowork are saved to your Claude account, so you can pick them up from your other devices. Claude Desktop also moves projects you created from a folder on your computer into your Claude account, and their folders and files stay on your computer. Learn more about local projects moved to your Claude account.

Note: This article describes classic projects. Learn more about the new version of projects.

Availability

Projects in Cowork require the latest version of Claude Desktop. Download or update at claude.com/download.

Claude Cowork is available on desktop on all paid plans (Pro, Max, Ultra, Team, and Enterprise). On web and mobile, it's available on Pro, Max, Ultra, and Team plans (in beta on Team), and on Enterprise plans when an owner enables it.

The new Claude experience, which combines chat and Cowork, is available on Pro, Max, and Ultra plans. On Team and Enterprise plans, it's available where Chat and Cowork unified is turned on. If your message box no longer shows "Chat" and "Cowork" options, you have the new experience, and some steps in this article may look different. Learn more in Claude Cowork and chat are one Claude.


Create a project

Find Projects in the left navigation panel. If you have the new look and don't see it, open your library and select the "Projects" tab. Then click the "+" button (or "New," if you see it) to see the three different ways to create a project:

Start from scratch

Selecting “Start from scratch” allows you to set up a new folder with instructions and files:

Import from a Claude project

After selecting “Import from project,” you’ll see a “Search projects in Chat…” field:

Clicking into the field will display a drop-down showing your recent projects, but you can also use it to search all your projects. After you select a chat project (bulk upload is not supported), you can name the new Cowork project and choose where to save it on your computer:

Clicking “Create” will transfer the files and instructions from your existing Claude project and create a new Cowork project.

Use an existing folder on your computer

If you select “Use an existing folder,” you’ll be prompted to pick a file to use as context for the new Cowork project:

After selecting a folder, you can name the new Cowork project, choose where to save it on your computer, add instructions, and attach any additional files. Click “Create” to start using your new project:


What's included in a project

Each project has its own:

  • Instructions — Add tone, formatting, or rules to help guide how Claude works on all tasks in the project.

  • Scheduled tasks — Set up recurring tasks that are specific to the project.

  • Context — Add a local folder, link a chat project, or paste in a URL for Claude to reference.

  • Memory — Claude remembers context from your work within the project.


Memory in projects

Memory is enabled for Cowork projects. This means Claude can remember context from tasks you've run in a project and apply it to future tasks in the same project. What Claude learns in one project doesn’t carry over to other projects.

A project also shares memory with your chats outside of projects. To keep a project’s memory separate, turn off "Use account memory" under Memory on the project's page.

For more information about how memory works, see Use Claude’s chat search and memory to build on previous context.


Share a project

Project sharing is available on Team and Enterprise plans. Projects on the new version (beta) can't be shared.

Cowork projects share the same way as projects in Claude. You can give people in your organization “Can view” or “Can edit” access, and change or remove that access later. Learn more about sharing projects.

Group sharing is also in beta for Enterprise plans; for more information, see Manage project visibility and sharing.


Archive a project

When you archive a project in Cowork:

  • The project's metadata is removed from the UI, but is not removed locally.

  • Any related files or folders stored on your computer are not affected.


Local projects moved to your Claude account

Claude Desktop moves projects you created from a folder on your computer into your Claude account automatically, and each project keeps its name. On Pro, Max, and Ultra plans, this happens in Claude Desktop. On Team and Enterprise plans, it happens once Chat and Cowork unified is on for you.

What moves to your Claude account:

  • The project’s name, description, and instructions, including any Google Drive links. If the project is linked to a project in Claude, its description and instructions go into that project instead.

  • A copy of the project’s memory, if memory is on for your account.

What stays on your computer:

  • The project’s folders and files. Nothing is uploaded or deleted.

  • Earlier sessions on this computer, which stay listed under the project in Claude Desktop.

After the move, the original local project no longer appears in your projects list.


Current limitations

  • Classic projects aren't available in Claude Code. The new version of projects (beta) works in Claude Code where it's turned on.

  • On Team and Enterprise plans without Chat and Cowork unified, projects you create from an existing folder on your computer stay on that computer and aren’t saved to your Claude account.

Did this answer your question?