Skip to main content

Organize your tasks with projects in Claude Cowork

Projects in Claude Cowork let you group related tasks into dedicated workspaces with their own files, context, instructions, and memory. Projects work the same way in Cowork and in Claude. New projects you create in Cowork are saved to your Claude account, so you can pick them up from your other devices. Claude Desktop also moves projects you created from a folder on your computer into your Claude account, and their folders and files stay on your computer. Learn more about local projects moved to your Claude account.

Note: This article describes classic projects. Learn more about the new version of projects.

Availability

Projects in Cowork require the latest version of Claude Desktop. Download or update at claude.com/download.

Claude Cowork is available on desktop on all paid plans (Pro, Max, Ultra, Team, and Enterprise). On web and mobile, it's available on Pro, Max, Ultra, and Team plans (in beta on Team), and on Enterprise plans when an owner enables it.

The new Claude experience, which combines chat and Cowork, is available on Pro, Max, and Ultra plans. On Team and Enterprise plans, it's available where Chat and Cowork unified is turned on. If your message box no longer shows "Chat" and "Cowork" options, you have the new experience, and some steps in this article may look different. Learn more in Claude Cowork and chat are one Claude.


Create a project

Find Projects in the left navigation panel and click the “+” button (or "New," if you see it) to see the three different ways to create a project:

Start from scratch

Selecting “Start from scratch” allows you to set up a new folder with instructions and files:

Import from a Claude project

After selecting “Import from project,” you’ll see a “Search projects in Chat…” field:

Clicking into the field will display a drop-down showing your recent projects, but you can also use it to search all your projects. After you select a chat project (bulk upload is not supported), you can name the new Cowork project and choose where to save it on your computer:

Clicking “Create” will transfer the files and instructions from your existing Claude project and create a new Cowork project.

Use an existing folder on your computer

If you select “Use an existing folder,” you’ll be prompted to pick a file to use as context for the new Cowork project:

After selecting a folder, you can name the new Cowork project, choose where to save it on your computer, add instructions, and attach any additional files. Click “Create” to start using your new project:


What's included in a project

Each project has its own:

  • Instructions — Add tone, formatting, or rules to help guide how Claude works on all tasks in the project.

  • Scheduled tasks — Set up recurring tasks that are specific to the project.

  • Context — Add a local folder, link a chat project, or paste in a URL for Claude to reference.

  • Memory — Claude remembers context from your work within the project.


Memory in projects

Memory is enabled for Cowork projects. This means Claude can remember context from tasks you've run in a project and apply it to future tasks in the same project. What Claude learns in one project doesn’t carry over to other projects.

A project also shares memory with your chats outside of projects. To keep a project’s memory fully separate, turn off "Use account memory" under Memory on the project's page.

For more information about how memory works, see Use Claude’s chat search and memory to build on previous context.


Share a project

Project sharing is available on Team and Enterprise plans. Projects on the new version (beta) can't be shared.

Cowork projects share the same way as projects in Claude. You can give people in your organization “Can view” or “Can edit” access, and change or remove that access later. Learn more about sharing projects.

Group sharing is also in beta for Enterprise plans; for more information, see Manage project visibility and sharing.


Archive a project

When you archive a project in Cowork:

  • The project's metadata is removed from the UI, but is not removed locally.

  • Any related files or folders stored on your computer are not affected.


Local projects moved to your Claude account

Claude Desktop moves projects you created from a folder on your computer into your Claude account automatically, and each project keeps its name. On Pro, Max, and Ultra plans, this happens in Claude Desktop. On Team and Enterprise plans, it happens once Chat and Cowork unified is on for you.

What moves to your Claude account:

  • The project’s name, description, and instructions, including any Google Drive links. If the project is linked to a project in Claude, its description and instructions go into that project instead.

  • A copy of the project’s memory, if memory is on for your account.

What stays on your computer:

  • The project’s folders and files. Nothing is uploaded or deleted.

  • Earlier sessions on this computer, which stay listed under the project in Claude Desktop.

After the move, the original local project no longer appears in your projects list.


Current limitations

  • Classic projects aren't available in Claude Code. The new version of projects (beta) works in Claude Code where it's turned on.

  • On Team and Enterprise plans without Chat and Cowork unified, projects you create from an existing folder on your computer stay on that computer and aren’t saved to your Claude account.

Did this answer your question?