Skip to main content

Let Claude use your computer in Cowork

Claude can now use your computer to complete tasks in Claude Cowork and Claude Code (refer to our Claude Code Docs for more information about this). When computer use is enabled and Claude doesn't have a connector or tool for what you need, it may navigate to your screen directly—clicking, typing, and opening apps just like you would. It can work in your browser, open files, and run your dev tools automatically, with no setup required other than enablement.

Availability

Computer use is in beta for Pro, Max, and Ultra plans. It’s available in Cowork and Claude Code in the Claude Desktop application for both macOS and Windows. This capability comes with risks—review Use Claude Cowork safely before using it.

The new Claude experience, which combines chat and Cowork, is rolling out to Pro, Max, and Ultra plans. On Team plans (in beta) and Enterprise plans, it's available where Chat and Cowork unified is turned on. If your message box no longer shows "Chat" and "Cowork" options, you have the new experience, and some steps in this article may look different. Learn more in Claude Cowork and chat are one Claude.


How computer use works with Cowork

In Cowork, Claude uses the most precise tool first. When you assign a task, Claude follows this order:

  1. Connectors. If a connector is available—like Gmail, Google Drive, Microsoft 365, or Slack—Claude uses it. This is the fastest and most reliable path.

  2. Browser. When there isn't a connector for the tool you need, Claude may work on your task in the browser built into the Claude Desktop app, or in your own Chrome browser through Claude in Chrome if that's your preferred browser. Learn more in Use the built-in browser in Claude Cowork.

  3. Screen interaction. Claude uses computer use to interact directly with your screen: clicking, typing, and navigating your desktop apps.

Claude typically prioritizes the fastest method. For example, pulling messages through your Slack connection takes seconds, but navigating Slack through your screen takes much longer and is more error-prone.


What you can do

Computer use lets Claude work with the apps and files on your machine. For example:

  • Pull together a competitive analysis using local files and connected tools, then compile it into a formatted report.

  • Open your phone simulator, interact with the app you developed, and find UX issues.

  • Navigate apps that don’t have connectors—like an internal dashboard or a specialized tool your team uses.

If your work involves a physical machine, Claude keeps working while you step away. Your computer just needs to be on.

On macOS (version 15 or later), Claude works in background windows, so you can keep using your computer while it runs. Claude doesn't take over your pointer or keyboard, and it generally waits if you're in the middle of typing. Claude asks for your permission the first time a task needs the full screen in each session before taking over.

Note: Working in the background is the default on macOS 15 or later. If you'd rather have Claude take over the screen while it works, go to the Computer use section in Settings > Capabilities (or, if it isn't there, Settings > System, under This computer) and set How Claude uses the apps you allow to "Full control."


Permissions and access

Claude asks for your permission before accessing each application. You’ll see a prompt and must approve before Claude can interact with that app. Some apps are off-limits by default.

Claude is trained to avoid risky operations—like transferring funds, modifying or deleting files, or handling sensitive data—and to flag signs of prompt injection. However, these safeguards aren't perfect, and Claude may occasionally act outside these boundaries.


Safeguarding personal data

When Claude uses computer use, Claude takes screenshots of your computer to understand how to navigate the screen and the apps to which you’ve given permission. This means Claude can see any information visible on your screen or those apps, including personal data, sensitive documents, or private information belonging to you or others.

Be mindful of what's visible when using Claude, especially on apps containing confidential information. Close files or apps with sensitive information before using computer use.

Claude is trained to avoid

  • Engaging in stock trading or investment transactions

  • Inputting sensitive data

  • Gathering or scraping facial images

These guardrails are part of how Claude is trained and instructed, but they aren't absolute. Don't rely on them as a substitute for blocking access to sensitive apps.

Recommendations

  • Do not give computer use permission access to sensitive apps (such as banking, healthcare, government).

  • Start with simple tasks like research or organizing rather than complex multi-step workflows.

  • Make sure your prompts are specific and carefully tailored to avoid Claude doing things you didn't intend.

What to avoid

We strongly advise against using computer use to manage or take actions on sensitive information including but not limited to:

  • Managing financial accounts or investments

  • Handling legal documents or contracts

  • Processing medical or health information

  • Interacting with apps containing personal information of others

Memory

Cowork in the cloud shares the memory you use in chat, so Claude can start from what it already knows about how you work. By default, Claude doesn't save topics some people consider sensitive, such as health information, unless you turn on Include sensitive topics in memory in Settings > Your Claude (or Settings > Memory in the older Settings layout). Some information is never saved, including government ID numbers, criminal history, financial account numbers, and immigration status. You can view, edit, and delete what Claude remembers at any time. Learn more about Claude's memory.


Safety

Computer use has no sandbox between Claude and your applications. Claude interacts directly with your desktop, apps, and browser—clicking, typing, and navigating your screen. We've built safeguards for this:

  • Per-app permissions. Claude asks before accessing each application, and some sensitive apps (investment and trading platforms, cryptocurrency) are blocked by default.

  • App blocklist. Prevent Claude from accessing certain apps by adding them to a blocklist. Any requests from Claude to use blocked applications will be automatically denied.

  • Action review. Our system scans for signs of prompt injection when Claude uses your computer, and Claude will ask permission before accessing new applications. You can stop Claude at any point. But this capability is still early, and attacks are constantly evolving—stay cautious.

That said, computer use is a new capability, and the threats it guards against are constantly evolving. Claude makes mistakes, and no safeguards are perfect. Start with apps you trust and monitor Claude’s work—especially early on. Note that actions taken in one app can impact other apps. For example, clicking a link in your email app might open it in Chrome, even if you haven’t explicitly granted Claude permission to use Chrome (we can prevent Claude from seeing the Chrome window but can’t stop the link from opening). We don't recommend for use on apps with sensitive data relating to your healthcare, finances, or other personal records.

For detailed safety guidance, see Use Cowork safely.


Current limitations

Computer use is in beta. Keep the following in mind:

  • Your desktop must be active. Your computer needs to be awake and the Claude Desktop app needs to be open for computer use to work.

  • Complex tasks sometimes need a second try. Computer use works well for many tasks, but may struggle with complex multi-step workflows.

  • Screen interaction is slower than connectors. When Claude works through your screen instead of a direct integration, tasks take longer. Where possible, connect the tools you use most.

  • Available for Pro, Max, and Ultra plans only. Team and Enterprise plans don’t have access to computer use at this time.


Get started with computer use

To start using computer use:

  1. Make sure you have the latest version of Claude Desktop. Download or update at claude.com/download.

  2. Open the desktop app and go to Settings > Capabilities. If there's no Computer use section there, go to Settings > System, under This computer.

  3. Find the Enable computer use toggle and turn it on.

  4. Open Cowork or Claude Code in the desktop app and start a session.

  5. Ask Claude to do something that involves an app on your computer. Claude will ask for permission to access the app before proceeding.

We’re sharing this early because it’s the kind of capability that gets better with real usage. If something doesn’t work as expected, use the in-app feedback button or reach out to [email protected].

Did this answer your question?