Skip to main content

Claude Enterprise: Seat type migration guide

Standard and Premium seats → Claude Enterprise usage-based seats

Overview

Anthropic is retiring the Standard and Premium seat types for Claude Enterprise and replacing them with a single Claude Enterprise seat with usage billed at API sticker price. Anthropic will manually migrate you to the new seat structure.

Warning: There will be a disruption at the time of transition. Your users may not be able to access Claude while Anthropic is migrating you to the new consumption model.

Key facts for this migration

  • With single-SKU consumption, seat tiers are no longer used to control which tools users can access. Instead, admins manage access through role-based access controls (RBAC). If your organization needs to restrict specific users' access to tools like Claude Code or Cowork, we recommend configuring your RBAC policies before migrating.

  • Seats will flip from Standard/Premium to Claude Enterprise. No admin action is required to trigger the change.

  • Same org, same account — Your company’s Claude Enterprise org (UUID) stays the same. No new org is created.

  • If your organization uses SCIM, see the SCIM provisioning section below for important considerations prior to migrating.

  • After the migration is complete, all employees (Primary Owner + Owners + Users) should log out and log back in to refresh the experience and ensure legacy settings are not cached.

  • Admin action recommended — review spend limits before migration, and SCIM group mappings and seat counts after the flip (see sections below).


What happens on migration date

On the day of migration, Anthropic will convert all Standard and Premium seats in your Claude Enterprise org to Claude Enterprise seats. Here is what will and will not change:

What changes

What stays the same

• Seat type labels: Standard/Premium → Claude Enterprise

• Billing line items will use new Claude Enterprise seat name

• SCIM group mapping labels may need updating (see below)

✅ Organization ID and UUID

✅ All user accounts and sessions

✅ SSO and domain verification

✅ Conversations, projects, memories

✅ Compliance API access and keys

✅ Admin roles and permissions

✅ Feature / capability toggles


Important: Review spend limits before migration

Spend limit behavior changes after migration in a few ways that admins should be aware of:

Org-level limits carry over. If your org had a spend limit on usage credits (e.g., $10,000), that limit stays in place after migration—but it now applies to all consumption, not just usage credits. Because of this, you may want to increase your limit before migration, especially if it was set to a low cap. When the org-level limit is hit, all users lose access. Think of this as your hard ceiling for spend controls.

A $0 org-level limit will block all access. If an admin previously set a $0 limit on usage credits, that $0 will persist—meaning users may be blocked immediately after migration. If users lose access unexpectedly, check your org-level spend limit settings first.

Per-user limits carry over and apply to all usage. Any spend limit set for an individual user stays in place after migration. On Standard and Premium seats, that limit only counts usage credits (called "extra usage" in your settings). On usage-based seats, it counts all of the user's usage. A user with a $0 limit will be blocked right after migration, and a user with a very low limit, such as $1, can be blocked soon after. Before migrating, go to Organization settings → Usage, review the limits under Spend limits by user, and raise any that won't cover a user's full usage. Group spend limits also stay in place and apply to all usage, so review those at the same time. If you've set a spend limit for the usage-based seat type, check that too.


Do admins need to reissue seats?

Short answer: No.

Seats convert in place. No invites need to be re-sent and seats do not need to be manually removed and re-added.

However, admins should verify the following after the flip:

1. Seat counts are correct — Go to Organization settings → Billing and confirm the number of Claude Enterprise seats matches your expectations.

2. User assignments are correct — Go to Organization settings → Members and spot-check that users are assigned the Claude Enterprise seat.

3. Budget caps carried over — Go to Organization settings → Usage and verify org-level and individual spend caps.

4. SCIM mappings are updated — If using SCIM with group mappings enabled, confirm group assignments reference the new seat type. (See SCIM section below.)


Assigning seats after the migration

Instructions below on how to purchase and manage seats.


SCIM provisioning

Before you migrate, confirm that all of your Claude Enterprise users are listed in your IdP. Once SCIM is enabled, the IdP is the source of truth for user accounts. Be mindful that Claude accounts are associated with user emails. If a user's email has changed in the IdP, they could lose Claude access.

Additionally, make sure every group that needs seats under the new consumption model is listed in the Enable group mapping table. You can find this at Organization settings → Organization and access → User provisioning → SCIM directory sync.

If you rename a group in your IdP, you must re-sync it in Organization settings → Organization and access → User provisioning → SCIM directory sync → Sync. If the group name in your IdP no longer matches what's configured in Claude.ai, members of that group will lose access to the organization until the group mappings are updated.

Detailed instructions on enabling SCIM here.


Spend limits

Claude Enterprise plans offer a hierarchical spend control system with three levels. Limits cascade — a user can never exceed the org level limits.

Level

Scope

Who sets it

1. Organization

Entire Claude Enterprise org

Primary Owner / Owner

2. Group controls

Groups with RBAC

Primary Owner / Owner

3. Individual

Specific user

Primary Owner / Owner

Make sure to implement spend limits at the organization, group, and individual levels. However, be careful with the Organization level, given all accounts will lose access to Claude Enterprise once that limit is hit.


End user experience

This migration is designed to be seamless for end users. Here is what they will and will not experience:

What users will notice

What users will NOT experience

  • Disruption at the time of transition. Users will not be able to access Claude while Anthropic is migrating you to the new model

  • Login/logout required post-migration

  • Their seat type label in their profile may say “Claude Enterprise” instead of “Standard” or “Premium”

  • No other visible changes to their Claude.ai experience

  • Loss of conversation history

  • Change to their projects or files

  • Change to active Claude Code sessions


Admin capabilities quick reference

Below is a breakdown of important admin features and capabilities.

Category

Capability

Documentation

Organization

Roles & permissions

Data & Privacy

Data retention controls

Data & Privacy

Audit logs

Data & Privacy

Usage analytics

Data & Privacy

Analytics API

Data & Privacy

Analytics API reference guide

Compliance

Compliance API

Identity

SSO configuration

Identity

SCIM provisioning

Roles and permissions

RBAC

Roles and permissions

RBAC

Roles and permissions

RBAC

Capabilities

Web search

Capabilities

Code execution & file creation

Capabilities

Enterprise Search

Capabilities

Claude in Chrome

Capabilities

Claude for Excel

Capabilities

Claude for PowerPoint

Capabilities

Cowork

Capabilities

Cowork plugins

Capabilities

Connectors

Connectors

Custom connectors with Remote MCP


Frequently asked questions

Will users lose their conversation history or projects?

No. All data—conversations, projects, memories, and uploaded files—is preserved through the migration.

Do users need to log out and back in?

Yes. After the migration is complete, all employees should log out and log back in to refresh the experience and ensure legacy settings are not cached.

Will our Compliance API keys stop working?

No. Compliance API access and all existing API keys continue to function. The Compliance API does not reference seat types.

Will our SSO or domain verification be affected?

No. SSO configuration and domain verification are org-level settings that are completely unaffected by the seat type rename.

How does this impact billing?

Billing line items will reflect the new seat type name (Claude Enterprise).

Did this answer your question?