Overview
Anthropic is retiring the Standard and Premium seat types for Claude Enterprise and replacing them with a single Claude Enterprise seat with usage billed at API sticker price. Anthropic will manually migrate you to the new seat structure.
Warning: There will be a disruption at the time of transition. Your users may not be able to access Claude while Anthropic is migrating you to the new consumption model.
Key facts for this migration
With single-SKU consumption, seat tiers are no longer used to control which tools users can access. Instead, admins manage access through role-based access controls (RBAC). If your organization needs to restrict specific users' access to tools like Claude Code or Cowork, we recommend configuring your RBAC policies before migrating.
Seats will flip from Standard/Premium to Claude Enterprise. No admin action is required to trigger the change.
Same org, same account — Your company’s Claude Enterprise org (UUID) stays the same. No new org is created.
If your organization uses SCIM, see the SCIM provisioning section below for important considerations prior to migrating.
After the migration is complete, all employees (Primary Owner + Owners + Users) should log out and log back in to refresh the experience and ensure legacy settings are not cached.
Admin action recommended — review spend limits before migration, and SCIM group mappings and seat counts after the flip (see sections below).
What happens on migration date
On the day of migration, Anthropic will convert all Standard and Premium seats in your Claude Enterprise org to Claude Enterprise seats. Here is what will and will not change:
What changes | What stays the same |
• Seat type labels: Standard/Premium → Claude Enterprise • Billing line items will use new Claude Enterprise seat name • SCIM group mapping labels may need updating (see below) | ✅ Organization ID and UUID ✅ All user accounts and sessions ✅ SSO and domain verification ✅ Conversations, projects, memories ✅ Compliance API access and keys ✅ Admin roles and permissions ✅ Feature / capability toggles |
Important: Review spend limits before migration
Spend limit behavior changes after migration in a few ways that admins should be aware of:
Org-level limits carry over. If your org had a spend limit on usage credits (e.g., $10,000), that limit stays in place after migration—but it now applies to all consumption, not just usage credits. Because of this, you may want to increase your limit before migration, especially if it was set to a low cap. When the org-level limit is hit, all users lose access. Think of this as your hard ceiling for spend controls.
A $0 org-level limit will block all access. If an admin previously set a $0 limit on usage credits, that $0 will persist—meaning users may be blocked immediately after migration. If users lose access unexpectedly, check your org-level spend limit settings first.
Per-user limits carry over and apply to all usage. Any spend limit set for an individual user stays in place after migration. On Standard and Premium seats, that limit only counts usage credits (called "extra usage" in your settings). On usage-based seats, it counts all of the user's usage. A user with a $0 limit will be blocked right after migration, and a user with a very low limit, such as $1, can be blocked soon after. Before migrating, go to Organization settings → Usage, review the limits under Spend limits by user, and raise any that won't cover a user's full usage. Group spend limits also stay in place and apply to all usage, so review those at the same time. If you've set a spend limit for the usage-based seat type, check that too.
Manage settings in Organization settings → Usage.
Do admins need to reissue seats?
Short answer: No.
Seats convert in place. No invites need to be re-sent and seats do not need to be manually removed and re-added.
However, admins should verify the following after the flip:
1. Seat counts are correct — Go to Organization settings → Billing and confirm the number of Claude Enterprise seats matches your expectations.
2. User assignments are correct — Go to Organization settings → Members and spot-check that users are assigned the Claude Enterprise seat.
3. Budget caps carried over — Go to Organization settings → Usage and verify org-level and individual spend caps.
4. SCIM mappings are updated — If using SCIM with group mappings enabled, confirm group assignments reference the new seat type. (See SCIM section below.)
Assigning seats after the migration
Instructions below on how to purchase and manage seats.
SCIM provisioning
Before you migrate, confirm that all of your Claude Enterprise users are listed in your IdP. Once SCIM is enabled, the IdP is the source of truth for user accounts. Be mindful that Claude accounts are associated with user emails. If a user's email has changed in the IdP, they could lose Claude access.
Additionally, make sure every group that needs seats under the new consumption model is listed in the Enable group mapping table. You can find this at Organization settings → Organization and access → User provisioning → SCIM directory sync.
If you rename a group in your IdP, you must re-sync it in Organization settings → Organization and access → User provisioning → SCIM directory sync → Sync. If the group name in your IdP no longer matches what's configured in Claude.ai, members of that group will lose access to the organization until the group mappings are updated.
Detailed instructions on enabling SCIM here.
Spend limits
Claude Enterprise plans offer a hierarchical spend control system with three levels. Limits cascade — a user can never exceed the org level limits.
Level | Scope | Who sets it |
1. Organization | Entire Claude Enterprise org | Primary Owner / Owner |
2. Group controls | Groups with RBAC | Primary Owner / Owner |
3. Individual | Specific user | Primary Owner / Owner |
Make sure to implement spend limits at the organization, group, and individual levels. However, be careful with the Organization level, given all accounts will lose access to Claude Enterprise once that limit is hit.
End user experience
This migration is designed to be seamless for end users. Here is what they will and will not experience:
What users will notice | What users will NOT experience |
|
|
Admin capabilities quick reference
Below is a breakdown of important admin features and capabilities.
Category | Capability | Documentation |
Organization | Roles & permissions | |
Data & Privacy | Data retention controls | |
Data & Privacy | Audit logs | |
Data & Privacy | Usage analytics | |
Data & Privacy | Analytics API | |
Data & Privacy | Analytics API reference guide | |
Compliance | Compliance API | |
Identity | SSO configuration | |
Identity | SCIM provisioning | |
Roles and permissions | RBAC | |
Roles and permissions | RBAC | |
Roles and permissions | RBAC | |
Capabilities | Web search | |
Capabilities | Code execution & file creation | |
Capabilities | Enterprise Search | |
Capabilities | Claude in Chrome | |
Capabilities | Claude for Excel | |
Capabilities | Claude for PowerPoint | |
Capabilities | Cowork | |
Capabilities | Cowork plugins | |
Capabilities | Connectors | |
Connectors | Custom connectors with Remote MCP |
Frequently asked questions
Will users lose their conversation history or projects?
No. All data—conversations, projects, memories, and uploaded files—is preserved through the migration.
Do users need to log out and back in?
Yes. After the migration is complete, all employees should log out and log back in to refresh the experience and ensure legacy settings are not cached.
Will our Compliance API keys stop working?
No. Compliance API access and all existing API keys continue to function. The Compliance API does not reference seat types.
Will our SSO or domain verification be affected?
No. SSO configuration and domain verification are org-level settings that are completely unaffected by the seat type rename.
How does this impact billing?
Billing line items will reflect the new seat type name (Claude Enterprise).