Skip to main content

Claude Code on Console to Enterprise migration

Claude Console (API) → Claude Enterprise

Overview

This guide is built for teams migrating from Console-based Claude Code access to Claude Enterprise. Note that individual users don’t need to migrate session history for CLI sessions since these are stored locally. You only need to provision Claude Enterprise accounts for each user, and then users should switch their login method from Console to Claude Enterprise.

Why migrate to Claude Enterprise

Claude Code on the Console API is a fast way to get developers started, but it leaves governance up to each individual machine. Claude Enterprise puts the same Claude Code your developers already use behind the controls that security, IT, and finance teams need to run it at scale. You get centralized identity and access through your existing IdP, server-managed settings that enforce tool, file, and MCP policies on every client without MDM, and granular spend caps that cascade from the org down to individual users.

Claude Enterprise adds rich analytics and audit logs (including contribution metrics like PRs and lines committed), custom data retention controls, and additional product surfaces—Claude Code on the web, mobile, and Slack (Claude Tag), plus Code Review—that aren't available on Console. And because Claude Enterprise is available via AWS Marketplace, procurement can run through the channel you already have.


Claude Enterprise compared to Console

Capability

Claude Console/API

Claude Enterprise

Claude Code on the web and mobile app

Claude Tag

Code Review

Enforce which tools Claude Code can use

❌ No native UI

*Settings can be pushed to developer machines via MDM (Jamf, Intune) or config management (Ansible, Puppet, etc.)

✅ Native UI to set managed-settings.json allow/deny rules

Block specific bash commands

❌ No native UI*

✅ Bash(curl:*), Bash(sudo:*), etc.

Prevent access to sensitive files

❌ No native UI*

✅ Read(.env), Read(./secrets/**)

Control which MCP servers are allowed

❌ No native UI*

✅ allowedMcpServers / deniedMcpServers

Deploy pre-approved MCP servers org-wide

❌ No native UI*

✅ managed-mcp.json

Force sandbox mode

❌ No native UI*

✅ sandbox.enabled

Disable --dangerously-skip-permissions

❌ No native UI*

✅ permissions.disableBypassPermissionsMode: disable

Disable auto mode

❌ No native UI*

✅ disableAutoMode: disable

Custom roles (RBAC)

✅ Scope feature access by group and delegate specific admin areas like billing, user management, and identity without granting the Owner role. Manage custom roles on Enterprise plans

Model governance

❌ No native UI*

✅ Set an organization default model for chat and Cowork from the admin console, and restrict Claude Code model selection with availableModels in managed settings. Set a default model for your organization

Audit logs

❌ No audit log support

🟡 Claude Code does have support for OpenTelemetry

🟡 Audit logs and the Compliance API, which includes audit log events. Transcripts of local CLI and Desktop sessions are available through the Compliance API for Enterprise plans.

Usage analytics

✅ Lines of code written, acceptance rate, daily active users, daily spend.

✅ Lines of code written, acceptance rate, daily active users, and month-to-date spend per member in Organization settings Usage.

Programmatic usage and cost reporting

✅ The Claude Enterprise Analytics API returns per-user engagement and Claude Code metrics (commits, pull requests, lines of code) plus usage and cost endpoints. The Admin API covers programmatic org management.

Contribution metrics

✅ Via the Claude Code Analytics API

✅ PRs created and lines of code committed with Claude Code assistance.

Granular spend controls

✅ Org and workspace limits, plus per-developer limits in Claude Code workspaces

✅ Org → Group → Individual, integrated with RBAC groups


SCIM provisioning

Here’s what your identity team needs to do:

  1. Update IdP group mappings — Create or repurpose IdP groups to map users to the Claude Enterprise organization. Enable group mappings to assign seats automatically.

  2. Ensure sufficient seats are purchased — Before triggering a SCIM sync, verify the Claude Enterprise org has enough seats available. Users without available seats will be set to “Unassigned” status.

  3. Confirm Claude Code access is enabled — Confirm Claude Code is enabled for the Enterprise organization in admin settings, and — if you scope features with custom roles or groups — that your developer groups are granted Claude Code access.

  4. Trigger a sync — Navigate to Organization settings → Organization and access, find Directory sync (SCIM), and click “Sync.” Note that this may be slow as this can trigger a big sync.

  5. Verify seat assignments — After sync, check Organization settings → Organization and access to confirm users landed on the correct seat type.

  6. Optional: Adjust Console org mappings — If some users should retain Console API access, keep their group mapped to the Console organization. Users can belong to both orgs simultaneously.

Note: Microsoft Entra SCIM changes sync every ~40 minutes. Use the “Sync” button to trigger on-demand after group changes.

If your Enterprise organization's SSO is configured as login-only, signing in does not create accounts — users must be invited manually. Enable JIT or SCIM provisioning before directing developers to log in. See Set up JIT or SCIM provisioning.


Spend limits

Claude Enterprise plans offer a hierarchical spend control system. Limits cascade—a user can never exceed the org limits.

Level

Scope

Who sets it

What it controls

1. Organization

Entire Enterprise org

Primary Owner / Owner

Maximum monthly spend across all seats and usage

2. Group controls

Groups with RBAC

Primary Owner / Owner

Spend limit for a group using RBAC

3. Individual

Specific user

Primary Owner / Owner

Spend limit for a single team member

How to set and edit spend limits

  1. Sign in as an Owner or Primary Owner.

  2. Set the Organization level limit — this is the global ceiling for all monthly spend.

  3. Set Group level limits — under the "By group" tab. See Manage groups and group spend limits on Enterprise plans.

  4. Set Individual level limits — find specific users in the Spending defaults section under the “By member” tab.

Owners can set limits to "unlimited," but all consumption is still billed. If a user on a consumption seat hits their limit, they cannot use Claude or Claude Code until the next billing period or until an admin increases their limit.


Issuing new seats and re-authentication

Adding seats

  1. Log in as Primary Owner or Owner.

  2. Click the pencil icon under Seats.

  3. Enter the new seat counts.

  4. Review and click “Upgrade” to confirm. New seats are prorated.

Assigning users to seats

  1. Click “Add member” (or “Bulk add” for multiple).

  2. Enter the user’s @ email address.

  3. Set role (User, Admin, Owner) and send invite.

For SCIM-provisioned users, seat assignment happens automatically based on group mappings. Users default to the highest-available seat tier if no group mapping is configured.

Re-authentication for Claude Code users

Developers currently authenticated against the Console org will need to re-authenticate against the Claude Enterprise organization:

  1. Remove any leftover Console credentials before logging in. Check for ANTHROPIC_API_KEY or ANTHROPIC_AUTH_TOKEN environment variables in shell profiles, dotfiles, and CI configs, and remove any apiKeyHelper setting. Also check for CLAUDE_CODE_OAUTH_TOKEN, ANTHROPIC_BASE_URL, and the CLAUDE_CODE_USE_BEDROCK / _VERTEX / _FOUNDRY flags — these also override or bypass /login. Credentials can also hide in the env block of Claude Code's own settings files (~/.claude/settings.json, and the .claude/settings*.json files in repos). If these remain, they silently take precedence over the new login: /login will appear to succeed, but usage continues billing to the old Console organization.

  2. In the terminal, run claude and then run /login to switch authentication method.

  3. Select “Claude account with subscription” as the login method.

  4. Choose the Claude Enterprise organization (not the Console org or a personal account).

  5. Authorize, return to the terminal, and run /status to confirm Claude Code shows your Enterprise organization.

CI and automation

Pipelines and scripts don't use /login. Either keep a Console org (and its API keys) for automation and migrate only interactive developer seats, or switch CI to an Enterprise credential: run claude setup-token while signed in to the Enterprise organization and set the printed token as CLAUDE_CODE_OAUTH_TOKEN in your CI environment. Don't remove CI credentials until one of these is in place.

Tip for IT: Deploy managed settings with forceLoginOrgUUID set to your Enterprise organization UUID as a standard part of every migration. Deliver the pin as an endpoint-managed file or MDM policy — server-managed settings only arrive after a user signs in, so they can't catch a wrong first login. If you also use server-managed settings, set forceLoginOrgUUID there too: the two channels don't merge. This blocks login to any other organization, and it turns the leftover-credential failure mode above from silent misbilling into a loud one: Claude Code refuses to start and tells the user that a leftover credential (ANTHROPIC_API_KEY, ANTHROPIC_AUTH_TOKEN, or apiKeyHelper) must be removed.

After validating the migration

Remove migrated developers from the Console org (or rotate their keys). Removal revokes their Console login tokens and disables their Claude Code workspace key, stopping further Console billing from interactive use. API keys they created in other Console workspaces are not disabled by removal — review and disable those separately. Don't remove members until you've confirmed Enterprise access works; there is no automated rollback.


Improvements in reporting

Moving from Console API to Claude Enterprise unlocks richer analytics for Claude Code usage:

Metric

Console API

Claude Enterprise

Token consumption

Lines of code accepted

Suggestion acceptance rate

PRs created with Claude Code assistance

✅ Via the Claude Code Analytics API

Lines of code committed with Claude Code assistance

✅ Via the Claude Code Analytics API

Spend limit notifications

✅ Notify-at-limit emails with configurable recipients

Threshold alerts

Month-to-date spend per member

Admin settings → Usage

Compliance audit trail

✅ The Compliance API includes audit log events. Transcripts of local CLI and Desktop sessions are available through the Compliance API for Enterprise plans.

All reporting is accessible from Analytics in the Claude admin panel. For programmatic access, the Claude Enterprise Analytics API returns per-user engagement metrics, Claude Code activity (commits, pull requests, lines of code), and usage and cost data. Analytics do not migrate: the Enterprise organization starts with fresh reporting history, and its Analytics/Admin API requires a new API key created in the Enterprise organization — Console keys don't carry over. Export any Console analytics you need for historical dashboards before cutover. Traffic that remains on Console API keys (for example CI) continues to appear only in Console reporting.


Managed policy settings — deep dive

This is the most significant upgrade for the security and IT teams. Server-managed settings allow centralized, enforceable control over what Claude Code can and cannot do across every developer’s machine. There are two ways to deliver them, and you don't need MDM to use the first one.

How it works

Claude Code reads configuration from a hierarchy of settings sources. The managed-settings.json file sits at the top and cannot be overridden by user or project settings:

Priority

Source

Scope

Who controls it

1 (Highest)

Managed settings (server-managed or endpoint-managed)

Enterprise-wide

Owner / Primary Owner (when pushed from the claude.ai admin console) or your IT/MDM team (when deployed as a file).

2

Command-line arguments

Session

Developer

3

.claude/settings.local.json

Project (personal)

Developer

4

.claude/settings.json

Project (shared, in Git)

Team

5 (Lowest)

~/.claude/settings.json

User (global)

Developer

Two ways to deliver managed settings

Server-managed settings (no MDM required): An Owner or Primary Owner defines settings in Organization settings Claude Code Managed settings in the admin console. Every Claude Code client signed in to the organization fetches them automatically at startup and polls hourly for updates. This is the right choice for organizations without device management infrastructure or with users on unmanaged devices. Learn more about server-managed settings.

Endpoint-managed settings: IT deploys settings directly to devices, either through native OS policies (macOS managed preferences or the Windows registry, via Jamf, Intune, Group Policy, etc.) or as a managed-settings.json file pushed to the system paths below. Protect the file with OS-level permissions so end users cannot modify it. On enrolled devices, this provides stronger guarantees than server-managed delivery because the OS prevents user tampering.

Note: Both channels occupy the same highest-priority tier and use the same JSON format, but they don't merge. The first source that delivers a non-empty configuration wins: server-managed settings are checked first, and if they deliver any keys at all, endpoint-managed settings are ignored entirely. Run /status to see which managed source is active.

File locations (endpoint-managed)

OS

Path

macOS

/Library/Application Support/ClaudeCode/managed-settings.json

Linux

/etc/claude-code/managed-settings.json

Windows

C:\Program Files\ClaudeCode\managed-settings.json

Key settings reference

These are the settings most relevant to a Console-to-Enterprise migration. Claude Code supports many more: for the complete, current list, see Claude Code settings.

Setting

Purpose

Example

permissions.deny

Block specific tools/commands org-wide

Bash(curl:*), Read(.env)

permissions.allow

Explicitly allow trusted commands

Bash(npm run test:*)

permissions.ask

Require user approval each time

Bash(rm:*)

permissions.disableBypassPermissionsMode

Prevent --dangerously-skip-permissions

"disable"

forceLoginOrgUUID

Restrict login to specific Enterprise org(s). Accepts one org UUID or an array; login to any other org is blocked. A single UUID also auto-selects that org at login.

"298e7cb2…"

forceLoginMethod

Force the login method (claudeai, console, or gateway). Recommended alongside forceLoginOrgUUID so users skip the account-type chooser, but not required for the org restriction to apply.

"claudeai"

allowedMcpServers

Allow only approved MCP servers, matched by name, command, or URL pattern

[{"serverName": "github"}]

deniedMcpServers

Blacklist specific MCP servers

[{"serverName": "filesystem"}]

allowManagedPermissionRulesOnly

Only permission rules from managed settings apply; users and projects can't add their own

true

allowManagedMcpServersOnly

Only the managed MCP allowlist applies; deny lists still merge from all sources

true

allowManagedHooksOnly

Only managed and admin-approved hooks run

true

enforceAvailableModels

Extends the availableModels allowlist to the Default model option

true

sandbox.enabled

Force sandbox mode

true

sandbox.allowUnsandboxedCommands

Block unsandboxed execution

false

cleanupPeriodDays

Retention period for local session data (transcripts and other application files). Default: 30 days

7

companyAnnouncements

Display messages to all Claude Code users

Array of strings

Deployment: Use your MDM tool (Intune, Jamf, SCCM, Puppet, etc.) to push managed-settings.json to all developer machines. Protect the file with OS-level permissions so end users cannot modify it.

Did this answer your question?