# Set up Code Review for Claude Code

Code Review analyzes your GitHub pull requests and posts findings as inline comments on the lines of code where it found issues. A fleet of specialized agents examine the code changes in the context of your full codebase, looking for logic errors, security vulnerabilities, broken edge cases, and regressions.

This article covers how to enable Code Review, configure review triggers, customize what gets flagged, and troubleshoot common setup issues.

**Note:** Code Review is available on Team and Enterprise plans. It isn’t available for organizations with zero data retention enabled. Code Review usage is billed separately through usage credits and doesn’t count against your plan’s included usage.

---

## How Code Review works

Once an organization enables Code Review, it can trigger automatically when a pull request opens, on every push, or only when someone manually requests a review. When a review runs, multiple agents analyze the diff and surrounding code in parallel. Each agent looks for a different class of issue, then a verification step checks results against actual code behavior to filter out false positives.

Findings are deduplicated, ranked by severity, and posted as inline comments on the specific lines where issues were found. If no issues are found, Claude posts a short confirmation comment on the PR. Reviews don’t approve or block your PR, so existing review workflows stay intact.

Reviews scale in cost with PR size and complexity, completing in 20 minutes on average.

### Severity levels

Each finding is tagged with a severity level:

| **Marker** | **Severity** | **Meaning**                                                        |
| ---------- | ------------ | ------------------------------------------------------------------ |
| 🔴          | Normal       | A bug that should be fixed before merging                          |
| 🟡          | Nit          | A minor issue, worth fixing but not blocking                       |
| 🟣          | Pre-existing | A bug that exists in the codebase but wasn’t introduced by this PR |

Findings include a collapsible extended reasoning section you can expand to see why Claude flagged the issue and how it verified the problem.

### What Code Review checks

By default, Code Review focuses on correctness: bugs that would break production, not formatting preferences or missing test coverage. You can expand what it checks by adding guidance files to your repository.

---

## Set up Code Review

The steps below cover setup for repositories on github.com. If your repositories are on a self-hosted GitHub Enterprise Server (GHES) instance, see **[Claude Code with GitHub Enterprise Server](https://code.claude.com/docs/en/github-enterprise-server)** for the full setup guide.

Owners and Primary Owners of Team and Enterprise plans can enable Code Review once for the organization and select which repositories to include. In addition to an owner role within your Claude organization, you’ll need permission to install GitHub Apps in your GitHub organization.

1. Go to **[Organization settings > Claude Ship](https://claude.ai/admin-settings/claude-ship)**.

2. Turn on the switch under Review, then click "Turn on." If a "Connect GitHub" window opens, click "Connect" and authorize Claude on GitHub. If Code Review turns on right away and no other window opens, your organization has already linked the Claude GitHub App or added repositories. To add repositories, click "Add" above the repositories table.

3. Follow the prompts to install the Claude GitHub App to your GitHub organization. The app requests read and write permissions for contents, issues, and pull requests.

4. Choose which repositories to enable for Code Review. If you don’t see a repository, confirm you gave the Claude GitHub App access to it during installation.

5. Set a review trigger for each repository using the **Review Behavior** dropdown (see the next section for details on each option).

To verify setup, open a test PR. If you chose an automatic trigger, a check run named **Claude Code Review** should appear within a few minutes. If you chose Manual, comment “@claude review” on the PR to start the first review.

---

## Choose a review trigger

After setup, the **Code Review** section shows your repositories in a table. For each repository, choose when reviews run:

- **Once after PR creation:** The review runs once when a PR is opened or marked ready for review.

- **After every push:** The review runs on every push to the PR branch, catching new issues as the PR evolves. Claude auto-resolves threads when you fix previously flagged issues. This runs the most reviews and costs the most.

- **Manual:** Reviews start only when someone comments “@claude review” on a PR. Useful for high-traffic repos where you want to select which PRs get reviewed.

The repositories table also shows the average cost per review for each repo based on recent activity.

---

## Manually trigger reviews

Comment "@claude review" on a pull request to start a single review without opting that PR into push-triggered reviews. This works regardless of the repository's configured trigger.

Comment "@claude review always" to start a review and opt that PR into push-triggered reviews going forward. Comment "@claude review stop" to turn them off.

For the comment to trigger a review:

- Post it as a top-level PR comment, not an inline comment on a diff line.

- Put “@claude review” at the start of the comment.

- You must have write access to the repository.

- The PR must be open and not a draft.

If a review is already running, the request is queued until the in-progress review completes.

---

## Customize reviews

Code Review reads two files from your repository to guide what it flags. Both are additive on top of the default correctness checks.

### CLAUDE.md

Code Review reads your repository’s CLAUDE.md files and treats newly introduced violations as nit-level findings. If your PR changes code in a way that makes a CLAUDE.md statement outdated, Claude flags that the docs need updating too.

Claude reads CLAUDE.md files at every level of your directory hierarchy, so rules in a subdirectory’s CLAUDE.md apply only to files under that path.

### REVIEW.md

Add a REVIEW.md file to your repository root for review-specific rules. Use it to encode:

- Company or team style guidelines

- Language- or framework-specific conventions not covered by linters

- Things Claude should always flag (for example, “any new API route must have an integration test”)

- Things Claude should skip (for example, “don’t comment on generated code”)

Claude auto-discovers REVIEW.md at the repository root. No configuration is needed.

---

## Pricing and usage

Code Review is billed based on token usage. Each review averages $15–25 in cost, scaling with PR size, codebase complexity, and how many issues require verification.

Code Review usage is billed separately through usage credits and doesn’t count against your plan’s included usage. The review trigger you choose affects total cost:

- **Once after PR creation** runs once per PR.

- **After every push** runs on each push, multiplying cost by the number of pushes.

- **Manual** incurs no cost until someone comments “@claude review.” That comment runs one review. Additional pushes to the PR trigger reviews automatically only after someone comments "@claude review always."

Costs appear on your Anthropic bill regardless of whether your organization uses AWS Bedrock or Google Vertex AI for other Claude Code features.

To set a monthly spend cap, go to **[Organization settings > Usage](https://claude.ai/admin-settings/usage)** and configure the limit for the Claude Code Review service.

Monitor spend via the weekly cost chart in the analytics dashboard or the per-repo average cost column in admin settings.

### View usage

Go to the **[Code Review analytics dashboard](https://claude.ai/analytics/code-review)** to see activity across your organization. The dashboard shows:

- **PRs reviewed:** Daily count of pull requests reviewed over the selected time range.

- **Cost weekly:** Weekly spend on Code Review.

- **Feedback:** Count of review comments that were auto-resolved because someone addressed the issue.

- **Repository breakdown:** Per-repo counts of PRs reviewed and comments resolved.

---

## Troubleshooting

### Repositories don’t appear after installing the GitHub App

If you’ve installed the Claude GitHub App but your repositories don’t appear in the admin panel:

1. Confirm the Claude GitHub App has access to the repositories you expect. Go to your GitHub organization’s settings, find the Claude GitHub App under **Installed GitHub Apps**, and check whether it has access to all repositories or only selected ones.

2. If your organization uses GitHub Enterprise Cloud with Enterprise Managed Users (EMU), authorize Claude while you're signed in with your managed account and have an active SSO session. There's no separate enterprise-level approval step.

3. Try disconnecting and reconnecting your GitHub account in Claude. Go to **[your connectors](https://claude.ai/customize/connectors/yours)**, disconnect GitHub, and connect it again. Which repositories the App can access is managed on GitHub's side, covered in step 1.

4. If the issue persists, **[contact our Support team](https://support.claude.com/en/articles/9015913-how-to-get-support)** with your organization name and GitHub organization name so we can investigate.

### Code Review doesn’t start on a new PR

If no check run appears after opening a PR:

- Confirm the repository is listed and enabled in your admin settings.

- Check the review trigger setting. If it’s set to Manual, you’ll need to comment “@claude review” on the PR to start a review.

- Make sure the PR isn’t a draft. Code Review doesn’t run on draft PRs.

- Verify the Claude GitHub App still has access to the repository in your GitHub organization’s settings.

### GitHub Enterprise Cloud with IP restrictions

If your GitHub Enterprise Cloud organization restricts access by IP address, the Claude GitHub App may be unable to access your repositories. To fix this, **[enable IP allow list inheritance for installed GitHub Apps](https://docs.github.com/en/enterprise-cloud@latest/organizations/keeping-your-organization-secure/managing-security-settings-for-your-organization/managing-allowed-ip-addresses-for-your-organization#allowing-access-by-github-apps)** in your GitHub enterprise settings. The Claude GitHub App registers its IP ranges, so enabling this setting allows access without manual configuration. To **[add the ranges to your allow list manually](https://docs.github.com/en/enterprise-cloud@latest/organizations/keeping-your-organization-secure/managing-security-settings-for-your-organization/managing-allowed-ip-addresses-for-your-organization#adding-an-allowed-ip-address)** instead, or to configure other firewalls, see the **[Anthropic API IP addresses](https://platform.claude.com/docs/en/api/ip-addresses)**.

### GitHub Enterprise Server (self-hosted)

Self-hosted GitHub Enterprise Server (GHES) is supported through a separate setup flow. See **[Claude Code with GitHub Enterprise Server](https://code.claude.com/docs/en/github-enterprise-server)** for full instructions.

Common GHES setup issues:

- **"Public cannot be private" error during setup:** Your GHES hostname must resolve to a publicly routable IP address. Code Review reaches your server over the internet, so internal or private network addresses won't work. Update DNS or your network configuration so the hostname resolves to a public IP, then retry.

- **GitHub Enterprise Cloud with Data Residency is a different product.** GitHub Enterprise Cloud with data residency (.ghe.com) is also supported. An Owner follows the GitHub Enterprise Server admin setup and enters the `ghe.com` hostname.

---

## Frequently asked questions

### Is Code Review available as a capability when creating a custom role?

No, Code Review is not available to add to a **[custom role](https://support.claude.com/en/articles/13930452-manage-custom-roles-on-enterprise-plans)** at this time.

---

## Related resources

- **[Plugins](https://code.claude.com/docs/en/discover-plugins)** — Browse the plugin marketplace, including a code-review plugin for running on-demand reviews locally before pushing.

- **[GitHub Actions](https://code.claude.com/docs/en/github-actions)** — Run Claude in your own GitHub Actions workflows for custom automation beyond Code Review.

- **[GitLab CI/CD](https://code.claude.com/docs/en/gitlab-ci-cd)** — Self-hosted Claude integration for GitLab pipelines.