# Buy usage bundles

You can pre-purchase usage credits in bundles and save up to 30% compared to standard usage credit rates. Larger bundles come with bigger discounts, and your balance works across Claude, Claude Code, Claude Cowork, and third-party products.

Usage bundles are available on Pro, Max, Ultra, and Team plans

---

## Where your balance works

Your usage bundle balance is a single pool that applies across Claude, Claude Desktop, Claude Mobile (iOS and Android), Claude Code, Cowork, and third-party products that use your Claude account.

## Available bundles

The discount you receive depends on the bundle size you purchase. Bigger bundles save you more.

| **Bundle** | **Discount** | **You pay** |
| ---------- | ------------ | ----------- |
| $50        | 10%          | $45         |
| $250       | 20%          | $200        |
| $1000      | 30%          | $700        |

Individual Pro, Max, and Ultra plan subscribers can purchase up to $2000 worth of discounted bundles per month. Any usage beyond this limit is billed at standard rates.

On Team plans, Owners and Primary Owners can purchase up to $3000 worth of discounted bundles per month. Any usage beyond this limit is billed at standard rates.

Price and plans are subject to change at Anthropic's discretion.

---

## How to buy usage bundles

You'll need usage credits enabled before you can purchase bundles. If you haven't set up usage credits yet, see the relevant guide for your plan:

- **[Manage usage credits for paid Claude plans](https://support.claude.com/en/articles/12429409-manage-extra-usage-for-paid-claude-plans)** (Pro, Max, and Ultra)

- **[Manage usage credits for Team and seat-based Enterprise plans](https://support.claude.com/en/articles/12005970-manage-extra-usage-for-team-and-seat-based-enterprise-plans)** (Team)

Once usage credits are enabled:

1. Navigate to **[Settings > Usage](https://claude.ai/settings/usage)**.

2. Click "Buy usage."

3. Select a bundle size.

4. Confirm your purchase. The discount is applied automatically at checkout.

Your bundle balance appears in your usage dashboard and draws down as you use Claude beyond your plan's included limits.

## Expiration and refunds

Bundle purchases are non-refundable. When a bundle expires depends on your plan and where you live. For more information, see **[usage credit expiration and refunds](https://support.claude.com/en/articles/12429409)** for Pro, Max, and Ultra plans, or **[managing usage credits for Team and seat-based Enterprise plans](https://support.claude.com/en/articles/12005970)**.

---

## Frequently asked questions

### What happens if I reach the monthly purchase cap?

You can still use usage credits beyond the cap, but any additional usage is billed at standard usage credit rates without a discount.

### Can I buy multiple bundles in the same month?

Yes. You can purchase as many bundles as you'd like up to your monthly limit ($2000 in value for Pro, Max, and Ultra plans, $3000 in value for Team plans).

### Do usage bundles replace my plan's included usage?

No. Your plan's included usage works the same as before. Bundle credits only apply after you've exceeded your plan's limits and are using usage credits.