Skip to main content

Browse skills, connectors, and plugins in one directory

Our unified directory brings skills, connectors, and plugins together in one place so you can find and install everything that customizes Claude without switching between separate menus. On Team and Enterprise plans, the directory is also where skills and plugins published to your organization appear.


Access the directory

  1. Open Claude or Claude Desktop

  2. Click "Customize" or "Plugins" in the left sidebar. On the web, you can also go to the Customize page (claude.ai/customize).

  3. Click on the tab you want to view: Skills, Connectors, or Plugins.

  4. Open the Discover tab.

Skills

To open the Skills directory, go to Customize > Skills, click the “+” button, then “Browse skills.” Click the “Add” button on any skill to add it to your skills list. Once installed, the skill appears in Customize > Skills and is enabled by default, so Claude can use it automatically when relevant. You can toggle it off at any time, but the skill stays in the directory so you can re-enable it later.

Skills you install from the directory are view-only. You can use them, but you can't edit their contents. If you want to change how a skill works, download a copy, modify it, and upload it as your own.

On Team and Enterprise plans, the "Your organization" tab lists skills available to your entire organization. This includes skills that owners have provisioned centrally and skills that colleagues have published to the organization. You can't fully delete these skills from your list. Only an organization owner can remove them from the directory.

Note: Skills and plugins shared with you directly by a colleague don’t appear in the directory, they go straight to your skills list. See Use skills in Claude and Use plugins in Claude for details on how shared skills and plugins work.

Connectors

The connectors tab shows the same catalog of services you can connect Claude to, now in the unified view. Click "Connect" on any service to start the authentication flow. For more on connecting and managing services, see Use connectors to extend Claude’s capabilities.

Plugins

The Discover tab in Customize > Plugins shows available plugins, including any your organization has distributed through a marketplace. Plugins a colleague has shared with you directly are listed under Shared with you in Customize > Plugins.

Select a plugin, then click "Add." The plugin is saved to your account. Its skills and commands are available in chat (on the web and the Chat tab in Claude Desktop), in Cowork, and in Claude Code sessions signed in with the same Claude account. To take a plugin off your account later, open it and select "Remove."

For organization owners

Whether people can publish to the directory depends on your Publishing setting. To let people in your organization publish skills to the directory, set Publishing to Open or Requires review in Organization settings > Plugins & skills in the “Policy” tab. The separate Skill sharing lets people share skills and plugins with specific colleagues without publishing to the directory.

For full details on configuring sharing and provisioning skills centrally, see Provision and manage skills for your organization.

Did this answer your question?