Skip to main content

Identity verification on Claude

Being responsible with powerful technology starts with knowing who is using it. Identity verification helps us prevent abuse, enforce our usage policies, and comply with legal obligations.

We are rolling out identity and business verification for a few use cases, and you might see a verification prompt when accessing certain capabilities, as part of our routine platform integrity checks, or other safety and compliance measures.

We only use your verification data to confirm who you are and not for any other purposes.

How are we verifying?

We selected Persona Identities as our verification partner based on the strength of their technology, privacy controls, and security safeguards. Follow the steps below to complete your identity or business verification process.

What you'll need

If you are verifying as an individual, have these ready:

  • A valid government-issued photo ID: the physical document, in hand

  • A phone with a camera: you may be asked to take a live selfie with your phone

If you are verifying on behalf of an organization, have these ready:

  • Identifying information about your organization: legal name, address, and business registration number

  • A valid government-issued photo ID: the physical document, in hand

  • A phone with a camera: you may be asked to take a live selfie with your phone

Accepted ID types

Original, physical government-issued photo IDs from most countries are acceptable. Common examples include:

  • Passport

  • Driver's license or state/provincial ID card

  • National identity card

Your ID must be issued by a government, clearly legible, undamaged, not expired, and include a photo of you.

The following are not acceptable:

  • Photocopies, screenshots, scans, or photos of a photo

  • Digital or mobile IDs (such as mobile driver's licenses)

  • Non-government IDs: student IDs, employee badges, library cards, bank cards

  • Temporary paper IDs

How your data is protected

We know that identity verification can be a meaningful ask, and we've designed this process to protect your information at every step.

  • Anthropic is the data controller for your verification data. That means we set the rules for how it's used and how long it's kept.

  • Our fraud prevention partners are contractually limited in how they can use your data—only to provide and support verification and fraud prevention—and to protect it with industry-standard security controls.

  • Your ID and selfie are collected and held by Persona, not on Anthropic's systems. Anthropic can access verification records through Persona’s platform when needed—for example, to review an appeal—but we don't copy or store those images ourselves. All data passing through and to Persona is encrypted in transit and at rest.

For full details on how we handle personal data, see our Privacy Policy.

What we're not doing

  • We are not using your identity data to train our models. Verification data is used solely to confirm who you are and to meet our legal and safety obligations.

  • We are not collecting more than we need. We ask for the minimum information required to verify your identity.

  • We are not sharing your identity data with anyone else. Verification data stays between you, Anthropic, and our fraud prevention partners, except where legally required to respond to valid legal processes. Your verification data is never shared with third parties for marketing, advertising, or any purpose unrelated to verification and compliance.

What if my verification fails?

Verification can fail for a number of reasons: a blurry photo, an unreadable document, an expired ID, an incorrect registration number, or a technical issue.

If your verification is unsuccessful:

  1. Try again. You'll have multiple attempts within the verification flow—most failures are resolved by retaking the photo in better lighting, removing or using a different government-issued photo ID.

  2. Check your document. Make sure your ID is undamaged and clearly legible.

  3. Contact us. If you've used your attempts and still can't verify, reach out to us via this help form and we'll take a look.

Why did my account get banned after verification?

As part of our safety processes, we may ban an account for a variety of reasons, including repeated violations of our Usage Policy or Terms of Service.

If you feel your account has been wrongly banned, please fill out the appeal form with your account information so our Safeguards team can further investigate why your account was disabled.

Questions?

If you have questions about identity verification, your data, or the verification process, reach out to us via this help form.

Did this answer your question?