# Configure a custom OpenTelemetry collector for Office agents

You can route full audit telemetry from Office agents to your own OpenTelemetry (OTEL) collector. This gives your organization complete control over retention, encryption, and integration with your SIEM or observability platform.

This guide covers how to enable a custom collector, what data you'll receive, and the full span schema reference.

Custom OTEL collectors are available to Claude Enterprise organizations and to direct-provider deployments (Amazon Bedrock, Google Vertex AI, or a gateway).

## What you'll receive

When you configure a custom collector, Office agents send trace data covering every user turn. Each turn produces a tree of spans capturing the prompt, model calls, tool executions, file uploads, and context compaction events.

Your collector receives all span attributes, including those carrying user-generated content (prompt text, tool inputs and outputs, document URLs, and filenames). No attributes are redacted or filtered. Assistant response text is not included in the emitted span data. Your organization owns this data.

**Important:** Metrics aren't sent to custom collectors. The `office_agent.*` counter namespace routes to Anthropic only. However, every counter increment also appears as a span event on the active span, so the same signals are available in your traces.

Telemetry is sent via OTLP/HTTP to your endpoint at `{your_url}/v1/traces`. gRPC isn't supported because the add-in runs in an Office WebView.

---

## Enable a custom collector

Setup differs depending on how your organization authenticates with Claude.

**Important:** When a custom endpoint is configured, telemetry goes exclusively to your collector. Spans aren't dual-sent to Anthropic.

### Claude Enterprise (OAuth) organizations

An organization administrator sets the collector endpoint in the Claude.ai admin console under **[Organization settings > Office agents](https://claude.ai/admin-settings/office-agents)**. The setting applies organization-wide.

| **Setting**     | **Description**                                                                                |
| --------------- | ---------------------------------------------------------------------------------------------- |
| `otlp_endpoint` | Base URL of your OTLP collector. The add-in appends /v1/traces. HTTPS strongly recommended.    |
| `otlp_headers`  | Optional authentication headers, formatted per the OpenTelemetry spec: key1=value1,key2=value2 |

The protocol must be HTTP-based OTLP. gRPC is rejected at configuration time.

### Direct provider deployments (Amazon Bedrock, Google Vertex AI, gateway)

For deployments that authenticate against your own model provider rather than Claude.ai, the collector endpoint is supplied through one of three configuration channels. All three use the same two keys.

**Recommended:** Use the **[claude-for-msft-365-install plugin](https://github.com/anthropics/financial-services/tree/main/claude-for-msft-365-install)** for Claude Code. It walks you through generating the manifest, registering Entra extension attributes, and standing up a bootstrap endpoint with `otlp_endpoint` and `otlp_headers` pre-wired. The three channels below are documented for reference and manual setup.

| **Key**         | **Format**              | **Description**                                                                                                       |
| --------------- | ----------------------- | --------------------------------------------------------------------------------------------------------------------- |
| `otlp_endpoint` | HTTPS URL               | Base URL of your OTLP collector. The add-in strips any trailing slash and appends /v1/traces.                         |
| `otlp_headers`  | key1=value1,key2=value2 | Optional authentication headers. Same format as the OpenTelemetry OTEL\_EXPORTER\_OTLP\_HEADERS environment variable. |

If `otlp_endpoint` is unset or empty, no custom collector is configured and the add-in falls back to default behavior.

**Note:** These configuration channels apply to Microsoft Office deployments only. Google Workspace add-ins are configured separately.

**Channel 1: Manifest URL parameter**

Append the keys as query string parameters to the taskpane URL in your custom add-in manifest:

`https://<addin-host>/taskpane.html?otlp_endpoint=https://otel-collector.your-domain.com&otlp_headers=Authorization=Bearer%20<token>`

URL-encode the values. This applies the configuration to every user who installs the manifest.

**Channel 2: Azure Entra ID directory extension**

For per-user configuration, register the keys as Entra ID directory extension attributes and assign them via Microsoft Graph. The add-in reads them from the user's ID token using Nested App Authentication (NAA).

The claim names in the issued ID token follow Azure's directory extension format:

| **Claim**            | **Maps to**     |
| -------------------- | --------------- |
| `extn.otlp_endpoint` | `otlp_endpoint` |
| `extn.otlp_headers`  | `otlp_headers`  |

Set these per-user with a Graph PATCH against the user object. Azure encodes directory extension values as single-element arrays in the ID token; the add-in unwraps them automatically. This channel requires `entra_sso=1` in the manifest URL parameters to enable NAA token acquisition.

**Channel 3: Bootstrap endpoint response**

If your deployment uses a bootstrap endpoint (a JSON endpoint your organization hosts that the add-in calls at startup), include the keys in the response body:

```
{
  "otlp_endpoint": "https://otel-collector.your-domain.com",
  "otlp_headers": "Authorization=Bearer <token>"
}
```

The bootstrap endpoint URL itself is configured via `bootstrap_url` in either the manifest URL parameters or an Entra `extn.bootstrap_url` claim. If an Entra ID token was acquired, it is passed to the bootstrap endpoint as a Bearer authorization header so your endpoint can authenticate the user before returning per-user configuration.

**Precedence**

When multiple channels supply a value, later channels override earlier ones: manifest parameters are read first, then Entra claims, then the bootstrap response. The bootstrap response wins.

If you haven't already, the fastest path is the **[claude-for-msft-365-install plugin](https://github.com/anthropics/financial-services/tree/main/claude-for-msft-365-install)**.

---

## Deployment modes

Custom collector export is available on both deployment modes:

- Claude.ai Enterprise (OAuth): full audit trail including user identity (`user.email`, `user.account_uuid`, `organization.id`), MCP server metadata, and file upload records.

- Direct provider (Bedrock, Vertex AI, gateway): core audit trail (prompts, tool inputs and outputs, document URLs) but no user identity, no MCP metadata, and no file upload spans. User attribution requires correlating `session.id` against your own identity provider logs.

The core audit payload is identical in both modes. Direct provider deployments lack Claude.ai account context, so attributes derived from the Claude.ai user or organization profile are absent. See the `[claude.ai-only]` tags in the span schema below for the complete list.

## Surface and vendor labels

Every span includes two labels identifying which Office application and platform generated it. Use these as your primary dimensions for filtering and dashboards.

| **Label**       | **Values**                                                    |
| --------------- | ------------------------------------------------------------- |
| `agent.surface` | sheet (Excel), doc (Word), slide (PowerPoint), mail (Outlook) |
| `agent.vendor`  | m (Microsoft)                                                 |

---

## Span reference

Each user turn produces a parent/child tree of up to five span types. Attributes marked [content] carry user-generated data; these form your audit payload. Attributes marked [`claude.ai-only`] are populated only when the user signs in with a Claude account; they are absent on Bedrock, Vertex AI, and gateway deployments. Absent attributes are omitted from the span entirely (no key with a null value).

The `file.upload` span and all `mcp.*` attributes are also [`claude.ai-only`], since file upload and MCP server connections are Claude platform features.

For direct provider deployments, user identity should be correlated via `session.id` and `document.url`, joined against your identity provider's session logs.

### Resource attributes

These attributes appear on every span:

| **Attribute**     | **Description**           |
| ----------------- | ------------------------- |
| `service.name`    | Fixed value: office-agent |
| `service.version` | Fixed value: 1.0.0        |
| `git.sha`         | Build commit identifier   |

### agent.query (root span)

One span per user turn. This is the root of the span tree and carries session identity, document context, and MCP server status. SpanKind: INTERNAL.

| **Attribute**                                 | **Description**                                                    |
| --------------------------------------------- | ------------------------------------------------------------------ |
| `agent.surface`                               | sheet \| doc \| slide \| mail                                      |
| `agent.vendor`                                | m                                                                  |
| `user.message [content]`                      | The user's prompt (first 4000 characters)                          |
| `session.id`                                  | Opaque session identifier                                          |
| `user.email [claude.ai-only]`                 | User's email address                                               |
| `user.bucket [claude.ai-only]`                | Deterministic hash bucket (SHA-256 of email, mod 30)               |
| `user.account_uuid [claude.ai-only]`          | Claude account UUID                                                |
| `document.url [content]`                      | URL of the open Office document                                    |
| `organization.id [claude.ai-only]`            | Claude organization UUID                                           |
| `org.rate_limit_tier [claude.ai-only]`        | Claude subscription tier                                           |
| `org.type [claude.ai-only]`                   | Claude organization type                                           |
| `agent.selected_model`                        | Model selected by the user for this session                        |
| `office.platform`                             | PC \| Mac \| OfficeOnline \| iOS \| Android \| Universal           |
| `office.version`                              | Office build number                                                |
| `mcp.configured_count [claude.ai-only]`       | Number of MCP servers configured                                   |
| `mcp.connected_count [claude.ai-only]`        | Number of MCP servers successfully connected                       |
| `mcp.failed_count [claude.ai-only]`           | Number of MCP servers that failed to connect                       |
| `mcp.fetch_status [claude.ai-only]`           | success \| error \| timeout \| no\_auth \| not\_attempted          |
| `mcp.fetch_duration_ms [claude.ai-only]`      | MCP registry fetch duration                                        |
| `mcp.fetch_http_status [claude.ai-only]`      | MCP registry fetch HTTP status code                                |
| `mcp.servers [content] [claude.ai-only]`      | Serialized MCP server details (names, tool counts, error messages) |
| `file.upload.count [claude.ai-only]`          | Number of files attached to this turn                              |
| `file.upload.total_bytes [claude.ai-only]`    | Total bytes uploaded                                               |
| `file.upload.image_count [claude.ai-only]`    | Number of image attachments                                        |
| `file.upload.document_count [claude.ai-only]` | Number of document attachments                                     |
| `file.upload.other_count [claude.ai-only]`    | Number of other attachments                                        |
| `error.name`                                  | Exception class name (present on failure)                          |
| `agent.query_phase`                           | Phase at which the query failed (present on failure)               |

### agent.stream

One span per API call to Claude, as a child of the query span. SpanKind: CLIENT.

| **Attribute**           | **Description**                                                 |
| ----------------------- | --------------------------------------------------------------- |
| `model`                 | Model ID used for this call                                     |
| `max_tokens`            | Maximum output tokens requested                                 |
| `agent.message_count`   | Number of messages in the conversation at stream start          |
| `input_tokens`          | Input tokens billed (from API response)                         |
| `output_tokens`         | Output tokens billed (from API response)                        |
| `cache_read_tokens`     | Tokens served from prompt cache                                 |
| `cache_creation_tokens` | Tokens written to prompt cache                                  |
| `stop_reason`           | end\_turn \| tool\_use \| max\_tokens \| etc.                   |
| `request_id`            | Anthropic API request-id header, usable for support correlation |

**Note on prompt caching:** The add-in requests prompt caching unconditionally. The `cache_read_tokens` and `cache_creation_tokens` attributes are set from the provider's API response and are omitted when the response doesn't include them. Prompt caching is available for Claude Platform; as of this writing, Amazon Bedrock and Google Vertex AI don't yet return these fields through the client the add-in uses. When support lands on your provider, these attributes will begin appearing automatically.

### agent.tool_execution

One span per tool call, as a child of the stream span. SpanKind: INTERNAL. This is the primary record of what actions the model took against the document.

| **Attribute**           | **Description**                                                                 |
| ----------------------- | ------------------------------------------------------------------------------- |
| `tool_name`             | Tool identifier (e.g. get\_cell\_ranges, execute\_office\_js, edit\_slide\_xml) |
| `tool.id`               | Unique ID of this tool invocation                                               |
| `tool.caller`           | server \| client                                                                |
| `tool.owner`            | first\_party \| mcp \| server                                                   |
| `tool.read_write`       | read \| write \| read\_write                                                    |
| `tool.accept_decision`  | manual \| auto\_accept \| deferred                                              |
| `tool.input [content]`  | Serialized tool input (first 4000 characters)                                   |
| `tool.success`          | Boolean                                                                         |
| `tool.output [content]` | Serialized tool output (first 4000 characters)                                  |
| `tool.output_chars`     | Full output length in characters (use to detect truncation)                     |
| `tool.error_type`       | Error classification (present on failure)                                       |
| `sheet.cells_read`      | Cells read (sheet surface only)                                                 |
| `sheet.cells_written`   | Cells written (sheet surface only)                                              |
| `sheet.cells_copied`    | Cells copied (sheet surface only)                                               |

**Note:** The `tool.accept_decision` attribute records how the permission decision was made: `manual` (the user approved this specific action), `auto_accept` (the user had previously granted standing approval), or `deferred` (the action was queued for later review). Use this to audit approval patterns across your organization.

### agent.compaction

One span per conversation auto-summarization, fired when context approaches the window limit. SpanKind: CLIENT.

| **Attribute**             | **Description**                  |
| ------------------------- | -------------------------------- |
| `compaction.pre_tokens`   | Token count before summarization |
| `compaction.post_tokens`  | Token count after summarization  |
| `compaction.tokens_saved` | Delta                            |
| `compaction.success`      | Boolean                          |
| `compaction.trigger`      | Currently always reactive        |

This span also carries `agent.surface`, `agent.vendor`, `session.id`, `user.email [claude.ai-only]`, `user.bucket [claude.ai-only]`, `office.platform`, and `office.version`, duplicated from the root span so you can query compaction events independently.

### file.upload [claude.ai-only]

One span per individual file upload, as a child of the query span. SpanKind: CLIENT. This span type only appears when users sign in with a Claude.ai account. File upload isn't available on direct provider deployments.

| **Attribute**                    | **Description**                |
| -------------------------------- | ------------------------------ |
| `file.upload.filename [content]` | Original filename              |
| `file.upload.size_bytes`         | File size                      |
| `file.upload.mime_type`          | MIME type                      |
| `file.upload.file_id`            | Anthropic Files API identifier |
| `file.upload.success`            | Boolean                        |

---

## Span events

Span events are timestamped markers attached to the spans above. They capture lifecycle transitions and counter-equivalent signals.

- `agent.query`: exception {exception.type}; file_upload {file_id, mime_type, content_category}

- `agent.stream`: first_token; stream_complete; stream_error {exception.type}

- `agent.tool_execution`: tool_init; tool_run; tool_result; tool_error {error_type}

- `agent.compaction`: compaction_start; compaction_complete; compaction_error {exception.type}

- `file.upload`: exception {exception.type}

Every internal product counter also records a span event with the same name on the currently active span, providing the equivalent of the metrics stream within your trace data. The `office_agent.token.usage` event is emitted on each `agent.stream` span, once per non-zero token type, with attributes {token_usage.type: input | output | cacheRead | cacheCreation, token_usage.model, token_usage.token_count}. This mirrors the `*.token.usage` counter shape emitted by other Anthropic products, so a single collector can aggregate token cost across products by grouping on `service.name`.

---

## Surface-specific behavior

The telemetry schema is consistent across all surfaces. These are the differences:

- Sheets (Excel): `agent.tool_execution` spans include `sheet.cells_read`, `sheet.cells_written`, and `sheet.cells_copied` attributes. `office_agent.cell_edit_collision_total` span events appear when a user is mid-cell-edit while a tool tries to write.

- Documents (Word): document-edit funnel events track the edit lifecycle: `office_agent.doc_edit_received_total`, `office_agent.doc_edit_parsed_total`, `office_agent.doc_edit_applied_total`, `office_agent.doc_proposed_edit_reviewed_total`. No `sheet.cells_*` attributes.

- Slides (PowerPoint): no surface-specific attributes or events beyond the common schema.

- Mail (Outlook): no surface-specific attributes or events beyond the common schema.

---

## Reconstructing a user session

### Claude.ai deployments

- Filter spans by `user.email` (or `user.account_uuid`) and `session.id`.

- Order `agent.query` spans by start timestamp; each is one user turn.

- For each turn, `user.message` is the prompt and `document.url` is the file being worked on.

- Child `agent.tool_execution` spans, ordered by timestamp, are the actions taken: `tool.input` is what was attempted, `tool.output` is the result, `tool.accept_decision` records whether the user explicitly approved.

### Direct provider deployments

The add-in has no Claude.ai user identity in this mode, so spans carry no `user.email` or `user.account_uuid`. To attribute activity to a user:

- Filter spans by `session.id` to isolate one continuous add-in session.

- Use `document.url` to identify the file being worked on.

- Correlate the session against your identity provider's logs: Entra sign-in events, gateway access logs, or your bootstrap endpoint's request log (which receives the user's Entra ID token as a Bearer header).

- Once a session is attributed to a user, the per-turn reconstruction is identical: agent.query spans ordered by timestamp, with `user.message`, `tool.input`, `tool.output`, and `tool.accept_decision` providing the audit trail.

This produces a complete, ordered transcript of the interaction in both deployment modes.