# Monitor Claude Cowork activity with OpenTelemetry

This article explains how to use OpenTelemetry (OTel) to monitor Claude Cowork activity across your organization. With OTel, your security and operations teams can stream Cowork events into the observability tools you already use to track usage, investigate incidents, and analyze performance.

## Availability

OpenTelemetry monitoring for Claude Cowork is available on Team and Enterprise plans. It covers Cowork sessions that run in the cloud (on desktop, web, and mobile) as well as local desktop sessions. Monitoring sessions in the cloud requires Claude Desktop version 1.22209.3 or later, and monitoring local desktop sessions requires Claude Desktop version 1.1.4173 or later.

The new Claude experience, which combines chat and Cowork, is rolling out to Pro, Max, Ultra plans. On Team and Enterprise plans, it's available where **Chat and Cowork unified** is turned on. Organizations that haven't turned it on keep chat and Cowork as separate options, so this article still applies. Owners can learn more in the article that applies to your plan:

- **[Set up and manage the new unified Claude experience for your Team organization](https://support.claude.com/en/articles/18342806)**

- **[Set up and manage the new unified Claude experience for your Enterprise organization](https://support.claude.com/en/articles/17444462)**

---

## What you can monitor

When you connect Claude Cowork to an OpenTelemetry collector, Cowork streams events covering:

- **User prompts.** When content capture includes user prompts, the full text of prompts users submit to Cowork. Otherwise, each prompt is recorded without its text.

- **Tool and MCP invocations.** Every tool call Claude makes during a session, including the tool name, success or failure, and execution time. When content capture includes tool details, events also carry the tool's parameters (for MCP tools, including the MCP server and tool names) and the error message when a tool fails.

- **File access.** The folders users connect to a session. When content capture includes tool details, events also carry the file paths Claude reads, modifies, or otherwise touches, including files accessed through MCPs.

- **Skills and plugins.** Which skills and plugins Claude uses within a session. Unless content capture includes tool details, skills and plugins that don't come from Anthropic appear under a placeholder name.

- **Human approval decisions.** Whether each tool action was approved by the user, rejected by the user, or initiated automatically based on existing permissions.

- **API requests and errors.** Per-request model, token counts, estimated cost, duration, and any errors returned.

A shared `prompt.id` attribute links every event triggered by a single user prompt, so you can reconstruct everything Claude did in response to one input.

For the full list of event types and attributes, see the **[Cowork monitoring reference](https://claude.com/docs/cowork/monitoring#events)** on **claude.com/docs**.

---

## When to use OpenTelemetry

OpenTelemetry gives you a real-time stream of structured Cowork events that you can route into your existing SIEM and observability tools. It's the right choice for security monitoring and incident investigation, tracking tool and file access patterns across your organization, cost and performance analysis, and building dashboards and alerts in your existing pipeline.

## Compatible destinations

Cowork's OpenTelemetry output works with any standard OTel collector. Common destinations include:

- **SIEM platforms** like Splunk and Cribl

- **Log aggregation systems** like Elasticsearch and Loki

- **Columnar stores** like ClickHouse

- **Observability platforms** like Honeycomb and Datadog

You can route events to multiple destinations at once by configuring your collector accordingly.

---

## Set up OpenTelemetry monitoring

To configure Cowork to export events to your collector:

1. Go to **Organization settings > Cowork**.

2. Enter your **OTLP endpoint** (your OpenTelemetry collector URL).

3. Select the **OTLP protocol** your collector uses: HTTP/JSON or HTTP/protobuf.

4. Add any **OTLP headers** required for authentication, such as a bearer token.

5. Save your settings.

Events begin flowing to your collector immediately. Authentication headers are encrypted at rest on Anthropic servers.

---

## Security and privacy considerations

A few things to be aware of before you turn on OpenTelemetry export:

- **Prompt text, Claude's responses, and tool inputs are off by default in current versions of Claude Desktop.** Events only carry metadata unless you turn on content capture with the `otlpContentCapture` device policy, which you deploy with your device management tool. If you turn it on, route events through a collector that meets your organization's policies for logging that content. Learn more about **[content capture in the Cowork monitoring reference](https://claude.com/docs/cowork/monitoring#content-capture)**.

- **Some older versions of Claude Desktop send content when the policy isn't set.** That content can include prompt text, Claude’s responses, and tool inputs. These versions switch to metadata only once they update. On versions that support the policy, you can turn content off before then by setting `otlpContentCapture` to an empty list, written as the two characters `[]`.

- **The policy applies to Cowork sessions started from Claude Desktop, whether they run on the user's computer or in the cloud.** It doesn't apply to scheduled tasks that run in the cloud, or, where chat and Cowork are unified, to chats that Claude moves into the cloud. Those sessions carry metadata only. Cowork sessions started on the web or in the mobile app carry metadata only, and the policy doesn’t change that.

- **Tool parameters may include sensitive values.** When content capture includes tool details, file paths, command arguments, and other tool inputs are exported in the `tool_input` and `tool_parameters` fields. Plan your retention and access policies accordingly.

- **User email addresses, the paths of connected folders, and API error messages are included whatever the content capture setting.** An API error message can sometimes repeat part of the request that caused it, so filter or redact at your collector if that's a concern.

- **Events are only exported when an admin configures an OTLP endpoint.** No data flows by default.

---

## Join OpenTelemetry data with the Compliance API

The Compliance API covers Cowork (via Claude, Claude Desktop, and Claude Mobile) and Claude Code (via CLI and Claude Desktop) alongside Claude chats, giving you one audit trail with every session attributable to an individual user. Organizations already using OpenTelemetry can run both in parallel, and OTel coverage includes Cowork on web and mobile too. Learn more about **[retrieving remote sessions in the Compliance API](https://platform.claude.com/docs/en/manage-claude/compliance-content-data)**.