SCIM provisioning keeps your Enterprise organization's membership and groups in sync with your identity provider. This article covers what gets synced, how syncs are triggered, how to preview a sync before it applies, and what to watch for when resyncing.
Available on the Enterprise plan. For setup instructions, see Set up JIT or SCIM provisioning.
What gets synced
When you connect your identity provider (IdP) to your Enterprise organization through the WorkOS integration, two things sync from your IdP:
Members from your SCIM directory
SCIM groups that you've pushed from your IdP to WorkOS
Group membership in your organization determines which capabilities members with custom roles can access, along with group spend limits.
Automatic syncing
Your Enterprise organization receives changes from your IdP automatically whenever your IdP pushes member or group updates (adds, removes, or edits) to WorkOS.
Behind the scenes, your organization polls WorkOS for update events every minute and processes them in a queue. This method is eventually consistent—syncs typically complete within minutes, but can take several hours during periods of high system traffic.
Manual syncing
Some actions trigger a manual sync immediately, and you can also run one on demand.
Actions that trigger a manual sync
Changing the provisioning mode to SCIM. Any member not in your IdP directory is removed, and any member in your IdP directory is added. You'll need to wait for this initial resync before configuring group mappings.
Enabling group mappings. The full list of members and groups updates. New and existing members' roles and seat tiers are enforced by the group mapping and can't be overridden manually. After saving a new mapping, click "Sync."
Sync now to recompute roles and seat tiers for existing members.
Using the "Check for updates" button at Organization settings > Groups.
Using the "Sync" button at Organization settings > Organization and access under User provisioning.
Note: When you update seat provisioning or seat roles through group mappings, existing members aren't resynced automatically. Trigger a manual sync to apply the changes.
When you disable group mappings, you regain the ability to manually assign member roles and seat tiers. Existing members keep their current roles. New members are assigned the User role—change their role to "Custom" if you want to enable custom role permissions.
How to manually trigger a sync
You can trigger a manual sync from two places in your admin settings.
From the Groups page
Click "Check for updates" under SCIM sync:
Select whether to sync members, groups, or both.
From the Manage SCIM page
Go to Organization settings > Organization and access and scroll to the User provisioning section.
Click "Sync."
Select whether to sync members, groups, or both:
Note: If you trigger a manual sync while background changes are processing, your organization takes the most recent change for each member or group. If multiple changes are queued for the same member or group, you may need to resync again to make sure everything applies correctly.
Preview a sync before it applies
When you run a sync—by resyncing manually or saving a mapping change—the admin console shows a preview of what the sync will do before anything applies. The preview appears automatically in the sync flow and shows how many members the sync will add, remove, or modify, along with how recent the directory data is.
Review the preview before you confirm. If the numbers don't match what you expect (for example, far more removals than people who actually left) cancel the sync and check your IdP directory and group mappings before continuing.
If a sync would remove an unusually large share of your members, the preview shows a warning. This helps you catch a misconfigured mapping before it removes people who should keep access. When you see this warning, stop and confirm the change is intentional before continuing.
Member sync vs. group sync
When you trigger a manual sync, you can choose to sync members, groups, or both. Here's what each does:
Member sync updates your organization's record of which members are mapped to seats, seat tiers, and seat roles (Custom, User, Admin, Owner). This can affect members' login access to Claude.
Group sync updates your organization's record of which SCIM groups exist and who belongs to them. Group membership determines which capabilities members with custom roles can use, along with group spend limits.
How long manual syncs take
Manual syncs rescan WorkOS for the full list of members and groups to establish an up-to-date baseline. Expect roughly one minute per 100 members in your organization—so a 1,000-member organization takes about 10 minutes to fully resync.
Verifying your sync status
To check whether your organization's membership and groups are current, you have two options:
Export your member list. Go to Organization settings > Members and click "Export CSV" to download the current view of your membership.
View the WorkOS integration's record. Go to Organization settings > Organization and access and click "Manage SCIM" to see what WorkOS currently holds for your organization.
Risks to watch for when resyncing
Before you trigger a manual resync, keep these in mind:
Changing the provisioning mode to SCIM removes members not in your IdP directory. Confirm that all existing members are in your IdP directory before changing provisioning mode.
Updating a member's email creates a new member record. The member with the old email is removed, and a new member with the new email is created.
Resyncing cascades to child organizations. If you have multiple organizations with SCIM provisioning under the same parent organization, resyncing one triggers resyncing in the others. This includes sandbox organizations sharing the same parent.
Incomplete group mappings remove members from the organization. When enabling group mapping for SCIM, finish assigning all groups before saving. Any member not included in a role group mapping is removed from the organization. If you enable seat tier mapping, any member not in a seat tier group mapping is also removed.


