Skip to main content

Available beta and research preview features

Claude offers some features in beta or research preview before they become generally available. This article explains what those labels mean, which features they apply to, and what to expect when you use them.

What the labels mean

Some Claude features are marked as beta or research preview. Both labels signal that a feature is still evolving, but they describe different stages of development.

Research preview

Research preview features are earlier in development. They give you a first look at something we're exploring, and they're more likely to change significantly before they become generally available.

Beta

Beta features are further along in development. They're stable enough for regular use, and we're still refining how they work based on what we learn from people using them.

What to expect

When you use a beta or research preview feature, keep the following in mind:

  • The experience may change. We iterate on these features based on how they're used and what we hear from people using them.

  • Performance and reliability may vary. These features haven't gone through the same level of polish as generally available features.

  • Not every feature graduates. Some beta and research preview features become a permanent part of Claude. Others don't, and we sometimes remove features that don't work out.


Current beta and research preview features

This table below lists the beta and research preview features currently available across our products; click on the feature name to learn more.

Feature

Category

Status

API and developer

Beta

Claude Code

Beta

Artifacts

Beta

Artifacts

Beta

Artifacts

Beta

Artifacts

Beta

Artifacts

Beta

Artifacts

Beta

Enterprise admin

Beta

Enterprise admin

Beta

Enterprise admin

Beta

Enterprise admin

Beta

Enterprise admin

Beta

Enterprise admin

Beta

Connectors

Beta

Connectors

Beta

Projects

Beta

Meetings

Beta

Note: Availability varies by plan. Check each linked article to confirm which plans support the feature.


Share feedback

Feedback on beta and research preview features helps inform our decisions. You can share feedback with our Support team.

Did this answer your question?