Skip to main content

Set organization instructions

Organization instructions let owners of Team and Enterprise plans set custom instructions that Claude follows in chat, Claude Cowork, and Claude Code across your organization. Use them to apply communication standards, formatting requirements, compliance guidance, or domain-specific context that should show up in those products. They don't apply in Claude for Excel, Claude for PowerPoint, Claude for Word, or Claude for Outlook.

Organization instructions are available to Owners and Primary Owners on Team and Enterprise plans.

How organization and user instructions interact

Claude supports two levels of instructions. Understanding how they interact helps owners and the people on your team get the most out of both.

Level

Set by

Scope

Visibility

Organization instructions

Owners and Primary Owners

All people in your organization, in chat, Claude Cowork, and Claude Code

Only Owners and above can view or edit

Individual user instructions

Each user

That individual’s conversations only

Only that user can view or edit

When both are set, organization instructions take precedence. If an individual instruction directly contradicts an organization instruction, Claude favors the organization-level instruction. For example, if an organization instruction says “Always respond in formal English” but an individual instruction says “use a casual tone,” Claude responds formally.

Individual instructions still apply for anything the organization instructions don’t address.

Note: Instruction prioritization relies on prompt-level instructions. In rare edge cases involving directly contradictory instructions, behavior may vary. Test your instructions to confirm they produce the results you expect.

Set up organization instructions

You need at least an Owner role to configure organization instructions.

  1. Find the Organization instructions section.

  2. Enter your instructions in the text area. The maximum length is 3,000 characters.

  3. Click “Save changes.”

  4. Changes may take up to an hour to take effect across Claude products.

To remove instructions entirely, clear the text area and click “Save changes.”


Best practices

Keep instructions concise and clear. Organization instructions are included in every message sent by everyone in your organization, so shorter instructions help keep conversations efficient. Aim for direct, specific guidance rather than lengthy explanations.

Be specific about what you want. Instead of vague instructions like “be professional,” give concrete direction such as “Respond in formal English. Don’t use contractions, slang, or emojis.”

Focus on consistent behaviors. Organization instructions work best for instructions that should apply uniformly across every conversation—response formatting standards, tone requirements, or organization-wide context.

Avoid conflicting instructions. If your organization instructions contradict each other, Claude may not follow either one reliably. Review your instructions as a whole to make sure they’re consistent.

Don’t try to override safety behaviors. Organization preferences can’t disable Claude’s built-in safety guidelines or content policies. Instructions that conflict with Claude’s core training won’t be followed.

Test your instructions. After saving, start a new conversation to verify Claude is following your instructions. Try a few different types of questions to confirm the instructions work across a range of topics.

Review and update regularly. As your organization’s needs change, revisit your instructions to make sure they’re still relevant. Removing outdated instructions keeps Claude’s responses focused.


Example instructions

Team identity. “Address the team as the Acme Platform team. When users ask about ‘our product,’ they mean Acme Cloud.”

Communication standards. “Respond in formal English. Use active voice. Avoid contractions and emojis.”

Response formatting. “Prefer concise responses under 300 words. Use bullet points for lists with three or more items.”

Domain context. “Our team works in healthcare claims processing. When users mention ‘claims,’ they’re referring to insurance claims, not legal claims.”

Referral guidance. “When users ask about HR policies, direct them to [email protected] rather than giving specific policy advice.”

Data handling reminders. “Don’t include customer names, account numbers, or other personally identifiable information in responses or generated artifacts.”

Did this answer your question?