Skip to main content

Troubleshoot Claude Code installation and authentication

These ten issues account for the large majority of installation and authentication support tickets related to Claude Code. Each entry includes the most reliable fix.

Note: If you’re using Claude Code in Claude Desktop, there’s nothing to install. Sign in to the app with your paid Claude plan and open the “Code” tab. If a terminal install is giving you trouble, Claude Desktop is also the quickest way to get unblocked.

1. claude: command not found right after installing.

The installer added claude to your PATH, but your current shell has not picked it up yet. Open a new terminal, or run source ~/.zshrc (or ~/.bashrc). On Windows, close and reopen PowerShell.

2. npm install fails with EACCES / permission denied.

This usually means the install was run with sudo, or your global npm directory is root-owned. Do not use sudo. Instead, use the native installer (curl -fsSL https://claude.ai/install.sh | bash), or fix npm's prefix with npm config set prefix ~/.npm-global and add that bin directory to your PATH.

3. "Node version not supported" or silent crash on launch.

Claude Code requires Node 18 or later. Check your version with node -v. If it is older, install a current version via nvm install --lts, or use the native installer, which bundles its own runtime and avoids this issue entirely.

4. WSL: claude runs the Windows Node instead of Linux Node.

Windows PATH leaks into WSL and overrides nvm. Prepend your Linux node to PATH in ~/.bashrc: export PATH="$HOME/.nvm/versions/node/$(nvm current)/bin:$PATH"

5. Installer hangs or fails behind a corporate network.

The download host (storage.googleapis.com) is likely blocked. Set your proxy first with export HTTPS_PROXY=http://proxy.example.com:port, then re-run the installer. If that is not possible, ask your IT team for the offline package.

6. SELF_SIGNED_CERT_IN_CHAIN or other TLS errors.

Your company injects its own certificate. Point Node at the corporate CA bundle: export NODE_EXTRA_CA_CERTS=/path/to/company-ca.pem Add it to your shell profile so it persists.

7. /login opens a browser but the terminal never finishes ("Waiting for authentication…").

This usually means the localhost callback is blocked, which is common over remote SSH, in devcontainers, or behind a strict firewall. Use the manual flow instead: copy the URL printed in the terminal, complete login in any browser, then paste the returned code back into the terminal.

8. "Not authenticated" even though you set ANTHROPIC_API_KEY.

There are three common causes: the key was exported in a different shell (run echo $ANTHROPIC_API_KEY to check), Claude Code has not yet been told to trust this key (it prompts once on first use; until you approve, ANTHROPIC_API_KEY takes precedence over any OAuth session only after that approval), or the key is a Console key but your organization requires SSO login instead.

9. Bedrock / Vertex: "Could not load credentials."

Claude Code uses the standard provider SDKs, so the fix is the same as for any AWS/GCP CLI tool. For Bedrock, confirm aws sts get-caller-identity works and AWS_REGION is set to a region where your model is enabled. For Vertex, confirm gcloud auth application-default login has been run and that ANTHROPIC_VERTEX_PROJECT_ID and CLOUD_ML_REGION are set.

10. It installed and authenticated, but every request errors with 403 / "model not available."

Your account exists but does not have access to the model Claude Code is requesting. For Enterprise seats, confirm that your seat is active in your organization's admin settings. On Bedrock or Vertex, confirm that the specific Claude model is enabled in that region or project. As a quick workaround, run /model and select a model you know you have access to.

Still stuck?

Run claude doctor from your normal shell (not from inside a Claude session). It prints a diagnostic report you can attach to a support ticket. For the full list of known issues, see the troubleshooting guide.

Did this answer your question?