# Models, usage, and limits in Claude Code

This guide explains which model you are using, how usage is metered, and how to keep long sessions within their context and usage limits.

---

## How usage is metered

How you signed in determines how usage is metered. Everything else about Claude Code behaves the same way regardless.

| **You signed in with…**                                                                | **You get**                                                                      | **What "running out" looks like**                      |
| -------------------------------------------------------------------------------------- | -------------------------------------------------------------------------------- | ------------------------------------------------------ |
| Claude Enterprise seat (signed in through Claude Desktop, or `/login` in the terminal) | A pool of usage included in your organization's plan, reset on a rolling window. | A "limit reached, resets at *time*" message.           |
| API key (Console, Bedrock, Vertex, or Microsoft Foundry)                               | Pay-as-you-go, billed per token to that cloud or Console account.                | No hard stop; the account is charged for what it uses. |

If you signed in with an Enterprise seat, you generally do not need to think about tokens until you reach a limit. If you are using an API key, the **`/cost`** command shows your running spend for the current session.

---

## Choosing a model

Run **`/model`** at any time to see which model you're using, check which models are available to your account, and switch between them. Your default model depends on how you signed in and on your organization's settings. As a rough guide:

- **Opus** is the recommended starting point for most coding, and offers deeper reasoning for harder problems such as large cross-cutting refactors, difficult debugging, or architectural decisions. It uses meaningfully more of your quota, so consider switching to Sonnet for routine work.

- **Sonnet** is a good choice for lighter, well-scoped tasks. It is fast, capable, and cost-efficient.

- **Haiku** is the fastest and cheapest option, well suited to quick lookups, simple edits, or high-volume scripted runs.

You can change models mid-session without losing your conversation. A common pattern is to plan with Opus and execute with Sonnet.

**Note:** Exact model names, versions, and availability change over time. The `/model` command is always the source of truth for your account.

---

## What actually consumes tokens

Every turn sends three things to the model:

1. **The conversation so far** — every previous message in this session.

2. **Project context** — your `CLAUDE.md` and any files Claude has read.

3. **Your new prompt.**

Of these, the first item grows the fastest. A long debugging session in which Claude has read twenty files and produced fifteen diffs is carrying all of that on every subsequent message. This is where both cost and context limits originate.

---

## Managing the context window

The **context window** is the maximum amount of text the model can consider at once. Claude Code shows a live indicator of how full it is. When it fills up, Claude can no longer see the oldest parts of the conversation clearly and quality drops.

Two commands keep it under control:

- **`/clear`** wipes the conversation and starts fresh. Your `CLAUDE.md` and project files remain available; only the chat history is removed. Use this whenever you switch tasks, as it is the single most effective lever for both quality and cost.

- **`/compact`** summarizes the conversation so far into a short recap, freeing up space while preserving the essential context. Use this when you are mid-task and need to keep going. Claude Code also auto-compacts when you get close to the limit, so you will rarely hit a hard wall.

**Rule of thumb:** use `/clear` when starting a new task, and `/compact` when continuing a long one.

---

## Five habits that stretch your usage furthest

Almost every "I burned through my limit by lunchtime" report traces back to one of these five.

### 1. Clear between tasks

Every previous message is resent on every turn, so a session that has wandered through three unrelated problems pays for all three on each new message.

**In practice:** you just finished debugging a login redirect and now want to write a database migration. Run `/clear` first. A simple test: if your next prompt would make perfect sense in a brand-new session, clear before sending it. Your `CLAUDE.md` and project files stay put; only the chat history goes.

**One warning:** `/clear` cannot be undone. If you might still need something from the history, copy it out first or run `/compact` instead, which preserves a summary rather than wiping everything.

### 2. Match the model to the job

Opus costs several times more per turn than Sonnet, and Sonnet more than Haiku. Spending Opus on routine work is the fastest way to drain a daily limit.

**Reasonable defaults:** Opus for most coding (features, debugging, refactors, architecture calls); Sonnet for lighter, well-scoped tasks; Haiku for quick mechanical work (renames, log lines, regex explanations, boilerplate).

### 3. Point at files instead of pasting them

Anything you paste sits in context, in full, for the rest of the session. Referencing a file by path lets Claude read selectively and focus on the part you care about.

**In practice:** instead of pasting `auth.ts`, write look at the `validateToken` function in `src/auth.ts` — mentioning the path lets Claude open and read selectively. (Note that the @ prefix injects the entire file plus its `CLAUDE.md` tree into context, so use a bare path when you are trying to *save* tokens.) For logs and stack traces, trim to the relevant 20 or 30 lines before pasting. For anything large (lockfiles, build logs, data dumps), put it on disk and reference the path.

### 4. Keep **CLAUDE.md** lean

This file is prepended to *every* turn. Prompt caching means turns after the first are billed at the much cheaper cache-read rate, so the dollar cost is lower than the raw line count suggests, but it still occupies context-window space on every message.

**The rule: two strikes, keep it tight.** Only add a note the second time you have to correct Claude on the same thing (first-time issues are usually one-offs). Keep the file under roughly 200 lines; if something new needs to go in and there's no room, something old has to come out.

**When to update it:** right after a session where you had to correct Claude twice on the same thing. That's when the fix is fresh and takes a minute to write down. Every few weeks, read the whole file and delete anything that is no longer true or whose purpose you can't remember. Stale notes are worse than missing notes because they actively misdirect Claude.

### 5. Ask for a plan before big changes

A plan costs a few hundred tokens. A wrong 400-line diff that you revert and regenerate costs thousands, twice, plus the turns spent explaining what went wrong. **In practice:** for anything touching more than two or three files, switch to Plan Mode or just ask: "Before changing anything, list the files you'll touch and what you'll do in each." Read the list, correct it in plain English ("skip `legacy/`, and don't touch the tests yet"), then let it execute.

**Pro tip: plan with Opus, execute with Sonnet.** The highest-value use of Opus is writing the plan itself, where deeper reasoning actually pays off. Once a good plan exists, execution is mostly mechanical and Sonnet handles it at a fraction of the cost. This pattern is built in as `/model opusplan`, which uses Opus while planning and Sonnet for execution. Switching models doesn't clear the conversation, so Sonnet still sees everything Opus produced.

---

## What to do when you reach a limit

- **Enterprise seat users:** the message tells you when your window resets. In the meantime you can switch to a lighter model with `/model`, or, if your organization allows it, temporarily fall back to an API key.

- **API key users:** there is no usage cap, but check `/cost` and your Console or cloud-provider dashboard if spend is a concern. Unexpectedly high numbers almost always trace back to very long sessions that were never cleared.

- **Context window full** (which is different from a usage limit): run `/compact` to keep going, or `/clear` if the older history is no longer needed.

---

## Quick reference

| **Command** | **What it does**                                          |
| ----------- | --------------------------------------------------------- |
| `/model`    | See and switch available models.                          |
| `/cost`     | Show this session's token and dollar usage (API billing). |
| `/clear`    | Start a fresh conversation (project memory stays).        |
| `/compact`  | Summarize history to free up context.                     |
| `/context`  | Inspect what is currently loaded into context.            |