# Give Claude context: CLAUDE.md and better prompts

Claude Code works well out of the box, but it becomes noticeably more effective once it knows your project's conventions and once you adopt a few prompting habits. This guide covers both.

---

## Part 1 — CLAUDE.md: your project's memory

### What it is

`CLAUDE.md` is a plain markdown file that Claude automatically reads at the start of **every** session in that directory. Think of it as the briefing you would give a capable new teammate on their first morning: how the team does things, what to avoid, and where the important pieces live.

You do not need to reference it in prompts or attach it manually. If the file exists, Claude has already read it.

### Where it lives

Claude looks in a few places and merges what it finds, from broad to specific:

| **Location**            | **Scope**                                                                                            | **Good for**                                                                         |
| ----------------------- | ---------------------------------------------------------------------------------------------------- | ------------------------------------------------------------------------------------ |
| `~/.claude/CLAUDE.md`   | Every project on your machine                                                                        | Personal preferences (for example, "I use pnpm, not npm" or "always suggest tests"). |
| `<repo-root>/CLAUDE.md` | This project                                                                                         | Architecture, conventions, and commands. **This is the main one.**                   |
| `<subdir>/CLAUDE.md`    | That subdirectory (loaded on demand when Claude reads files in that directory, not at session start) | Module-specific rules (for example, different conventions in `frontend/` vs `api/`). |

Most teams only need the project-root file. Commit it to git so the whole team benefits.

### How it's loaded (and what it costs)

The files at and above your working directory are read at session start and delivered to Claude as a user message immediately after the system prompt (not embedded inside the system prompt itself). Subdirectory `CLAUDE.md` files are loaded on demand later, when Claude reads files in that subdirectory. There is no summarization or truncation, and it is not re-read from disk on each turn. If you edit the file mid-session, the change is picked up the next time you run `/compact` or open it via `/memory`; otherwise it takes effect on your next session.

For Claude for Enterprise customers, the cost picture is better than "loaded on every request" might suggest. Claude Code applies Anthropic's prompt caching to `CLAUDE.md`. The first request in a session pays the full input-token price for the file; subsequent requests within roughly five minutes of each other hit the cache and are billed at the much lower cache-read rate. The cache is content-addressed, so any change to `CLAUDE.md` invalidates it and the next request pays full price again.

In practice this means a sizeable `CLAUDE.md` costs full tokens once per session, plus once after any idle gap long enough for the cache to expire, rather than once per message. It is still worth keeping the file lean for context-window space and signal-to-noise, but you do not need to ration lines purely to control per-message spend. In the Enterprise usage dashboard, the file's footprint will show up almost entirely as cache-read tokens rather than standard input tokens.

### Getting started: run `/init`

In any project, type `/init`. Claude will explore the codebase and draft a `CLAUDE.md` for you, covering build commands, test commands, a structure overview, and any conventions it detects. Review the draft, remove anything inaccurate, and commit it. This takes about five minutes and pays off permanently.

### What actually belongs in it

Aim for a file that is short and signal-dense — under roughly 200 lines. Every line is loaded into context on every request, so each one should be worth its cost.

**Worth including:**

- **Commands** — how to build, test, lint, and run locally. Claude will execute these, so accuracy matters.

- **Conventions** — naming, error handling, file layout, and "we use X, not Y" decisions.

- **Architecture in three sentences** — what the major pieces are and how they communicate.

- **Hard constraints** — for example, "never write to the production database from tests," "all API routes need auth middleware," or "do not edit `generated/`."

- **Known gotchas** — the issues every new engineer trips on.

**Not worth including:**

- Full API documentation (Claude can read the code directly).

- Changelogs or history.

- Anything that is already obvious from the file tree.

- Aspirational rules the team does not actually follow.

### How often to update it

Treat it like a living onboarding doc, not a spec.

- **After `/init`** — review once to clean up the generated draft.

- **When Claude gets something wrong twice** — that is the signal a rule is missing. Add one line to address it.

- **When conventions change** — for example, a new framework, test runner, or set of lint rules.

- **Quarterly skim** — delete anything stale, since outdated instructions are worse than none.

You can also add to it mid-session: open `/memory` to edit the file directly, or just ask Claude to "remember" a rule and it will append it to the right `CLAUDE.md` for you.

---

## Part 2 — Prompting habits that pay off in Claude Code

These are not generic prompt-engineering tips; they are the habits that matter most specifically when Claude is reading and editing a real codebase.

### 1. State the outcome, not the steps

Claude can explore the codebase itself. Tell it *what* you want and *why*, and let it figure out *where*.

❌ "Open `userService.ts`, find the `validate` function, add a null check on line 42."

✅ "Users with no email are crashing the validation step. Make it handle that gracefully and add a test."

### 2. Give it the error, verbatim

Paste the full stack trace rather than summarizing it. The exact filename, line number, and message are what allow Claude to find the right location quickly.

### 3. Scope big tasks with Plan Mode first

For anything touching more than a couple of files, press **Shift+Tab** twice to cycle into plan mode (the first press enters acceptEdits) and ask:

*"Plan how you'd add rate limiting to the public API. Don't change anything yet."*

Review the plan, adjust it in conversation, then switch modes and say "do step 1." This catches misunderstandings before they turn into a twelve-file diff.

### 4. Point at files when you already know them

Claude can search the codebase on its own, but if you already know the relevant file, say so — it is faster and uses fewer tokens. Use `@` to reference paths, for example `@src/auth/login.ts`.

### 5. Say what "done" looks like

Examples include "tests pass," "matches the style of the other handlers," or "no new dependencies." Stating acceptance criteria up front is more efficient than several rounds of revision.

### 6. One task per conversation; `/clear` between them

Long sessions accumulate noise. When you switch from "fix the login bug" to "refactor the billing module," run `/clear` and start fresh. Your `CLAUDE.md` carries the durable context forward, so the chat history does not need to.

### 7. Correct it like a colleague, not a search engine

If the first answer is off, you do not need to rephrase the whole request. Simply say what is wrong — for example, *"That changes the public API; keep the signature the same."* Claude will keep everything else and adjust only that point.

---

## Quick reference

| **Want to…**                          | **Do this**                                          |
| ------------------------------------- | ---------------------------------------------------- |
| Generate a starting `CLAUDE.md`       | `/init`                                              |
| See what memory Claude is using       | `/memory`                                            |
| Add a rule mid-session                | Open `/memory`, or ask Claude to "remember" the rule |
| Start fresh but keep project memory   | `/clear`                                             |
| Reference a specific file in a prompt | `@path/to/file`                                      |