# Claude Code cheatsheet

This page collects the vocabulary, commands, and keyboard shortcuts that are worth committing to muscle memory. Keep it open in a browser tab (or printed beside your keyboard) during your first few weeks with Claude Code. Most of the friction new users hit comes from not knowing a command already exists for what they are trying to do, so a quick scan here before reaching for a workaround usually pays off.

---

## Glossary

| **Term**                         | **Definition**                                                                                                                                                                                                                                                                                                                                                                                                                     |
| -------------------------------- | ---------------------------------------------------------------------------------------------------------------------------------------------------------------------------------------------------------------------------------------------------------------------------------------------------------------------------------------------------------------------------------------------------------------------------------- |
| **Session**                      | One run of `claude` in a directory, from launch to exit. Each session has its own conversation history, while project memory (`CLAUDE.md`) persists across sessions.                                                                                                                                                                                                                                                               |
| **Context window**               | The total amount of text — your prompts, Claude's replies, and any files it has read — that the model can hold in mind at once. When it fills up, older content is compacted or dropped. It is managed with `/clear` and `/compact`.                                                                                                                                                                                               |
| **Token**                        | The unit models use to measure text (roughly ¾ of a word). Usage limits and API billing are counted in tokens. You will mostly encounter this via `/cost` or the context indicator.                                                                                                                                                                                                                                                |
| **CLAUDE.md**                    | A markdown file (project root, home directory, or subfolder) that Claude reads automatically at the start of every session. It holds your project's conventions, commands, and constraints so you do not have to repeat them.                                                                                                                                                                                                      |
| **Plan mode**                    | A read-only mode in which Claude explores, explains, and proposes but will not edit files or run commands. Use it to review an approach before letting Claude execute. Toggle with **Shift+Tab** or enter directly with `/plan`.                                                                                                                                                                                                   |
| **Accept Edits mode**            | A mode that auto-approves file edits for the rest of the session, while other actions such as shell commands still prompt for approval. It is useful once you trust the direction of the work and no longer want to confirm every diff. Toggle with **Shift+Tab**.                                                                                                                                                                 |
| **Permissions**                  | The rules governing which actions Claude can take without asking. In manual mode, Claude asks before most actions that edit files, run commands, or reach the network. In auto mode, where new terminal and VS Code sessions start by default, it works without routine prompts, and a classifier checks actions such as shell commands and network requests. You can adjust these per project with `/permissions` or in settings. |
| **Tool**                         | A capability Claude can invoke, such as reading a file, editing, running bash, or searching the web. Each tool call appears in the transcript so you can see exactly what happened.                                                                                                                                                                                                                                                |
| **MCP (Model Context Protocol)** | An open standard for plugging external systems — such as GitHub, Jira, databases, or internal APIs — into Claude as tools. If your team has MCP servers configured, Claude can query and act on those systems directly.                                                                                                                                                                                                            |
| **Subagent**                     | A secondary Claude instance that the main session can spawn to handle a focused subtask, such as running tests, searching a large codebase, or reviewing code, in its own context window before reporting back. Subagents are configured via `/agents`.                                                                                                                                                                            |
| **Hook**                         | A shell command that runs automatically at a defined point in Claude's lifecycle, such as before a tool runs, after an edit, or on session start. Hooks are commonly used for auto-formatting, linting, or blocking unsafe commands.                                                                                                                                                                                               |
| **Skill**                        | A packaged set of instructions and helper files that teaches Claude a specific workflow, such as generating a PDF report, scaffolding a component, or following a deploy runbook. Skills are invoked with / like built-in commands and can also load automatically when relevant.                                                                                                                                                  |
| **Command**                      | Any input starting with /. Built-in commands control the session (see the table below); custom ones are skills your team defines in `.claude/skills/<name>/SKILL.md` (the legacy `.claude/commands/` path still works).                                                                                                                                                                                                            |

---

## Commands

Type `/` on an empty prompt to see every command available in your setup, including custom, plugin, and MCP-provided ones. The list below covers the built-in defaults (and the bundled skills that ship with every install) you will reach for most often while learning the tool. A few entries vary by platform and plan.

| **Command**          | **What it does**                                                                                               |
| -------------------- | -------------------------------------------------------------------------------------------------------------- |
| `/help`              | List all available commands.                                                                                   |
| `/init`              | Explore the codebase and generate a starter `CLAUDE.md`.                                                       |
| `/clear`             | Wipe conversation history and start fresh (project memory stays). Aliases: `/reset`, `/new`.                   |
| `/compact`           | Summarize the conversation so far to free up context. Accepts optional focus instructions.                     |
| `/btw`               | Ask a quick side question without adding it to the main conversation or consuming context.                     |
| `/rewind`            | Roll the conversation and/or your code back to an earlier checkpoint.                                          |
| `/model`             | View or switch the active model.                                                                               |
| `/cost`              | Show token usage and spend for this session.                                                                   |
| `/usage`             | Show your plan's usage limits and current rate-limit status.                                                   |
| `/context`           | Visualize what is currently loaded into the context window and where it is being spent.                        |
| `/memory`            | View or edit the `CLAUDE.md` files in scope.                                                                   |
| `/add-dir`           | Grant Claude file access to an additional directory for this session.                                          |
| `/permissions`       | View or change which tools require approval.                                                                   |
| `/config`            | Open configuration settings (theme, defaults, editor mode). Alias: `/settings`.                                |
| `/plan`              | Drop straight into Plan Mode, optionally with a task description.                                              |
| `/diff`              | Open an interactive viewer of uncommitted changes and per-turn diffs.                                          |
| `/copy`              | Copy the last response (or a selected code block) to your clipboard.                                           |
| `/export`            | Save the current conversation to a file or the clipboard.                                                      |
| `/mcp`               | Manage MCP server connections and authentication.                                                              |
| `/agents`            | List, create, or edit subagents.                                                                               |
| `/hooks`             | View hook configuration for tool events.                                                                       |
| `/skills`            | List the skills available in this session.                                                                     |
| `/simplify`          | Bundled skill: review your recently changed files for reuse, quality, and efficiency issues, then apply fixes. |
| `/status`            | Show account, model, working directory, and version.                                                           |
| `/doctor`            | Diagnose install and environment issues.                                                                       |
| `/feedback`          | Report an issue to Anthropic with session context attached. Alias: `/bug`.                                     |
| `/resume`            | Reopen a previous session and continue where you left off. Alias: `/continue`.                                 |
| `/login` / `/logout` | Authenticate, switch accounts, or sign out.                                                                    |
| `/exit`              | Quit the CLI. Alias: `/quit`.                                                                                  |

---

## Keyboard shortcuts

| **Key**         | **Action**                                                                                                                |
| --------------- | ------------------------------------------------------------------------------------------------------------------------- |
| **Shift + Tab** | Cycle permission mode: `auto → manual → acceptEdits → plan`. Also includes `bypassPermissions` when that mode is enabled. |
| **Esc**         | Interrupt Claude mid-response so you can type again.                                                                      |
| **Esc, Esc**    | Open the rewind/checkpoint menu to roll back to an earlier point in the session.                                          |
| **Ctrl + C**    | Cancel the current input, or exit on an empty prompt.                                                                     |
| **Ctrl + R**    | Reverse search through your prompt history.                                                                               |
| **Ctrl + O**    | Expand to the verbose, full transcript view.                                                                              |
| **↑ / ↓**       | Scroll through your prompt history.                                                                                       |
| **`@` + path**  | Reference a file or directory in your prompt.                                                                             |
| **`/`**         | Open the command menu.                                                                                                    |
| **`?`**         | Show shortcuts for your current terminal or IDE.                                                                          |

Shortcuts vary slightly by terminal and IDE. Press **`?`** inside a session for the exact list in your environment.