# Claude Code: Common developer use cases

Claude Code is a coding agent that reads your repository, edits files, runs commands, and asks for confirmation before performing potentially destructive actions. It’s built into Claude Desktop, and it also runs in your terminal and supported IDEs. It’s designed to assist at every stage of the software development lifecycle, from exploring an unfamiliar codebase to shipping and maintaining production code.

The table below summarizes where Claude Code fits across the development lifecycle. The remainder of this article walks through the ten tasks developers most frequently use it for, with a sample prompt and expected result for each.

| **1. Discover**              | **2. Design**       | **3. Build**            | **4. Deploy**          | **5. Support and scale**      |
| ---------------------------- | ------------------- | ----------------------- | ---------------------- | ----------------------------- |
| Explore codebase and history | Plan project        | Implement code          | Automate CI/CD         | Debug errors                  |
| Search documentation         | Develop tech specs  | Write and execute tests | Configure environments | Large-scale refactor          |
| Onboard and learn            | Define architecture | Create commits and PRs  | Manage deployments     | Monitor usage and performance |

## How to use this guide

Each use case below includes when to use it, an example prompt, and the expected result. No configuration is required for any of them except §9 (issue-tracker integration), which requires a one-time MCP connector setup.

Use cases are ordered roughly by how early most developers encounter them. Select the one that matches your current task.

---

## Use cases

### 1. Fix a failing test

**When to use this:** A test is failing and the cause is not immediately obvious. Use this to have Claude Code locate the root cause and propose a fix without you needing to identify the source file first.

**Example prompt:**

```
> the tests in tests/auth.test.ts are failing, can you figure out why and fix them
```

**Expected result:** Claude Code reads the test file, traces the code path through the modules under test, identifies the mismatch, and proposes an edit. After you approve the change, it re-runs the test suite to confirm the fix.

### 2. Understand unfamiliar code

**When to use this:** You need to understand how a module, function, or subsystem works before making changes—for example, when inheriting code or reviewing an unfamiliar area.

**Example prompt:**

```
> walk me through how the payment retry logic works
```

**Expected result:** Claude Code locates the relevant files, reads the implementation, and explains the control flow in plain language: entry points, decision branches, edge cases, and how the code connects to the rest of the system. Ask follow-up questions (e.g., “where does X get set”) to drill deeper.

## 3. Find where something happens

**When to use this:** You know a behavior exists in the codebase but cannot locate it via filename or simple text search.

**Example prompt:**

```
> where do we validate email addresses in this codebase? I want to add a new rule
```

**Expected result:** Claude Code searches the repository, opens candidate files, and returns file paths and line numbers with enough surrounding context to identify the correct match. If multiple locations exist, it indicates which one is the source of truth.

### 4. Triage an error or stack trace

**When to use this:** You have a runtime error, stack trace, or log output and need to map it back to the responsible code.

**Example prompt:**

```
<table class="prompt"> <colgroup> <col style="width: 100%" /> </colgroup>
<tbody> <tr class="odd"> <td>&gt; getting this in production:<br />
TypeError: Cannot read properties of undefined (reading 'sessionId')<br />
at validateSession (src/auth/session.ts:47)<br />     at middleware
(src/auth/middleware.ts:12)<br /> what's going on?</td> </tr> </tbody>
</table>
```

**Expected result:** Claude Code reads the files referenced in the trace, explains what is undefined and why, and proposes a fix. For errors without a clean stack trace, paste any available log output and Claude Code will reconstruct the failure from context.

### 5. Refactor with a plan

**When to use this:** A change spans multiple files and you want to review the full scope before any edits are made.

**Prerequisite:** Press **Shift+Tab** until the mode indicator shows “plan."

**Example prompt:**

```
> refactor the auth module to use the new session store instead of SessionCache
```

**Expected result:** Claude Code analyzes the code and produces a numbered plan listing every file it will modify and the change in each. You can approve the plan as-is or amend it (e.g., “don’t touch the logout route”). No files are edited until you approve.

**Reference:** **[Permissions](https://code.claude.com/docs/en/permissions)**

### 6. Write tests for existing code

**When to use this:** A source file lacks coverage, or you need additional edge-case tests that match your project’s existing test conventions.

**Example prompt:**

```
> add tests for @src/billing/invoice.ts — cover the edge cases around partial refunds. match the style of the existing tests in tests/billing/
```

**Expected result:** Claude Code reads both the source file and the reference test directory, generates a new test file in the existing style, and runs it to confirm the tests pass. If obvious coverage gaps remain, it flags them and asks whether to address them.

### 7. Review a pull request

**When to use this:** You need to review or summarize a PR, particularly in an area of the codebase you do not know well.

**Prerequisite:** GitHub CLI authenticated (run `gh auth login` once).

**Example prompt:**

```
> /pr https://github.com/example/api/pull/4471
> is the error handling solid?
```

**Expected result:** Claude Code fetches the diff, review comments, and CI status, then reads the changed files in their full repository context. It can produce a focused review, draft review comments, verify a specific concern, or summarize the PR.

### 8. Onboard to a new repository

**When to use this:** You are working in a repository for the first time and need a structured overview of its architecture, build commands, and conventions.

**Example prompt:**

```
<table class="prompt"> <colgroup> <col style="width: 100%" /> </colgroup>
<tbody> <tr class="odd"> <td>&gt; /init<br /> &gt; give me a tour of this
codebase — where's the entry point, how is it structured, what should I
read first</td> </tr> </tbody> </table>
```

**Expected result:** `/init` scans the project and writes a `CLAUDE.md` file summarizing build commands, architecture, and conventions. The follow-up tour prompt produces a guided walkthrough of the project structure. Project context remains loaded for the rest of the session.

**Reference:** **[Memory and CLAUDE.md](https://code.claude.com/docs/en/memory)**

### 9. Work an issue end to end

**When to use this:** You want to read a ticket, implement the fix, and validate it in a single conversation without switching tools.

**Prerequisite:** Issue tracker connected via MCP (one-time `.mcp.json` configuration).

**Example prompt:**

```
<table class="prompt"> <colgroup> <col style="width: 100%" /> </colgroup>
<tbody> <tr class="odd"> <td>&gt; what's the top-priority issue assigned
to me?<br /> &gt; go ahead and fix it</td> </tr> </tbody> </table>
```

**Expected result:** Claude Code queries the issue tracker, reads the ticket, locates the relevant code, proposes a fix, and runs the tests. The session ends with a reviewable diff and the context needed to close the ticket.

**Reference:** **[MCP](https://code.claude.com/docs/en/mcp)**

### 10. Turn a recurring task into a Skill

**When to use this:** You repeat the same multi-step prompt regularly (pre-commit checks, standup summaries, PR descriptions, release notes) and want to make it reusable for the whole team.

**Example prompt:**

```
> make me a /ship skill that runs the tests, runs the linter, looks at git diff, and drafts a conventional-commit message — then shows me the message without committing
```

**Expected result:** Claude Code writes a `SKILL.md` file to `.claude/skills/ship/`. The `/ship` command is available immediately, with no restart required, and is shared with anyone who clones the repository. (The legacy `.claude/commands/` path is still supported, but skills are the recommended form.)

**Reference:** **[Skills](https://code.claude.com/docs/en/skills)**

## Appendix: Quick reference

| **#** | **Use case**                 | **Sample prompt**                                               |
| ----- | ---------------------------- | --------------------------------------------------------------- |
| 1     | Fix a failing test           | `the tests in [file] are failing — figure out why and fix them` |
| 2     | Understand unfamiliar code   | `walk me through how [module] works`                            |
| 3     | Find where something happens | `where do we [action] in this codebase?`                        |
| 4     | Triage an error              | Paste the stack trace, then ask: `what’s going on?`             |
| 5     | Refactor with a plan         | Shift+Tab → plan mode → describe the refactor                   |
| 6     | Write tests                  | `add tests for @[file] — match the style in [dir]`              |
| 7     | Review a PR                  | `/pr [URL]` then ask your question                              |
| 8     | Onboard to a repo            | `/init` then “give me a tour”                                   |
| 9     | Work an issue end to end     | `what’s my top-priority issue?` → `go ahead and fix it`         |
| 10    | Create a skill               | `make me a /[name] skill that [steps]`                          |

## Appendix: Resource directory

| **Resource**           | **Link**                                                                                         |
| ---------------------- | ------------------------------------------------------------------------------------------------ |
| Quickstart             | **[code.claude.com/docs/en/quickstart](https://code.claude.com/docs/en/quickstart)**             |
| Common workflows       | **[code.claude.com/docs/en/common-workflows](https://code.claude.com/docs/en/common-workflows)** |
| Permissions            | **[code.claude.com/docs/en/permissions](https://code.claude.com/docs/en/permissions)**           |
| Memory and `CLAUDE.md` | **[code.claude.com/docs/en/memory](https://code.claude.com/docs/en/memory)**                     |
| MCP connectors         | **[code.claude.com/docs/en/mcp](https://code.claude.com/docs/en/mcp)**                           |
| Skills                 | **[code.claude.com/docs/en/skills](https://code.claude.com/docs/en/skills)**                     |
| Built-in commands      | **[code.claude.com/docs/en/commands](https://code.claude.com/docs/en/commands)**                 |

For details on `/init`, @-references, permission modes, skills, MCP, and hooks, see **[code.claude.com/docs](https://code.claude.com/docs)**. Claude Code ships frequently—verify version-specific details against **[code.claude.com/docs](https://code.claude.com/docs)** before distributing internally.