# Claude Code power user tips

This article collects workflow tips from the Claude Code team at Anthropic. These practices cover parallel execution, planning, automation, verification, and customization—the patterns the team uses every day to ship code faster. Everyone’s setup is different, so experiment to see what works for you.

**Important:** The single most impactful tip in this guide is **verification**—giving Claude a way to check its own output. If you only adopt one practice, make it that one. See the **[Verification](#h_7dd53c5c29)** section below.

**Before you start: scope of this guide**

These are power-user patterns collected from individual engineers on the Claude Code team. As a result:

- Most commands shown here ship with Claude Code: /color and /btw are **built-in commands**, and /simplify and /loop are **bundled skills** that ship with the CLI. See the **[commands reference](https://code.claude.com/docs/en/commands)** and **[skills](https://code.claude.com/docs/en/skills)**. You can build your own skills by adding a SKILL.md file under .claude/skills/<name>/.

- The iMessage plugin ships in the official claude-plugins-official marketplace. Community plugins (for example the “ralph-wiggum” plugin) are not reviewed or sanctioned by Anthropic — check with your administrator before installing third-party plugins in a managed environment.

- Some capabilities—sandboxing, remote control, scheduled cloud jobs, voice—are **off by default** and may be disabled by your organization's policy. If a command or flag here returns "not available," your admin has likely not enabled it for your workspace.

Everything else in this guide works on a stock Claude Code install. When in doubt, run `/help` to see what is actually available in your session.

## Contents

| **Section**                     | **Covers**                                               |
| ------------------------------- | -------------------------------------------------------- |
| Working in Parallel             | Worktrees, subagent isolation, `/batch`                  |
| Planning Before Building        | Plan mode, model choice, effort levels                   |
| Prompting Effectively           | Pushback prompts, `/btw`                                 |
| Learning With Claude            | Explanatory output, diagrams, spaced repetition          |
| CLAUDE.md and Memory            | `/init`, @claude in PRs, auto-memory, auto-dream         |
| Verification                    | Chrome extension, Desktop app, `/simplify`               |
| Commands, Skills, and Subagents | Custom commands, agent definitions, code-review agents   |
| Hooks                           | Lifecycle events and patterns                            |
| Permissions and Safety          | Pre-approvals, auto mode, sandboxing, long-running tasks |
| Scheduled and Recurring Tasks   | `/loop`, `/schedule`                                     |
| Mobile and Remote Control       | Mobile app, teleport, remote control                     |
| Tool Integrations (MCP)         | Data analytics, bug fixing, plugins                      |
| Customizing Your Environment    | Terminal, status line, voice, output styles              |
| SDK and Multi-Repo Work         | `--bare`, `--add-dir`, forking, setup scripts            |

---

## Working in parallel

### Run multiple sessions at once

The biggest productivity unlock is running 3–5 Claude sessions in parallel, each in its own git worktree. Claude Code has native worktree support built in.

- From the CLI, run `claude --worktree` (or `claude --worktree my_worktree`) to start a session in an isolated worktree. Add `--tmux` to launch in its own Tmux session.

- From the Desktop app, open the Code tab and check the worktree checkbox.

- For non-git VCS (Mercurial, Perforce, SVN), define `WorktreeCreate` and `WorktreeRemove` hooks in your `settings.json` to get the same isolation.

To stay oriented across many sessions, name your worktrees, set up shell aliases (`za`, `zb`, `zc`) to jump between them, color-code your terminal tabs, and enable terminal notifications so you know when any Claude needs your attention. Many engineers keep a dedicated “analysis” worktree just for reading logs and running queries.

### Subagents with worktree isolation

Subagents can also run in isolated worktrees, which is especially powerful for large batched changes. Add `isolation: worktree` to your agent’s frontmatter:

```
# .claude/agents/worktree-worker.md
---
name: worktree-worker
model: haiku
isolation: worktree
---
```

Then prompt naturally: *“Migrate all sync IO to async. Batch the changes and launch 10 parallel agents with worktree isolation. Each agent should test its changes end to end, then put up a PR.”*

### /batch for large migrations

The `/batch` command interviews you about a migration, then fans the work out to as many worktree agents as needed — dozens, hundreds, or more. Each agent works in isolation, tests its own changes, and creates a PR independently.

```
> /batch migrate src/ from JavaScript to TypeScript
```

---

## Planning before building

### Start complex tasks in plan mode

Press **Shift+Tab** to cycle into plan mode. Pour your effort into the plan so Claude can one-shot the implementation. The typical flow is: enter plan mode → refine the plan → switch to auto-accept edits → Claude executes.

A few patterns from the team:

- Have one Claude write a plan, then spin up a second Claude to review it as a staff engineer.

- The moment something goes sideways, switch back to plan mode and re-plan rather than course-correcting mid-stream.

- After plan mode, Claude **automatically names your session** based on what you’re working on—you can also set a name upfront with `claude --name "auth-refactor"`.

### Use Opus with thinking for everything

Claude Code team’s reasoning: *“It’s the best coding model I’ve ever used, and even though it’s bigger & slower than Sonnet, since you have to steer it less and it’s better at tool use, it is almost always faster than using a smaller model in the end.”*

**The math:** less steering + better tool use = faster overall results, even with a larger model.

### Effort level

Run /effort to choose your effort level. The available levels are **low** (fewer tokens, faster), **medium**, **high** (more tokens, more intelligence), **xhigh**, **max**, and **auto** (Claude chooses per request). For complex coding and agentic work, switch to xhigh for deeper reasoning than high without the full token cost of max. Switch to max for hard debugging or architecture decisions where you want Claude to reason for as long as it needs. Max burns through usage limits faster, so activate it per session.

---

## Prompting effectively

Don’t accept the first solution—push Claude to do better. A few prompts that work well:

- **“Grill me on these changes and don’t make a PR until I pass your test.”** Forces Claude to validate your understanding before shipping.

- **“Prove to me this works.”** Have Claude diff behavior between `main` and your feature branch.

- **“Knowing everything you know now, scrap this and implement the elegant solution.”** Useful after a mediocre first attempt.

Write detailed specs to reduce ambiguity before handing work off. The more specific you are, the better the output.

### /btw for side questions

While Claude is actively working, use `/btw` to ask a quick question without interrupting it. It’s single-turn with no tool calls, but has full context of the conversation.

```
> /btw what does the retry logic do?
```

---

## Learning with Claude

Claude Code isn’t just for writing code—it’s a powerful learning tool when you configure it to explain and teach.

- **Enable “Explanatory” or “Learning” output style** in `/config` to have Claude explain the *why* behind changes.

- **Generate visual HTML presentations** explaining unfamiliar code.

- **Ask for ASCII diagrams** of new protocols and codebases.

- **Build a spaced-repetition skill:** explain your understanding, Claude asks follow-ups to fill gaps.

---

## CLAUDE.md and memory

### Invest in your CLAUDE.md

Share a single `CLAUDE.md` file at your repo root, checked into git, with the whole team contributing. The key practice: **anytime Claude does something incorrectly, add it to CLAUDE.md** so it knows not to repeat the mistake.

After every correction, end with: *“Update your CLAUDE.md so you don’t make that mistake again.”* Claude is very good at writing rules for itself.

### @claude in Code Reviews

Install the GitHub Action with `/install-github-app`, then tag `@claude` in PR comments to add learnings to `CLAUDE.md` as part of the review:

```
nit: use a string literal, not ts enum  @claude add to CLAUDE.md to never use enums, always prefer literal unions
```

This is “Compounding Engineering”—each correction makes every future session better.

### Auto-memory

Run `/memory` to configure Claude Code’s built-in memory system.

**Auto-memory** automatically saves preferences, corrections, and patterns between sessions. Memories are written to ~/.claude/projects/<project>/memory/ (one directory per git repo root). This is separate from your user-level ~/.claude/CLAUDE.md and project-level ./CLAUDE.md files, which you maintain by hand.

The naming maps to how REM sleep consolidates short-term memory into long-term storage.

### Advanced: Notes directory

One engineer on the team tells Claude to maintain a notes directory for every task and project, updated after every PR — then points `CLAUDE.md` at it.

---

## Verification — the #1 Tip

Giving Claude a way to verify its work will markedly improve the quality of the final result. If Claude can close the feedback loop on its own, it will iterate until the output is right.

Verification looks different per domain—bash commands, test suites, simulators, browser testing—but the principle is the same. Invest in domain-specific verification.

### The Chrome extension

For frontend work, install the Claude Code Chrome extension. Think of it like any other engineer: if you ask someone to build a website but don’t let them use a browser, will it look good? Probably not. With a browser, they’ll iterate until it does.

The team uses the Chrome extension every time they work on web code. Download it for Chrome or Edge at **[code.claude.com/docs/en/chrome](https://code.claude.com/docs/en/chrome)**.

### Desktop app for web servers

The Claude Desktop app bundles the ability to **automatically start and test web servers** in a built-in browser. You can set up something similar in CLI or VS Code using the Chrome extension, or just use the Desktop app directly.

### /simplify for Code Quality

Append `/simplify` to any prompt after making changes. It runs parallel agents that review changed code for reuse, quality, efficiency, and `CLAUDE.md` compliance—all in one pass.

```
> hey claude make this code change then run /simplify
```

---

## Commands, skills, and subagents

### Skills for repeated workflows

If you do something more than once a day, turn it into a skill. Skills are checked into `.claude/skills/<name>/SKILL.md` and shared with the team (the legacy `.claude/commands/` path still works, but skills are the recommended approach). A few ideas:

- A `/techdebt` command that runs at the end of every session to find duplicated code.

- A command that syncs 7 days of Slack, GDrive, Asana, and GitHub into one context dump.

- Analytics-engineer agents that write dbt models, review code, and test in dev.

Slash commands can include **inline Bash** to pre-compute info (like `git status`) without extra model calls.

### Subagents for PR workflows

Think of subagents as automations for your most common PR workflows. Drop `.md` files into `.claude/agents/`:

```
.claude/agents/   build-validator.md   code-architect.md   code-simplifier.md   verify-app.md
```

Each agent can have a custom name, color, tool set, allowed/disallowed tools, permission mode, and model. Set the **default agent for your main conversation** by adding `"agent"` to `settings.json` or using `claude --agent <name>`. Run `/agents` to get started.

### --agent for custom system prompts

Custom agents are a powerful primitive that often gets overlooked. Define a new agent in `.claude/agents`, then run `claude --agent=<name>`. Example of a read-only agent:

```
# .claude/agents/ReadOnly.md --- name: ReadOnly description: Read-only agent restricted to the Read tool only color: blue tools: Read ---  You are a read-only agent that cannot edit files or run bash.
```

### Leveraging subagents at runtime

- **Append “use subagents”** to any request where you want Claude to throw more compute at the problem.

- **Offload individual tasks to subagents** to keep your main agent’s context window clean and focused.

- **Route permission requests to Opus via a hook** — let it scan for attacks and auto-approve the safe ones.

### Code review agents

When a PR opens, Claude can dispatch a team of agents that each focus on a different concern — logic errors, security issues, performance regressions — and post inline comments. The Anthropic team built this for themselves first; code output per engineer increased significantly and reviews were the bottleneck.

---

## Hooks

Hooks let you deterministically run logic at points in the agent lifecycle. Ask Claude to add a hook to get started.

### Common hook patterns

| **Event**           | **Use case**                                                          |
| ------------------- | --------------------------------------------------------------------- |
| `SessionStart`      | Dynamically load context each time you start Claude                   |
| `PreToolUse`        | Log every bash command the model runs                                 |
| `PostToolUse`       | Auto-format code after Write/Edit to prevent CI failures              |
| `PermissionRequest` | Route permission prompts to Slack, WhatsApp, or Opus for review       |
| `Stop`              | Run deterministic checks on long tasks, or nudge Claude to keep going |
| `PostCompact`       | Re-inject critical instructions after context compression             |

Example `PostToolUse` hook for auto-formatting:

```
"PostToolUse": [
  {
    "matcher": "Write|Edit",
    "hooks": [{ "type": "command", "command": "bun run format || true" }]
  }
]
```

---

## Permissions and safety

### Pre-approve common commands

Run `/permissions` to pre-allow common safe commands and check them into your team’s `.claude/settings.json`. This is the **recommended alternative** to skipping permissions entirely — you get fewer prompts while keeping an auditable allowlist. **Full wildcard syntax is supported**—try `"Bash(bun run *)"` or `"Edit(/docs/**)"`.

Claude Code’s permission system layers prompt-injection detection, static analysis, sandboxing, and human oversight. A small set of safe commands is pre-approved out of the box; everything you add via `/permissions` is additive to that baseline.

### Auto mode

Auto mode lets Claude make permission decisions on your behalf. Classifiers evaluate each action before it runs — safe operations get auto-approved, risky ones still get flagged. You can switch permission modes at any time during a session using **Shift+Tab**.

### Sandboxing

Run `/sandbox` to opt into Claude Code’s open-source sandbox runtime. It runs on your machine and supports both **file and network isolation**, improving safety while reducing permission prompts. Three modes are available:

- Sandbox BashTool, with auto-allow

- Sandbox BashTool, with regular permissions

- No sandbox

### Long-running tasks

For very long-running tasks, ensure Claude can work uninterrupted. Recommended approaches:

- Prompt Claude to verify with a background agent when done.

- Use an agent `Stop` hook for deterministic checks (preferred for auditable workflows).

- Use the “ralph-wiggum” community plugin.

For sandboxed environments, use `--permission-mode=dontAsk` or `--dangerously-skip-permissions` to avoid blocks.

---

## Scheduled and recurring tasks

### /loop for local recurring tasks

`/loop` schedules a recurring task locally for up to 3 days at a time. A few examples the Claude Code team runs:

```
/loop 5m /babysit         # auto-address review, rebase, shepherd PRs /loop 30m /slack-feedback # auto put up PRs for Slack feedback /loop 1h /pr-pruner       # close out stale PRs
```

### /schedule for Cloud Jobs

Unlike `/loop`, scheduled jobs run in the **cloud** — they keep working even when your laptop is closed.

```
> /schedule a daily job that looks at all PRs shipped since   yesterday and updates our docs based on the changes. Use   the Slack MCP to message #docs-update with the changes
```

**Note:** Experiment with turning your most common workflows into a skill + a loop. It’s powerful.

---

## Mobile and remote control

### Work from your phone

Claude Code has a **mobile app**—download the Claude app for iOS/Android and tap the Code tab. An **iMessage plugin** is also available (`/plugin install imessage@claude-plugins-official`) to send tasks from any Apple device.

### Teleport sessions between devices

Move sessions back and forth between mobile, web, desktop, and terminal:

- `claude --teleport` (or `/teleport` from inside a session) continues a cloud session on your machine.

- `/remote-control` lets you control a local session from your phone or the web.

- `claude remote-control` lets you spawn a new local session from the mobile app. *Availability: Pro, Max, Ultra, Team, and Enterprise plans on CLI v2.1.51+.*

You can also enable **“Enable Remote Control for all sessions”** in `/config`.

---

## Tool integrations (MCP)

Connect Claude to your existing tools so it can search Slack, run BigQuery, grab Sentry logs, and more. Add MCP servers via claude mcp add or the "mcpServers" block in settings.json — see **[code.claude.com/docs/en/mcp](https://code.claude.com/docs/en/mcp)** for configuration.

### Data and analytics

Ask Claude to use the `bq` CLI to pull and analyze metrics on the fly—keep a BigQuery skill checked into your codebase. The Claude Code team's take: “Personally, I haven’t written a line of SQL in 6+ months.” This works for any database that has a CLI, MCP, or API.

### Bug fixing

Enable the Slack MCP, paste a bug thread into Claude, and just say **“fix”**—zero context switching. Or say **“go fix the failing CI tests”** without micromanaging how. Point Claude at **docker logs** to troubleshoot distributed systems—it’s surprisingly capable at this.

### Plugins

Plugins bundle LSPs (available for every major language), MCPs, skills, agents, and custom hooks. Install from the official Anthropic plugin marketplace, or stand up an internal marketplace for your organization—then check the marketplace reference into `settings.json` so it’s auto-added for every developer. Run `/plugin` to get started.

---

## Customizing your environment

### Terminal setup

Run `/config` to set light/dark mode and /terminal-setup to enable **Shift+Enter** for newlines in IDE terminals, Warp, or Alacritty (Apple Terminal is not supported by `/terminal-setup`). For Vim keybindings, open `/config` → Editor mode. The team recommends **Ghostty** for synchronized rendering and 24-bit color.

### Status line, color, and keybindings

- `/statusline` generates a custom status line based on your `.bashrc`/`.zshrc`—show model, directory, remaining context, cost, or anything else.

- `/color` changes the prompt input color—useful when you have 3–5 sessions open and need to tell them apart at a glance.

- `/keybindings` remaps any key. Settings live-reload and are stored in `~/.claude/keybindings.json`.

### Voice input

You can dictate your prompts instead of typing them. Most of the Claude Code team's coding is done by speaking—you speak roughly 3× faster than you type, and your prompts get more detailed as a result.

- **CLI:** run `/voice` then hold the space bar

- **Desktop:** press the voice button (microphone icon)

- **iOS:** enable dictation in your system settings

- **macOS native:** hit fn×2 for system dictation in any terminal

### Cloud sessions

Beyond the terminal, run additional sessions in the cloud from claude.ai/code. Use the `&` command to send a session to the cloud, or the `--teleport` flag to switch contexts between local and cloud sessions.

### Output styles

Run `/config` and set an output style. **Explanatory** has Claude explain frameworks and patterns as it works (great for new codebases). **Learning** has Claude coach you through changes. You can also create **custom** styles to adjust Claude’s voice.

### Spinner verbs

It’s the little things that make Claude Code feel personal. Ask Claude to customize your spinner verbs to add to or replace the default list. Check the `settings.json` into source control to share verbs with your team.

### Customize everything

Claude Code is built to work great out of the box, but when you do customize, **check `settings.json` into git** so your team benefits too. Configuration is supported per-codebase, per-subfolder, per-user, or via enterprise-wide policies.

**By the numbers:** dozens of settings and environment variables—see the **[settings reference](https://code.claude.com/docs/en/settings)**. Use the `"env"` field in `settings.json` to avoid wrapper scripts.

---

## SDK and multi-repo work

### --bare for Faster SDK Startup

By default, `claude -p` (and the TypeScript/Python SDKs) searches for local `CLAUDE.md` files, settings, and MCPs. For non-interactive usage, you usually want to specify these explicitly via `--system-prompt`, `--mcp-config`, `--settings`, etc. Add `--bare` for roughly 10× faster startup:

```
claude -p "summarize this codebase" \
    --output-format=stream-json \
    --verbose \
    --bare
```

**Note:** This was a design oversight when the SDK was first built. In a future version, the default will flip to `--bare`. For now, opt in with the flag.

### --add-dir for multi-repo work

When working across repositories, use `--add-dir` (or `/add-dir`) to give Claude access and permissions to additional folders. Or add `"additionalDirectories"` to your team’s `settings.json` to always include them.

### Forking a session

To branch off an existing session, run `/branch` from inside it, or `claude --resume <session-id> --fork-session` from the CLI.

### Setup scripts for cloud environments

In Claude Code cloud sessions and Claude Desktop, add a setup script that runs before each new cloud session—install dependencies, configure settings, set environment variables. The script is skipped on resume.

---

## Appendix: Quick reference

| **Area**         | **Key commands**                                             |
| ---------------- | ------------------------------------------------------------ |
| Parallel work    | `claude --worktree`, `/batch`, `isolation: worktree`         |
| Planning         | Shift+Tab, `/effort max`, `claude --name`                    |
| Memory           | `CLAUDE.md`, `/memory`, `/dream`, `@claude` in PRs           |
| Verification     | Chrome extension, `/simplify`, Desktop app                   |
| Automation       | `.claude/skills/`, `.claude/agents/`, `--agent`              |
| Hooks            | `PostToolUse`, `Stop`, `PostCompact`, `PermissionRequest`    |
| Permissions      | `/permissions`, auto mode, `/sandbox`                        |
| Scheduling       | `/loop`, `/schedule`                                         |
| Remote           | `--teleport`, `/remote-control`, mobile app, iMessage        |
| Customization    | `/statusline`, `/color`, `/voice`, `/keybindings`, `/config` |
| SDK & multi-repo | `--bare`, `--add-dir`, `/branch`                             |

---

## Appendix: Related articles

| **Resource**                | **Link**                                                                                       |
| --------------------------- | ---------------------------------------------------------------------------------------------- |
| Hooks reference             | **[code.claude.com/docs/en/hooks](https://code.claude.com/docs/en/hooks)**                     |
| Subagents and custom agents | **[code.claude.com/docs/en/sub-agents](https://code.claude.com/docs/en/sub-agents)**           |
| Scheduled tasks             | **[code.claude.com/docs/en/scheduled-tasks](https://code.claude.com/docs/en/scheduled-tasks)** |
| Chrome extension            | **[code.claude.com/docs/en/chrome](https://code.claude.com/docs/en/chrome)**                   |

Claude Code ships frequently. Verify version-specific details against **[code.claude.com/docs](https://code.claude.com/docs)** before distributing internally.