Skip to main content

Claude Code user FAQ

Short answers to the questions that come up most at office hours, with a link to go deeper. Organized by where you are in your first few weeks.

How to use this guide

Five sections follow the arc of a developer’s first weeks: getting started, day-to-day use, leveling up, common gotchas, privacy, and trust. Skim the section that matches where you are, or search for a specific question.

1. Getting started

Question

Answer

1.1 How do I install it?

Easiest: download Claude Desktop, sign in with your plan, and open the “Code” tab. Claude Code is built in, so there’s nothing else to install.

Terminal:

macOS/Linux: curl -fsSL https://claude.ai/install.sh | bash
​Windows PowerShell: irm https://claude.ai/install.ps1 | iex
​Homebrew: brew install --cask claude-code
​WinGet: winget install Anthropic.ClaudeCode
Then run claude from any repo.


Reference: Quickstart

1.2 Installed, but “claude: command not found”

The native installer puts the binary at ~/.local/bin/claude (Windows: %USERPROFILE%\.local\bin). Add that directory to your PATH, e.g. export PATH="$PATH:$HOME/.local/bin" in ~/.zshrc or ~/.bashrc, then restart your terminal.

1.3 Login opens a browser on the wrong machine / I’m on SSH

Press c at the login prompt to copy the auth URL. Open it in a local browser, then paste the code back into the terminal.

1.4 Auth errors right after login, but I have access

400 “organization disabled”: a stray ANTHROPIC_API_KEY env var is overriding your login. Unset it, remove from your shell profile, restart. Run /status to confirm which auth is active.
​403 Forbidden: your admin hasn’t enabled Claude Code for your workspace yet, or a corporate proxy is interfering.

1.5 Is Claude Code included in my plan?

Yes. It’s included with paid Claude plans and with Console (API) access. Sign in with your work account; SSO is handled automatically. A 403 after login usually means your admin still needs to enable it for the workspace.


Reference: Authentication

1.6 Claude Code vs. chat in Claude?

Claude Code: a coding agent that reads your repo, edits files, and runs commands. It’s the “Code” tab in Claude Desktop, and also runs in your terminal or IDE.
​Chat in Claude (web, Claude Desktop, or mobile): chat for conversations and one-off questions.
Same models underneath, different shape of tool.


Reference: Overview

1.7 Does it work in my IDE?

Yes. Extensions are available for VS Code and JetBrains IDEs (IntelliJ, PyCharm, etc.). Same features, embedded in the editor instead of a separate terminal.


Reference: VS Code · JetBrains

1.8 How is this different from Copilot/Cursor autocomplete?

Autocomplete suggests the next few lines. Claude Code is an agent: give it a task (“fix the failing tests”) and it reads files, runs commands, and makes multi-file edits until done. Less “finish my sentence,” more “here’s a problem, go work it.”


Reference: Overview

1.9 What should I try first?

Point it at a tedious-but-not-hard bug you’ve been putting off. Example: “the test in [file] is flaky, figure out why.” Let it read the code instead of you explaining the code.


Reference: Common use cases

1.10 How do I update it?

Native installs auto-update in the background. To force one now, run claude update.
Homebrew/WinGet don’t auto-update: run brew upgrade claude-code or winget upgrade Anthropic.ClaudeCode periodically.


Reference: Setup: updates


2. Day-to-day use

Question

Answer

2.1 It keeps asking permission for the same commands

Approvals last for the current session by default. To make them persist:
• Pick “always allow” at the prompt
• Add the pattern to permissions.allow in .claude/settings.json
• Or run /permissions to manage interactively


Reference: Permissions

2.2 Permission modes and how to switch

Press Shift+Tab to cycle modes:

  • auto · auto-approves with a background safety check. Available unless your organization has turned it off in managed settings, on supported models.

  • manual · asks before risky edits or commands

  • acceptEdits · file edits go through; still asks before running commands

  • plan · read-only; proposes a plan and waits for approval


Reference: Permission modes

2.3 What is /init and when do I run it?

Run it once, early, in any repo you’ll work in more than once. It scans the project and writes CLAUDE.md with build commands, architecture, and conventions. Every future session loads it automatically, so Claude starts with context.

2.4 What goes in CLAUDE.md?

Things tooling can’t enforce that a new teammate would get wrong on day one: “deploy from release, not main”, “all IDs are strings”, “never call the DB directly from a route handler.” Keep it under two screens; longer gets skimmed.

2.5 Claude isn’t following my CLAUDE.md

• Too long or too vague: trim to the rules that actually matter
• Buried in prose: put hard rules near the top, use imperative language (“Never X. Always Y.”)


Reference: Best practices

2.6 Point it at a specific file without pasting it

Type @ then the path (tab-completes). The mentioned file is read before Claude responds.


Reference: Common workflows

2.7 Paste a screenshot into the prompt

Drag the image into the terminal, or press Ctrl+V. On Mac that’s Ctrl, not Cmd (Cmd+V pastes text). Works for error dialogs, UI mockups, whiteboard photos.

2.8 Copy Claude’s response out of the terminal

/copy puts the last response on your clipboard. /export writes the whole conversation to a file.

2.9 Get a previous session back

claude --continue resumes the most recent one. claude --resume opens a list to pick from. Sessions are stored locally per project directory.

2.10 Switch models

/model opens the picker. Set a default in .claude/settings.json if you want the same model every session.

2.11 Extended thinking

On by default. The reasoning itself is hidden in the normal view; press Ctrl+O to switch to the verbose transcript if you want to read it. Use /effort to dial depth up or down. Worth the extra latency for tricky debugging or architecture calls.

2.12 Stop it mid-task

Press Ctrl+C to cancel the current generation, then tell it what to do instead. No need to start the conversation over.


3. Leveling up

Question

Answer

3.1 What is MCP?

MCP connects Claude Code to your external tools: GitHub, Linear, Slack, your database, your observability stack. One .mcp.json config and Claude can read your issues, query your data, and work the same tools you do. Common first connector: your issue tracker.


Reference: MCP

3.2 Wire up your first MCP server

• Add a .mcp.json at the project root, or use claude mcp add
• Each entry names a server package plus any env vars (usually an auth token)
• Restart Claude Code and run /mcp to confirm it’s connected


Reference: MCP setup

3.3 What are hooks for?

Shell scripts that fire on events (before a tool runs, after a file edit, when Claude is waiting on you). Common first hook: a Notification hook that pings your desktop when Claude needs input. Same mechanism can run your linter after every edit, post to Slack, or block edits to protected paths.


Reference: Hooks guide

3.4 Make a reusable prompt / skill

Create .claude/skills/ship/SKILL.md and the folder name becomes the command: /ship. Plain English, no special syntax. Easiest path: ask Claude to write it for you. (The legacy .claude/commands/ship.md path still works.)


Reference: Skills

3.5 Skills vs. legacy commands

Same mechanism; commands have been merged into skills. .claude/commands/foo.md and .claude/skills/foo/SKILL.md both create /foo. The skill form is preferred and gives you a folder for supporting files (reference docs, templates, helper scripts).


Reference: Skills

3.6 What are subagents good for?

Parallel work: search different parts of the codebase, review a diff along separate dimensions, or generate competing implementations at the same time. The main session aggregates the results.


Reference: Subagents

3.7 Run non-interactively (CI / scripts)

claude -p "your prompt" runs once and prints the result. Good for CI hooks, pre-commit checks, or piping into other tools. Auth via your logged-in session or ANTHROPIC_API_KEY.


Reference: Unix-style usage

3.8 Undo what it did

/rewind rolls back to an earlier checkpoint. Checkpoints are taken automatically at every prompt you send. For anything already committed, use a normal git revert.


Reference: Checkpointing

3.9 Share your setup with the team

Check .claude/ into the repo (CLAUDE.md, commands, MCP config). Anyone who clones the repo gets the same setup automatically. Skills can also be packaged as a plugin that teams install via /plugin.


Reference: Plugins


4. Common gotchas

Question

Answer

4.1 Can’t find files / search returns nothing

Claude Code ships with a bundled copy of ripgrep, so you do not need to install it. The bundled binary can fail on Alpine/musl systems; in that case install a system copy (apk add ripgrep) and set USE_BUILTIN_RIPGREP=0 so Claude uses it instead.

4.2 Copy/paste and scroll broken over SSH or in tmux

The terminal UI captures mouse events. Hold Shift while selecting to bypass it, or configure tmux to pass mouse events through. /copy and /export sidestep the issue entirely.

4.3 Slow on WSL

Reading Windows files through /mnt/c/ is a known penalty. Move the repo into the WSL filesystem (~/ instead of /mnt/c/...). The speed difference is dramatic.

4.4 Image paste isn’t working on Mac

Use Ctrl+V, not Cmd+V. Cmd+V pastes text; Ctrl+V is the image-from-clipboard path.

4.5 Wildcard permission rule doesn’t match

Build rules incrementally: approve commands interactively first, check what got written to settings, then generalize.

4.6 Non-interactive -p mode behaves differently

  • MCP servers that need OAuth can’t prompt in non-interactive mode

  • Interactive approvals don’t carry over

For non-interactive/CI runs, prefer API-key auth and MCP servers configured with env-var tokens.

4.7 Ran out of context mid-task

/compact summarizes earlier conversation to free up space. /clear starts fresh while keeping CLAUDE.md and settings loaded. For long tasks, break into steps with a /clear between phases.


Reference: Managing context


5. Privacy and trust

Question

Answer

5.1 Does Anthropic train on my code?

No. Under your organization’s Team/Enterprise terms, your code and conversations are not used to train models, unless your organization has chosen to provide its data for model improvement, such as through the Development Partner Program. If you send feedback with /feedback, we may use it to improve our products and services.


Reference: Data usage

5.2 Where does my code actually go?

Claude Code runs on your machine. Source files are read locally, and only the portions needed for the current task are sent to the API to generate a response. Nothing is indexed or uploaded as a whole repo. Your code isn't used for training unless your organization has chosen to provide its data for model improvement. If you send a report with /feedback, or choose to share your session transcript after a survey, that conversation, including any code in it, is sent to Anthropic.


Reference: Data usage

5.3 Can anyone else see my conversations?

Teammates can't open your local sessions unless you share them. Local sessions are stored on your machine, per project directory. Use /export if you want to share a conversation. Your company may be able to review your sessions. Cloud sessions set to Team visibility, or started from Slack, can be visible to other members of your organization.

5.4 How do I keep secrets and .env files out of the conversation?

Claude only reads files it needs for the task; it doesn’t scan your whole repo. To hard-block specific files, add a Read deny rule in .claude/settings.json (e.g. "Read(.env*)"). Denied files can’t be read even if you accidentally ask for them.


Reference: Permissions

5.5 What can “acceptEdits” mode do without asking me?

File edits go through without a prompt. It still asks before running shell commands, making network calls, or touching anything outside your working directory. For tighter control, stay in default mode.


Reference: Permissions


Appendix: Still stuck?

Resource

What it’s for

/help

Built-in command listing what’s available in your session

/feedback

File an issue from the terminal (alias for /bug)

Everything here, in detail

Your team’s #claude-code channel

Small wins and weird errors both belong there


Appendix: Resource directory

Claude Code ships frequently. Verify version-specific details against code.claude.com/docs before distributing internally.

Did this answer your question?