# Claude Code champion kit

Adoption of a new developer tool rarely happens just because of a rollout announcement. It happens because someone on the team begins using the tool well, talks about it openly, and makes it easy for others to follow. This kit is designed to support that effort without turning it into a second job. It gives shape to things you are likely already doing and provides material you can hand directly to colleagues.

The work you do as a champion has a disproportionate effect. Every example you share shortens the learning curve for the engineers who come after you, and every question you answer in public turns one person’s experience into something the whole team can build on. You are acting as a multiplier for your team, not as a help desk, and this guide is structured to keep the role sustainable on those terms.

## How to use this guide

The champion role consists of three behaviors that reinforce one another: sharing what you discover, being the person people ask, and growing the circle of active users. The sections below cover each in turn, followed by a thirty-day playbook, guidance for responding to common concerns, and a quick-reference sheet you can hand to anyone.

Use whatever fits your team and set aside whatever does not. Nothing here is a checklist you are expected to complete; it is a set of patterns that have worked across many engineering organizations.

---

## Phase 1: The champion role

### What a champion does

| **Behavior**             | **What it looks like in practice**                                                                                                                                                       | **Why it matters**                                                                                                                                                                      |
| ------------------------ | ---------------------------------------------------------------------------------------------------------------------------------------------------------------------------------------- | --------------------------------------------------------------------------------------------------------------------------------------------------------------------------------------- |
| Share what you discover  | Post the prompts, screenshots, and small wins from your own work in the places your team already reads, such as an engineering channel, a standup thread, or a pull-request description. | Examples drawn from your own codebase are more persuasive than any external documentation, because colleagues can see exactly how the tool applies to the problems they share with you. |
| Be the person people ask | When a colleague asks how you accomplished something, respond with the actual prompt you used so they can apply it directly to their own task.                                           | A concrete, runnable example removes the gap between curiosity and a first successful use, which is where most adoption efforts stall.                                                  |
| Grow the circle          | Establish a small number of lightweight, recurring habits—such as a dedicated channel or a weekly thread—so that momentum continues even when your attention is elsewhere.               | Adoption that depends on a single person is fragile. Adoption that is carried by shared habits continues to compound on its own.                                                        |

Most of this fits naturally inside the work you are already doing. The difference is a small amount of additional intention about where your discoveries are posted and how your answers travel.

### Why this matters

Tools spread inside an organization when someone trusted demonstrates that they are worth the effort. Documentation can describe what is possible, but a colleague’s example—drawn from the same codebase, the same workflows, and the same constraints—is what moves people from curiosity to a first attempt. By making your own experience visible, you remove the most common reason adoption stalls: not knowing where to start.

### What this should cost you

It is worth setting expectations with yourself and with your lead. The activities below are intended to fit inside a normal working week, and the role should remain a multiplier on your existing work rather than an additional support responsibility.

| **Activity**                            | **Time per week** | **Guidance**                                                                                                                                                   |
| --------------------------------------- | ----------------- | -------------------------------------------------------------------------------------------------------------------------------------------------------------- |
| Posting wins and prompts                | About 15 minutes  | Capture these in the moment with a screenshot and one or two sentences; avoid turning them into formal write-ups.                                              |
| Answering questions in a shared channel | About 20 minutes  | Answer publicly once, then link back to that answer when the question recurs.                                                                                  |
| Hosting a weekly show-and-tell thread   | About 5 minutes   | You post the opening prompt; the team supplies the content.                                                                                                    |
| Optional pairing or walkthroughs        | 0–30 minutes      | Reserve this for colleagues who are genuinely blocked, and offer the **[Quickstart](https://code.claude.com/docs/en/quickstart)** link before scheduling time. |

---

## Phase 2: Share what you discover

Your own experience is the most persuasive material your colleagues will encounter, because it is specific to the codebase, workflows, and problems you all share. Documentation tells people what is possible; your posts show them what is actually working in your environment.

### What is worth sharing

The most useful posts describe a technique a colleague can reuse tomorrow rather than an outcome that is already complete. Techniques compound as they spread through a team; status updates do not.

| **Worth sharing (a technique others can reuse)**                                                                                                       | **Less useful (a status update)**              |
| ------------------------------------------------------------------------------------------------------------------------------------------------------ | ---------------------------------------------- |
| “I learned that @-mentioning a directory works — pointing it at `@src/components/` and asking which were missing tests surfaced two I had overlooked.” | “I migrated the payments service with Claude.” |
| “Plan mode (Shift+Tab) shows exactly which files will be touched before any edit is made, which is why I am comfortable using it on shared code.”      | “Claude saved me a lot of time this sprint.”   |
| “I configured a Stop hook so I receive a desktop notification when a long task completes; configuration is in the thread.”                             | “I closed eight tickets this week.”            |
| “Running `/init` generates a `CLAUDE.md` from the repository so the assistant stops re-asking about our conventions.”                                  | “Claude is really good; you should try it.”    |

### Where to share it

Post wherever your team already reads. The goal is to place examples in the path of normal work rather than to create a new destination.

| **Location**                                    | **Best suited for**                                                        | **Recommended format**                                                                      |
| ----------------------------------------------- | -------------------------------------------------------------------------- | ------------------------------------------------------------------------------------------- |
| A `#claude-code` or general engineering channel | Discoveries, prompts, and “today I learned” moments                        | A screenshot accompanied by one or two sentences of context                                 |
| Pull-request descriptions                       | Demonstrating the approach on real code that reviewers are already reading | A single line such as “Claude and I did this refactor; happy to walk through the approach.” |
| Standups or weekly written updates              | Normalizing usage with leads and skip-level managers                       | One sentence describing one concrete outcome                                                |
| Team wiki or internal documentation             | Durable patterns, custom skills, and `CLAUDE.md` examples                  | A short page, linked from the channel topic so it remains discoverable                      |

### The format that works

A screenshot accompanied by a single line of context, or a brief before-and-after description, is generally the right level of detail. Keep each post short enough that someone scrolling past still absorbs the point. A long write-up tends to be saved for later and forgotten, whereas a short post with a screenshot tends to be copied and tried.

### Example posts

The following are illustrations of tone and length rather than templates to copy verbatim.

*Learned today that @-mentioning a directory works. I pointed it at `@src/components/` and asked which components were missing tests, and it surfaced two I had forgotten about.*

*I configured a Stop hook so I receive a desktop notification when a long task completes. I started a refactor, stepped away, and was notified when it finished. Configuration is in the thread.*

*Plan mode is the reason I am comfortable using this on code that matters. Press Shift+Tab until you see “plan”; it lays out exactly which files it intends to touch before changing anything.*

---

## Phase 3: Be the person people ask

Once you have shared a few examples, questions will follow. This is where the champion role has the greatest leverage, because a good answer to one person frequently unblocks several others who are watching the same channel.

### Answer with a prompt rather than an explanation

When a colleague asks how you accomplished something, the most useful response is the prompt you actually used. They will learn more from running that prompt against their own problem than from any description you could write, and it gives them something they can act on immediately.

**Colleague:** *How did you get it to find that race condition?*

**Champion:** *I asked, “The test in @tests/scheduler.test.ts is flaky — figure out why,” and it traced two unjoined promises in the scheduler. Try the same phrasing on your test.*

### Point at the feature rather than the documentation

A response such as “Try plan mode—press Shift+Tab until you see it” is more useful in the moment than a link to the documentation. If the person needs more depth later they will find it on their own; right now they need the single thing that unblocks them.

### Questions you are likely to hear

The table below covers the questions champions are asked most frequently, along with a suggested response and the resource to offer when the person is ready for more depth.

| **Question you are likely to hear**                | **Suggested response**                                                                                                                                                                                                       | **Follow-up resource**                                                                                                  |
| -------------------------------------------------- | ---------------------------------------------------------------------------------------------------------------------------------------------------------------------------------------------------------------------------- | ----------------------------------------------------------------------------------------------------------------------- |
| “What should I try it on first?”                   | Recommend a real but contained task — ideally a bug or chore the person has been postponing because it is tedious rather than difficult.                                                                                     | **[Common workflows](https://code.claude.com/docs/en/common-workflows)**                                                |
| “How do I trust it with my code?”                  | Introduce plan mode: pressing Shift+Tab cycles into it, Claude proposes exactly what it intends to change, and nothing is modified until the user approves.                                                                  | **[Permission modes](https://code.claude.com/docs/en/permission-modes)**                                                |
| “Is the setup worth the effort?”                   | If they have Claude Desktop, there’s nothing to install: sign in and open the “Code” tab. A terminal install takes roughly two minutes. Running `/init` once is sufficient to begin working.                                 | **[Quickstart](https://code.claude.com/docs/en/quickstart)**                                                            |
| “It produced an incorrect result.”                 | Encourage them to provide the failure back to Claude — pasting the error message or failing test is far more effective than rephrasing the original request.                                                                 | **[Common workflows](https://code.claude.com/docs/en/common-workflows)**                                                |
| “It does not understand our codebase conventions.” | Suggest running `/init` to generate a `CLAUDE.md` file, then adding the team’s conventions, test commands, and any directories that should be avoided.                                                                       | **[CLAUDE.md documentation](https://code.claude.com/docs/en/memory)**                                                   |
| “Is this just autocomplete?”                       | Offer a brief demonstration in which Claude explains an unfamiliar file, traces a bug across services, or drafts a migration plan — tasks that require reasoning across the repository rather than completing a single line. | A two-minute live demonstration                                                                                         |
| “What about security and data handling?”           | Refer this question to your administrator. Your organization’s deployment and data-handling policy is already configured, and champions should not improvise this answer.                                                    | **[Security](https://code.claude.com/docs/en/security)** · **[Data usage](https://code.claude.com/docs/en/data-usage)** |

---

## Phase 4: Grow the circle

The objective is not to build a program or to own a rollout. It is to establish a small number of lightweight habits that allow momentum to continue after you have stopped actively driving it. When questions in the channel are being answered by people other than you, the role has done its job.

### Patterns that tend to work

| **Pattern**                       | **How to run it**                                                                                                                                                                                                                                      | **Effort required**                                |
| --------------------------------- | ------------------------------------------------------------------------------------------------------------------------------------------------------------------------------------------------------------------------------------------------------ | -------------------------------------------------- |
| **A dedicated channel**           | Create a `#claude-code` channel (or a recurring thread in an existing one), pin the **[Quickstart](https://code.claude.com/docs/en/quickstart)** link and one strong example, and answer questions publicly so each answer benefits everyone watching. | Approximately five minutes to set up, then ambient |
| **A weekly show-and-tell thread** | Each Friday, post “What did Claude help you with this week?” No preparation, slides, or meeting are required; screenshots and short descriptions are sufficient.                                                                                       | Approximately two minutes per week                 |
| **Share a custom skill**          | Post your most useful `.claude/skills/<name>/SKILL.md` file — for example a `/ship` skill that runs tests and lint before committing — with a one-line description. Because skills are plain Markdown, colleagues can adopt them immediately.          | Approximately five minutes per skill               |
| **Pair on a first task**          | Offer a single fifteen-minute pairing session to anyone getting started. One successful outcome on their own code is more persuasive than any presentation.                                                                                            | Approximately fifteen minutes per person           |
| **Identify the next champion**    | The colleague who asks you the most questions is usually ready to take on this role. Forward them this kit and divide the channel responsibilities between you.                                                                                        | Negligible                                         |

### A thirty-day playbook

If a loose plan is helpful, the sequence below reflects what tends to work across most teams. Adjust freely to fit your context.

| **Week** | **Recommended activity**                                                                                                                                        | **Signal that it is working**                                                              |
| -------- | --------------------------------------------------------------------------------------------------------------------------------------------------------------- | ------------------------------------------------------------------------------------------ |
| Week 1   | Create the channel, pin the **[Quickstart](https://code.claude.com/docs/en/quickstart)**, and post two or three of your own examples with the prompts included. | A few colleagues react or reply, and at least one question is asked in the channel.        |
| Week 2   | Start the weekly show-and-tell thread, answer every question publicly, and share one custom skill or `CLAUDE.md` snippet.                                       | Someone other than you posts an example of their own.                                      |
| Week 3   | Offer two or three short pairing sessions and consolidate the most common questions and answers into a pinned FAQ message.                                      | You see repeat usage — the same colleagues returning rather than trying once and stopping. |
| Week 4   | Identify a second champion and share a brief summary of what is working and what is not with your lead or administrator.                                        | Questions in the channel are being answered by people other than you.                      |

### When someone wants to go deeper

You are the warm introduction rather than the onboarding program. When a colleague moves past “should I try this” into “how do I become effective with it,” point them to the official **[Quickstart](https://code.claude.com/docs/en/quickstart)** and **[Common workflows](https://code.claude.com/docs/en/common-workflows)** pages. They contain short sections covering the features that are genuinely useful but difficult to discover on your own.

---

## Phase 5: Responding to common concerns

Healthy skepticism is to be expected; engineers should be cautious about new tools. The most effective response is rarely to argue the general case. Instead, acknowledge the concern, offer a brief reframe, and propose one concrete demonstration on the person’s own code. Most concerns are resolved by a single successful experience.

| **Concern**                                   | **Suggested response**                                                                                                                                                                                       | **Evidence to offer**                                                      |
| --------------------------------------------- | ------------------------------------------------------------------------------------------------------------------------------------------------------------------------------------------------------------ | -------------------------------------------------------------------------- |
| “I am faster without it.”                     | That is likely true for code the person writes routinely. Suggest trying it on the work they tend to avoid — legacy files, unfamiliar services, or test scaffolding — where the leverage is highest.         | Time one tedious task both ways and compare.                               |
| “I do not trust AI to touch production code.” | Agree that no change should land unread. Plan mode combined with normal diff review means nothing is applied that the engineer has not inspected — the same standard as any pull request.                    | Demonstrate plan mode on a real file.                                      |
| “It will make junior engineers weaker.”       | Used well, it is an effective explainer. Encourage junior engineers to ask Claude to explain a file and its call sites before asking it to change anything.                                                  | Run “Explain @file and where it is called from” together.                  |
| “I tried it once and it hallucinated.”        | This is usually a context problem rather than a model problem. @-mentioning the relevant files, running `/init`, and providing the actual error output typically resolves it.                                | Re-run their original prompt with proper @-context.                        |
| “We do not have time to learn another tool.”  | Claude Code is a tab in the Claude app they may already use, or a terminal command, rather than a platform to learn. If it does not return value within the first session, it is reasonable to set it aside. | Open the “Code” tab (or a two-minute terminal install), then one real bug. |

---

## Appendix: Quick-reference sheet

The techniques below are the ones that most reliably move someone from a first trial to daily use. This table is intended to be pinned in a channel or shared on its own.

| **Technique**                    | **How to apply it**                                                                                                                                        |
| -------------------------------- | ---------------------------------------------------------------------------------------------------------------------------------------------------------- |
| Provide the right context        | Use `@file` or `@directory/` references, or paste the error or log output directly. Supplying relevant context is more effective than elaborate prompting. |
| Review the plan before the edit  | Press **Shift+Tab** to enter plan mode. Claude will describe the intended changes for your approval before executing them.                                 |
| Teach it your repository         | Run `/init` to generate a `CLAUDE.md` file, then add your conventions, test commands, and any directories that should not be modified.                     |
| Reuse a workflow                 | Save a `SKILL.md` file in `.claude/skills/<name>/` to create a `/name` skill that the entire team can use.                                                 |
| Stay informed during long tasks  | Configure a Stop hook to receive a desktop notification when a long-running task completes.                                                                |
| Recover from an incorrect result | Rather than rephrasing the request, paste the failing test or stack trace back to Claude and ask it to address that specific failure.                      |
| Keep edits surgical              | Ask for a diff, or specify “only change X.” Claude respects scope when scope is stated.                                                                    |

---

## Appendix: Resource directory

| **Resource**                   | **Link**                                                                                         |
| ------------------------------ | ------------------------------------------------------------------------------------------------ |
| Quickstart                     | **[code.claude.com/docs/en/quickstart](https://code.claude.com/docs/en/quickstart)**             |
| Common workflows               | **[code.claude.com/docs/en/common-workflows](https://code.claude.com/docs/en/common-workflows)** |
| Skills                         | **[code.claude.com/docs/en/skills](https://code.claude.com/docs/en/skills)**                     |
| Anthropic Academy              | **[anthropic.com/learn](https://www.anthropic.com/learn)**                                       |
| Full Claude Code documentation | **[code.claude.com/docs](https://code.claude.com/docs)**                                         |

Thank you for taking on this role. People adopt new tools because someone they trust showed them it was worth the effort, and that is the contribution you are making. Claude Code is updated frequently; please verify version-specific details against **[code.claude.com/docs](https://code.claude.com/docs)** before distributing this material internally.