# Claude Code communications kit

This kit covers launch communications, a twenty-message "tips and tricks" drip campaign, and a quick-reference FAQ for the questions you’ll get asked most. Each message links out to a docs page developers can go deeper on.

## How to use this kit

Three parts, in the order you’ll need them. **Part 1** is your launch announcement—one primary message in email and Slack formats, with swap-in variants for an executive-sponsored send and pilot groups. **Part 2** provides twenty drip-campaign messages packaged as ready-to-paste Slack/Teams posts. **Part 3** is a quick-reference FAQ and link directory.

**Treat everything in this kit as draft copy, not finished copy.** Rewrite each message in your org’s voice, swap the example tasks for real bugs and modules from your own codebase, and replace the [bracketed placeholders] before sending. The announcements that actually drive adoption are the ones that read like someone at your company wrote them.

---

## Part 1: Launch communications

One announcement in two formats, plus two optional variants. Pick whichever fits your rollout and rewrite it from there.

### 1.1 Before you send

| **Item**                                                                                                                                | **Why it matters**                                                                  |
| --------------------------------------------------------------------------------------------------------------------------------------- | ----------------------------------------------------------------------------------- |
| **`#claude-code` channel created** and linked in the message                                                                            | Gives questions one place to land                                                   |
| **Claude Desktop sign-in tested** on at least one machine in your environment (and the terminal install command, if you’re offering it) | Catches proxy/firewall issues before 200 people hit them                            |
| **Security/data-handling link** ready — [Data Usage](https://code.claude.com/docs/en/data-usage) or your internal equivalent            | “Where does my code go?” will be the first reply                                    |
| **One concrete first task** chosen — a real bug or file in *your* codebase                                                              | Generic examples don’t convert; “fix the flaky test in `auth_test.go`” does         |
| **A named owner** for the channel for the first 48 hours                                                                                | Unanswered launch-day questions kill momentum                                       |
| **A C-suite sponsor** lined up to send (or co-sign) the announcement                                                                    | Exec-sent launches consistently see higher first-week adoption than admin-sent ones |

### 1.2 The announcement

Use this as your standard org-wide rollout message. It covers what Claude Code is, gets readers running in two minutes, hands them one concrete task to try, and answers “where does my code go?” before anyone has to ask.

**Email**

- **Subject:** Claude Code is live for [Engineering / your team]Team —As of today you have access to **Claude Code** — an AI coding agent that reads your actual codebase and works through real tasks end-to-end: debugging, refactors, tests, PRs. It’s not autocomplete and it’s not a chat window. It edits files, runs your commands, and asks permission before anything risky.Get running in two minutes: download Claude Desktop, sign in with your company account, and open the Code tab. Claude Code is built in. Prefer the terminal?```
curl -fsSL https://claude.ai/install.sh | bash
cd <your-repo>
claude
```

Then run `/init` once — Claude reads your project and writes a `CLAUDE.md` with your build commands and conventions, so you stop re-explaining the basics.Then try one of these on the repo you’re already in:

- *“The test in [file] is flaky — figure out why and fix it”*

- *“Walk me through how [module] handles [X]”*

- *“Look at my working diff and tell me what’s risky before I push”*

**Where your code goes.** Where your code goes. Claude Code runs on your machine and talks directly to Anthropic’s API — no third-party servers in the loop. It asks before editing files or running commands. Under our Enterprise agreement, Anthropic does not use your code or prompts to train its models. Details: **[Data Usage](https://code.claude.com/docs/en/data-usage)** · **[Security](https://code.claude.com/docs/en/security)****Where to go with questions:** `#claude-code`. [Owner name] is watching it this week.— [Name]**P.S.** Prefer your editor or terminal? There’s a **[VS Code extension](https://code.claude.com/docs/en/vs-code)**, a **[JetBrains plugin](https://code.claude.com/docs/en/jetbrains)**, and a terminal CLI — same agent.

**Slack / Teams**

- 🚀 **Claude Code is live for [team]**AI coding agent, reads your repo, does real work — bugs, refactors, tests, PRs. Asks before it touches anything.Get started: download Claude Desktop, sign in with your [company] account, open the Code tab. Terminal instead?```
curl -fsSL https://claude.ai/install.sh | bash
cd <your-repo>
claude
```

**First thing to try** → run `/init`, then: *“the test in [file] is flaky — figure out why and fix it.”*🔒 Runs in your terminal, talks only to Anthropic’s API. Under our Enterprise plan your code and prompts aren’t used to train models. **[Data usage →](https://code.claude.com/docs/en/data-usage)**📚 **[Quickstart](https://code.claude.com/docs/en/quickstart)** · **[VS Code](https://code.claude.com/docs/en/vs-code)** · **[Free 1-hr course](https://anthropic.skilljar.com/claude-code-in-action)**Questions → this thread. [Owner] is on point.

### 1.3 Variant: Executive sponsor send

**Send this from your sponsoring C-suite executive**—CTO, CIO, or SVP Engineering — under their name and from their account. Launches that go out under an exec’s name consistently see higher open rates and faster first-week activation than the same message from an admin or tooling team. It signals a company priority rather than an optional experiment.

This version is deliberately stripped to **one ask**: install it and run it on one real task. No feature tour, no FAQ. The exec’s job is to make the ask land that day; 1.2 and `#claude-code` handle the how.

**Email**

| **Subject:** One thing I’d like every engineer to try this week<br>Team —<br>We’ve turned on **Claude Code** for all of engineering. It’s an AI agent that works directly on your actual codebase — and the early results from teams already using it are strong enough that I want everyone on it this week.<br>I’m asking for ten minutes: download Claude Desktop, sign in with your [company] account, and open the Code tab. Or, if you prefer the terminal:

```
curl -fsSL https://claude.ai/install.sh | bash
cd <your-repo>
claude
```

<br>Then hand it one real task — the bug you’ve been putting off, or *“walk me through how [module] works.”*<br>That’s the whole ask. [Owner name] and team are in `#claude-code` for anything you hit along the way.<br>— [Exec Name]
[Title]<br> |
| --------------------------------------------------------------------------------------------------------------------------------------------------------------------------------------------------------------------------------------------------------------------------------------------------------------------------------------------------------------------------------------------------------------------------------------------------------------------------------------------------------------------------------------------------------------------------------------------------------------------------------------------------------------------------------------------------------------------------------------------------------------------------------------------------------- |

**Slack / Teams**

| 📣 **From [Exec Name]: one thing to try this week**<br>We’ve turned on **Claude Code** for all of engineering. Early results are strong enough that I’m asking everyone to give it ten minutes on real work this week.<br>I’m asking for ten minutes: download Claude Desktop, sign in with your [company] account, and open the Code tab. Or, if you prefer the terminal:

```
curl -fsSL https://claude.ai/install.sh | bash
cd <your-repo>
claude
```

<br>→ hand it one real task.<br>That’s it. Questions → `#claude-code`.<br> |
| --------------------------------------------------------------------------------------------------------------------------------------------------------------------------------------------------------------------------------------------------------------------------------------------------------------------------------------------------------------------------------------------------------------------------------------------------------------------------------------------------------------------------------------- |

### 1.4 Variant: Pilot / early-access group

Use for a phased rollout. Send to the pilot cohort only.

| **Subject:** You’re in the Claude Code pilot<br>[Name / team] —<br>You’re in the first wave of Claude Code at [company]. We picked this group because you’ll put it on real problems and tell us the truth about it.<br>**The ask:** use it on at least one real task this week, then drop a note in `#claude-code-pilot` — what worked, what was annoying, what surprised you. That feedback decides how we roll it out to everyone else.<br>*[Continue with “Get running in two minutes” from 1.2]*<br>**One extra thing for pilots:** on your first multi-file change, hit **Shift+Tab** until you see “plan.” Claude will lay out exactly what it intends to do before it touches a file — it’s the fastest way to calibrate how much to trust it.<br> |
| ---------------------------------------------------------------------------------------------------------------------------------------------------------------------------------------------------------------------------------------------------------------------------------------------------------------------------------------------------------------------------------------------------------------------------------------------------------------------------------------------------------------------------------------------------------------------------------------------------------------------------------------------------------------------------------------------------------------------------------------------------------- |

### 1.5 Champion recruitment DM

After launch, DM the two or three people who are most active in `#claude-code`.

| Hey [name] — your `#claude-code` posts are doing more for adoption than my announcement did. A couple of people told me your [thread / screenshot] was why they actually tried it.<br>Want to make that semi-official? Low lift — mostly keep posting what you’re posting, plus first crack at new features and a direct line to the Anthropic team. I can share a short playbook for that if you’re in. |
| -------------------------------------------------------------------------------------------------------------------------------------------------------------------------------------------------------------------------------------------------------------------------------------------------------------------------------------------------------------------------------------------------------- |

---

## Part 2: Tips and tricks campaign

Twenty ready-to-paste Slack/Teams messages designed to drive feature activation after launch. Each follows the same pattern: a hook, the payoff, a **“try it now”** prompt, and a docs link. Drip them one or two a week in `#claude-code`, or pick the five that match your team’s gaps. They stand alone—no required order.

Copy the message body from each table below directly into Slack or Teams. Replace [bracketed placeholders] before sending.

### 2.1 Getting started

**Message 1 — Choosing the right model**

| 🎯 **Tip: Match the model to the moment**<br>Using Opus to fix a typo? Burning compute. Using Haiku for a 12-file refactor? Asking for a re-do.<br>Claude Code runs on the same models as the Claude app—and you can switch mid-session. **Sonnet** is the workhorse default for everyday feature work, bugs, tests, and reviews. Reach for **Opus** on large refactors, gnarly debugging, or anything high-stakes. Drop to **Haiku** for quick questions, formatting, and mechanical edits where speed wins.<br>**Try it now:** type `/model` in your session and pick Sonnet if you haven’t already—it’s the right default for most tasks.<br>📖 **[Model configuration](https://code.claude.com/docs/en/model-config)**<br> |
| ---------------------------------------------------------------------------------------------------------------------------------------------------------------------------------------------------------------------------------------------------------------------------------------------------------------------------------------------------------------------------------------------------------------------------------------------------------------------------------------------------------------------------------------------------------------------------------------------------------------------------------------------------------------------------------------------------------------------------- |

*Quick reference:*

| **Model**                      | **Best for**                                                                          |
| ------------------------------ | ------------------------------------------------------------------------------------- |
| Opus                           | Large-scale refactors, complex debugging, architecture decisions, high-stakes changes |
| Sonnet *(recommended default)* | Everyday feature work, bug fixes, tests, documentation, code review                   |
| Haiku                          | Quick questions, formatting, mechanical edits, rapid iteration                        |

**Message 2 — Quick wins to try first**

| 🚀 **Tip: Three things to try in your first 10 minutes**<br>Installed Claude Code but not sure what to actually ask it? Start with the stuff that’s been bugging you all week.<br>     Fix something annoying — *“the test in [file] is flaky — figure out why”*<br>Get oriented in code you didn’t write — *“walk me through how [module] works”*<br>Sanity-check before you push — *“look at my working diff and tell me what looks risky”*<br>None of these need setup. Just open the Code tab in Claude Desktop and pick your repo, or `cd` into it and run `claude`.<br>**Try it now:** pick the bug you’ve been avoiding and paste the error message in. That’s it.<br>📖 **[Quickstart](https://code.claude.com/docs/en/quickstart)**<br> |
| ---------------------------------------------------------------------------------------------------------------------------------------------------------------------------------------------------------------------------------------------------------------------------------------------------------------------------------------------------------------------------------------------------------------------------------------------------------------------------------------------------------------------------------------------------------------------------------------------------------------------------------------------------------------------------------------------------------------------------------------------- |

### 2.2 Project memory

**Message 3 — /init and CLAUDE.md**

| 📁 **Tip: Stop re-explaining your repo every session**<br>Telling Claude “we use pnpm, not npm” for the fifth time? There’s a one-time fix for that.<br>Run `/init` once per repo. Claude reads your project structure and writes a `CLAUDE.md` file — your build commands, architecture, conventions. Every future session in that repo starts from this file automatically. Keep it under two screens. It’s a cheat sheet, not documentation.<br>**Try it now:** open your main repo, run `claude`, type `/init`. Thirty seconds, pays off every session after.<br>📖 **[CLAUDE.md and project memory](https://code.claude.com/docs/en/memory)**<br> |
| ---------------------------------------------------------------------------------------------------------------------------------------------------------------------------------------------------------------------------------------------------------------------------------------------------------------------------------------------------------------------------------------------------------------------------------------------------------------------------------------------------------------------------------------------------------------------------------------------------------------------------------------------------- |

**Message 4 — @-references**

| 📎 **Tip: Stop pasting file contents into the chat**<br>Copying 200 lines of a component into your prompt so Claude can “see” it? You don’t have to.<br>Type `@` then a file path — Claude pulls the file directly into context. Works for whole directories too.<br>*> the styles in @src/components/Button.tsx look off, check against @docs/design-system.md*<br>**Try it now:** type `@` then Tab — autocomplete shows you every file in reach.<br>📖 **[Referencing files](https://code.claude.com/docs/en/common-workflows#reference-files-and-directories)**<br> |
| --------------------------------------------------------------------------------------------------------------------------------------------------------------------------------------------------------------------------------------------------------------------------------------------------------------------------------------------------------------------------------------------------------------------------------------------------------------------------------------------------------------------------------------------------------------------- |

**Message 5 — Memory — “remember that…”**

| 🧠 **Tip: Teach Claude your team’s quirks once**<br>Claude just suggested deploying from `main` — but you deploy from `release`. Don’t correct it again next week.<br>When Claude misses something it should’ve known about your project, just say it out loud: *“remember that we deploy from the release branch, not main.”* Claude saves the fact to auto memory and starts every future session knowing it.<br>**Try it now:** next time you correct Claude on a project detail, prefix it with *“remember that…”* instead.<br>📖 **[Memory and CLAUDE.md](https://code.claude.com/docs/en/memory)**<br> |
| ---------------------------------------------------------------------------------------------------------------------------------------------------------------------------------------------------------------------------------------------------------------------------------------------------------------------------------------------------------------------------------------------------------------------------------------------------------------------------------------------------------------------------------------------------------------------------------------------------------- |

### 2.3 Control and safety

**Message 6 — Permission modes**

| 🛡️ **Tip: One keystroke between “look but don’t touch” and “just do it”**<br>Sometimes you want Claude to ask before every edit. Sometimes you just want it to ship. You shouldn’t have to pick one forever.<br>**Shift+Tab** cycles through how much leash Claude gets — **default** (asks before risky stuff), **acceptEdits** (file edits and common filesystem commands like mkdir/mv/cp flow through; still checks before other shell commands), **plan** (proposes, you approve before anything changes). Plan mode is the trust-builder—start there for anything touching multiple files.<br>**Try it now:** on your next refactor, hit Shift+Tab until you see “plan”, then describe the change. You’ll get a full proposal before a single file moves.<br>📖 **[Permission modes](https://code.claude.com/docs/en/permissions)**<br> |
| -------------------------------------------------------------------------------------------------------------------------------------------------------------------------------------------------------------------------------------------------------------------------------------------------------------------------------------------------------------------------------------------------------------------------------------------------------------------------------------------------------------------------------------------------------------------------------------------------------------------------------------------------------------------------------------------------------------------------------------------------------------------------------------------------------------------------------------------- |

*Quick reference (the three you’ll use most — see **[docs](https://code.claude.com/docs/en/permissions)** for the full list):*

| **plan**                                             | **default**                                | **acceptEdits**                                                                                                    |
| ---------------------------------------------------- | ------------------------------------------ | ------------------------------------------------------------------------------------------------------------------ |
| Claude proposes, you approve before anything changes | Claude asks before risky edits or commands | File edits and common filesystem Bash commands go through without asking; still checks before other shell commands |

**Message 7 — Checkpointing and /rewind**

| ⏪ **Tip: There’s an undo button for the whole conversation**<br>Claude went down the wrong path three turns ago and now you’re untangling spaghetti? You don’t have to fix forward.<br>`/rewind` rolls back to an earlier point in the conversation — including the file changes Claude made along the way. Checkpointing is automatic; you don’t set anything up.<br>**Try it now:** hit **Esc** twice to open the rewind menu, or type `/rewind`. Pick the point before things went sideways.<br>📖 **[Checkpointing](https://code.claude.com/docs/en/checkpointing)**<br> |
| --------------------------------------------------------------------------------------------------------------------------------------------------------------------------------------------------------------------------------------------------------------------------------------------------------------------------------------------------------------------------------------------------------------------------------------------------------------------------------------------------------------------------------------------------------------------------- |

### 2.4 Connect Your Tools

**Message 8 — MCP connectors**

| 🔌 **Tip: Let Claude read your issue tracker so you don’t have to paste tickets**<br>Copy-pasting Jira tickets into the terminal feels like a step backward. It is.<br>One config file (`.mcp.json` at your project root) wires Claude into GitHub, Jira, Linear, or whatever tracker you use. Then *“what’s the top-priority issue assigned to me?”* and *“go ahead and fix it”* happen in the same conversation. Wire up your issue tracker first — it’s the highest-leverage connector.<br>**Try it now:** ask Claude *“set up an MCP connector for [GitHub/Jira/Linear] in this repo”* — it’ll write the config for you.<br>📖 **[MCP connectors](https://code.claude.com/docs/en/mcp)**<br> |
| ---------------------------------------------------------------------------------------------------------------------------------------------------------------------------------------------------------------------------------------------------------------------------------------------------------------------------------------------------------------------------------------------------------------------------------------------------------------------------------------------------------------------------------------------------------------------------------------------------------------------------------------------------------------------------------------------- |

**Message 9 — IDE integrations**

| 💻 **Tip: You don’t have to leave your editor**<br>Prefer your editor? The same agent runs inside VS Code and JetBrains.<br>VS Code extension and JetBrains plugin available now — same model, same features, embedded in your editor. No alt-tabbing to the terminal.<br>**Try it now:** search “Claude Code” in your editor’s extension marketplace and hit install. You’ll be running in under a minute.<br>📖 **[VS Code extension](https://code.claude.com/docs/en/vs-code)**<br> |
| ------------------------------------------------------------------------------------------------------------------------------------------------------------------------------------------------------------------------------------------------------------------------------------------------------------------------------------------------------------------------------------------------------------------------------------------------------------------------------------ |

### 2.5 Automate Your Workflows

**Message 10 — Slash commands and skills**

| ⚡ **Tip: Turn that prompt you keep retyping into a command**<br>Typed “summarize what I worked on today from git log, format it for standup” three times this week? That’s a slash command waiting to happen.<br>A `SKILL.md` file in `.claude/skills/<name>/` becomes a reusable prompt—type /name to run it. The rule of thumb: make one the second time you type a multi-step prompt you’ve typed before. Easiest path? Ask Claude to make it for you.<br>**Try it now:** type *“make me a /standup skill that summarizes what I worked on today from git log”* — then run `/standup` tomorrow morning.<br>📖 **[Skills](https://code.claude.com/docs/en/skills)**<br> |
| ------------------------------------------------------------------------------------------------------------------------------------------------------------------------------------------------------------------------------------------------------------------------------------------------------------------------------------------------------------------------------------------------------------------------------------------------------------------------------------------------------------------------------------------------------------------------------------------------------------------------------------------------------------------------ |

**Message 11 — Hooks**

| 🔔 **Tip: Get pinged when your refactor finishes — go get coffee**<br>Sitting at your desk watching Claude work through a long task? You’ve got better things to do for those eight minutes.<br>Hooks are shell commands that fire on Claude Code events. A `Stop` hook that sends a desktop notification means you can kick off a long refactor, walk away, and get pinged the moment it’s done.<br>**Try it now:** ask Claude *“add a Stop hook that sends a desktop notification when you finish”* — it’ll write the script and wire it up.<br>📖 **[Hooks guide](https://code.claude.com/docs/en/hooks-guide)**<br> |
| --------------------------------------------------------------------------------------------------------------------------------------------------------------------------------------------------------------------------------------------------------------------------------------------------------------------------------------------------------------------------------------------------------------------------------------------------------------------------------------------------------------------------------------------------------------------------------------------------------------------- |

**Message 12 — Subagents**

| 🤖 **Tip: Big tasks get parallelized**<br>Ever notice some tasks finish faster than the math says they should? That’s subagents.<br>For large jobs — multi-file refactors, broad codebase searches — Claude can spin up specialized subagents that work in parallel without cluttering your main conversation. It’ll often do this on its own, and you can also define your own custom subagents for repeat workflows.<br>**Try it now:** on your next big refactor, just describe the whole job at once instead of file-by-file: *“update every API call in src/ to use the new client”*. Watch it parallelize.<br>📖 **[Subagents](https://code.claude.com/docs/en/sub-agents)**<br> |
| ------------------------------------------------------------------------------------------------------------------------------------------------------------------------------------------------------------------------------------------------------------------------------------------------------------------------------------------------------------------------------------------------------------------------------------------------------------------------------------------------------------------------------------------------------------------------------------------------------------------------------------------------------------------------------------ |

### 2.6 Day-to-day dev

**Message 13 — Effort levels**

| 🧩 **Tip: Give Claude permission to actually think about the hard ones**<br>Got a bug that’s defeated you twice? Don’t ask for a fast answer — ask for a careful one.<br>`/effort max` pushes reasoning depth to the top of the scale. Claude takes longer, explores more branches, and the answer is more likely to hold up under scrutiny. Save it for the problems where being wrong costs you an afternoon.<br>**Try it now:** type `/effort max ` before describing your hardest open bug. Then go refill your water while it works.<br>📖 **[Effort levels](https://code.claude.com/docs/en/model-config#adjust-effort-level)**<br> |
| --------------------------------------------------------------------------------------------------------------------------------------------------------------------------------------------------------------------------------------------------------------------------------------------------------------------------------------------------------------------------------------------------------------------------------------------------------------------------------------------------------------------------------------------------------------------------------------------------------------------------------------- |

**Message 14 — Screenshots and images**

| 📸 **Tip: Stop describing the error dialog — just show it**<br>Typing out “there’s a red box that says something about a null reference and it’s pointing at line 47-ish”? Screenshot it.<br>Drag a screenshot straight into the terminal and Claude sees it — error dialogs, UI mockups, whiteboard photos, Figma exports. **Ctrl+V** pastes from clipboard (use Ctrl+V on macOS too — not Cmd+V).<br>**Try it now:** next time something visual breaks, screenshot it and paste it right into the prompt. Then just type *“what’s wrong here?”*<br>📖 **[Working with images](https://code.claude.com/docs/en/common-workflows#work-with-images)**<br> |
| ------------------------------------------------------------------------------------------------------------------------------------------------------------------------------------------------------------------------------------------------------------------------------------------------------------------------------------------------------------------------------------------------------------------------------------------------------------------------------------------------------------------------------------------------------------------------------------------------------------------------------------------------------ |

**Message 15 — Git workflows**

| 🌿 **Tip: Hand off the whole git ceremony**<br>The fix took 5 minutes. The commit message, branch, and PR description took 15. That ratio is wrong.<br>Claude handles the full git flow — commits with conventional messages, branches, PRs with proper summaries. One ask: *“fix the off-by-one, commit with a conventional commit message, and open a PR.”* Reviewing someone else’s work? Paste the PR URL and ask Claude to walk you through the diff.<br>**Try it now:** after your next fix, instead of switching to your git client, just type *“commit this with a good message and open a PR”*.<br>📖 **[Creating pull requests](https://code.claude.com/docs/en/common-workflows#create-pull-requests)**<br> |
| -------------------------------------------------------------------------------------------------------------------------------------------------------------------------------------------------------------------------------------------------------------------------------------------------------------------------------------------------------------------------------------------------------------------------------------------------------------------------------------------------------------------------------------------------------------------------------------------------------------------------------------------------------------------------------------------------------------------- |

**Message 16 — Background tasks**

| ⏱️ **Tip: Don’t block on the test suite — keep talking**<br>Full test suite takes 4 minutes? That’s 4 minutes you could spend planning the next change.<br>Long-running commands — builds, test suites, dev servers — can run in the background while you keep working with Claude. You just have to ask for it explicitly.<br>**Try it now:** instead of *“run the tests”*, say *“run the tests in the background”*. Then keep going: *“while that runs, walk me through the auth module.”*<br>📖 **[Background commands](https://code.claude.com/docs/en/interactive-mode#background-bash-commands)**<br> |
| ---------------------------------------------------------------------------------------------------------------------------------------------------------------------------------------------------------------------------------------------------------------------------------------------------------------------------------------------------------------------------------------------------------------------------------------------------------------------------------------------------------------------------------------------------------------------------------------------------------- |

### 2.7 Share and scale

**Message 17 — Plugins**

| 📦 **Tip: Someone probably already built that skill**<br>About to spend an hour building a `/deploy` command? Check if it already exists.<br>Skills get bundled and shared as plugins. `/plugin` browses what’s available and installs in one step. Five minutes of browsing can save an hour of building.<br>**Try it now:** type `/plugin` right now and scroll through. You’ll find at least one thing you didn’t know you wanted.<br>📖 **[Plugins](https://code.claude.com/docs/en/plugins)**<br> |
| ---------------------------------------------------------------------------------------------------------------------------------------------------------------------------------------------------------------------------------------------------------------------------------------------------------------------------------------------------------------------------------------------------------------------------------------------------------------------------------------------------- |

**Message 18 — Keyboard shortcuts**

| ⌨️ **Tip: Five shortcuts that pay rent every day**<br>If you only learn five things, make it these — they each save a click dozens of times a day.<br>**Shift+Tab** → cycle permission modes · **@** then Tab → autocomplete file paths · **/** then pause → see every command · **Ctrl+C** → stop mid-task · **Esc** twice → open rewind menu<br>**Try it now:** right now, hit `/` and pause. That’s your full command list. Anything you didn’t know about?<br>📖 **[Interactive mode and shortcuts](https://code.claude.com/docs/en/interactive-mode)**<br> |
| -------------------------------------------------------------------------------------------------------------------------------------------------------------------------------------------------------------------------------------------------------------------------------------------------------------------------------------------------------------------------------------------------------------------------------------------------------------------------------------------------------------------------------------------------------------- |

### 2.8 Security and admin

**Message 19 — Security architecture**

| 🔐 **Tip: The answer to “is this safe?” — for the next time you’re asked**<br>Someone on your team is going to ask “wait, where does my code go?” Here’s the short version you can paste.<br>Permission-first by design. Every file edit, shell command, and external call is gated by your approval. Claude Code runs on your machine and talks directly to Anthropic’s API — no third-party servers — with optional OS-level sandboxing for shell commands. Under our Enterprise plan, Anthropic does not use your code or prompts to train its models.<br>**Try it now:** save these two links for the next time the question comes up — they answer most security-review questions.<br>📖 **[Security and permissions](https://code.claude.com/docs/en/security)** · **[Data usage](https://code.claude.com/docs/en/data-usage)**<br> |
| --------------------------------------------------------------------------------------------------------------------------------------------------------------------------------------------------------------------------------------------------------------------------------------------------------------------------------------------------------------------------------------------------------------------------------------------------------------------------------------------------------------------------------------------------------------------------------------------------------------------------------------------------------------------------------------------------------------------------------------------------------------------------------------------------------------------------------------- |

**Message 20 — Best practices**

| ✅ **Tip: The 4 habits that separate “tried it once” from “use it daily”**<br>Most people who bounce off Claude Code skipped one of these. Most people who stick did all four in week one.<br>     Start in plan mode for anything touching multiple files.<br>Run `/init` early — context compounds.<br>Review diffs before committing — Claude can be confidently wrong.<br>Verify changes that touch critical paths; treat it like a sharp junior, not an oracle.<br>**Try it now:** if you’ve only done one or two of these, pick the one you’re missing and do it on your next task. Post what changed in `#claude-code`.<br>📖 **[Best practices](https://code.claude.com/docs/en/best-practices)**<br> |
| ----------------------------------------------------------------------------------------------------------------------------------------------------------------------------------------------------------------------------------------------------------------------------------------------------------------------------------------------------------------------------------------------------------------------------------------------------------------------------------------------------------------------------------------------------------------------------------------------------------------------------------------------------------------------------------------------------------- |

---

## Part 3: Quick reference

### 3.1 FAQ responses

One-line Slack replies for the questions you’ll get asked most.

| **Question**                             | **Response**                                                                                                                                                                                                                                               |
| ---------------------------------------- | ---------------------------------------------------------------------------------------------------------------------------------------------------------------------------------------------------------------------------------------------------------- |
| “Does it work in VS Code?”               | Yes — VS Code extension and JetBrains plugin. Same features, embedded in your editor. **[Docs →](https://code.claude.com/docs/en/vs-code)**                                                                                                                |
| “Do I have to configure anything first?” | No — sign in to Claude Desktop and open the Code tab, or install the CLI and run `claude` in any repo. Run `/init` once and you’re set. **[Quickstart →](https://code.claude.com/docs/en/quickstart)**                                                     |
| “Where does my code go?”                 | Claude Code runs on your machine and sends context to Anthropic’s API for inference — no third-party servers. Under our Enterprise plan, your code and prompts aren’t used to train models. **[Data Usage →](https://code.claude.com/docs/en/data-usage)** |
| “Can it see my whole repo?”              | It reads what you give it access to. File reads inside your working directory don’t prompt; permission prompts gate edits, shell commands, and anything outside that directory. **[Permissions →](https://code.claude.com/docs/en/permissions)**           |
| “How is this different from Copilot?”    | Copilot autocompletes lines. Claude Code is an agent — reads files, runs commands, makes multi-file edits. **[Overview →](https://code.claude.com/docs/en/overview)**                                                                                      |
| “What should I try first?”               | A bug you’ve been putting off because it’s tedious. *“the test in [file] is flaky — figure out why.”* **[Quickstart →](https://code.claude.com/docs/en/quickstart)**                                                                                       |

### 3.2 Prompt templates

| **Task**             | **Prompt**                                                                    |
| -------------------- | ----------------------------------------------------------------------------- |
| Fix a bug            | *“the tests in [file] are failing — figure out why and fix it”*               |
| Understand code      | *“walk me through how [module] works, then tell me where the entry point is”* |
| Safe refactor        | *“refactor [module] to [goal] — use plan mode so I can review first”*         |
| Write tests          | *“write tests for [file] that cover the edge cases around [scenario]”*        |
| Review before commit | *“look at my working diff and tell me what looks risky”*                      |
| Open a PR            | *“fix [issue], write a conventional commit, and open a PR with a summary”*    |
| Make a skill         | *“make me a /ship skill that runs tests and lint before commit”*              |
| Debug a stack trace  | *“here’s the stack trace — find the root cause, don’t just paper over it”*    |

---

## Appendix: Verified links reference

| **Resource**                        | **URL**                                                                                                  |
| ----------------------------------- | -------------------------------------------------------------------------------------------------------- |
| Claude Code docs (home)             | **[code.claude.com/docs](https://code.claude.com/docs)**                                                 |
| Quickstart & install                | **[code.claude.com/docs/en/quickstart](https://code.claude.com/docs/en/quickstart)**                     |
| Claude Code in Action (free course) | **[anthropic.skilljar.com/claude-code-in-action](https://anthropic.skilljar.com/claude-code-in-action)** |
| VS Code extension                   | **[code.claude.com/docs/en/vs-code](https://code.claude.com/docs/en/vs-code)**                           |
| JetBrains plugin                    | **[code.claude.com/docs/en/jetbrains](https://code.claude.com/docs/en/jetbrains)**                       |
| CLAUDE.md & memory                  | **[code.claude.com/docs/en/memory](https://code.claude.com/docs/en/memory)**                             |
| Permission modes                    | **[code.claude.com/docs/en/permission-modes](https://code.claude.com/docs/en/permission-modes)**         |
| MCP connectors                      | **[code.claude.com/docs/en/mcp](https://code.claude.com/docs/en/mcp)**                                   |
| Skills                              | **[code.claude.com/docs/en/skills](https://code.claude.com/docs/en/skills)**                             |
| Hooks                               | **[code.claude.com/docs/en/hooks-guide](https://code.claude.com/docs/en/hooks-guide)**                   |
| Subagents                           | **[code.claude.com/docs/en/sub-agents](https://code.claude.com/docs/en/sub-agents)**                     |
| Plugins                             | **[code.claude.com/docs/en/plugins](https://code.claude.com/docs/en/plugins)**                           |
| Checkpointing                       | **[code.claude.com/docs/en/checkpointing](https://code.claude.com/docs/en/checkpointing)**               |
| Model configuration                 | **[code.claude.com/docs/en/model-config](https://code.claude.com/docs/en/model-config)**                 |
| Common workflows                    | **[code.claude.com/docs/en/common-workflows](https://code.claude.com/docs/en/common-workflows)**         |
| Interactive mode & shortcuts        | **[code.claude.com/docs/en/interactive-mode](https://code.claude.com/docs/en/interactive-mode)**         |
| Security                            | **[code.claude.com/docs/en/security](https://code.claude.com/docs/en/security)**                         |
| Data usage                          | **[code.claude.com/docs/en/data-usage](https://code.claude.com/docs/en/data-usage)**                     |
| Best practices                      | **[code.claude.com/docs/en/best-practices](https://code.claude.com/docs/en/best-practices)**             |

Claude Code ships frequently—verify version-specific details against **[code.claude.com/docs](https://code.claude.com/docs)** before distributing internally.