Skip to main content

Set up your design system in Claude Design

A design system captures your colors, typography, components, and layout patterns, so Claude applies them to every new design and deck. Claude extracts them from the assets you provide, like codebases, slide decks, or other design references.

Design systems are available in beta on Pro, Max, Team, and Enterprise plans. They're on by default on Pro, Max, and Team plans. On Enterprise plans, they're off until an owner turns on Design systems in Organization settings > Artifacts. Standalone Claude Design at claude.ai/design has its own separate setting.

This guide is for the designer or brand owner who will set up the design system. On Team and Enterprise plans, you only need to do this once, and everyone's work picks it up after that.

Before you start

  • On Team and Enterprise plans, Design systems needs to be on for your organization, and an owner may limit who can publish or set the default.

  • You’ll need at least one of the following as source material:

    • A codebase with your design system or component library

    • A slide deck or document that reflects your visual identity

    • Brand guideline assets (logos, color palettes, typography specs)


Create a design system

From a chat

Ask Claude to build a design system from your connected apps, uploaded files, Figma files, decks, logos, and fonts. This works best for brand design systems with fonts, colors, and guidelines.

From Claude Code

If your design system already exists as React components, run /design-sync in Claude Code. It reads your tokens and components directly, and works best for product design systems in code.

Bring over a design system from claude.ai/design

  1. Open the "Design" tab at the bottom of the sidebar.

  2. Click "Migrate team design systems" in the banner.

Each design system becomes an artifact Claude can use in any chat, including in Claude Code. Migrated design systems may need some cleanup, so each one shows a banner where you can click "Let Claude clean it up," and Claude tidies its guide, tokens, and components.

Manage your design systems

Manage your design systems in Settings > Design systems. On Enterprise plans, admins can reserve publishing, setting the organization default, and deleting design systems for specific users. Learn more in the Artifacts admin guide for Team and Enterprise plans.


Use a design system with a keyboard

To get into and out of the artifact panel, see Use artifacts with a keyboard or screen reader. That article also explains what focus means, what to do on a Mac laptop or in Safari, and how shortcuts are written.

A design system opens as a list of sections beside the section you're reading. Return on a section in the list moves into it, Cmd+F6 (Ctrl+F6 on Windows) moves between the list and the section, and Cmd+Z (Ctrl+Z on Windows) undoes a change when you're not in a text box.

Note: Live component previews in a design system can't be reached with Tab, so they can't be operated from the keyboard. Each component's name and notes can be read.


Set up a design system at claude.ai/design

These steps use standalone Claude Design.

Create or switch to your organization

  1. In the lower left corner of the project picker, click the current organization name.

  2. Select your organization, or create a new one.

  3. Complete the onboarding flow you're redirected to.

Upload your brand and product assets

During onboarding, or afterward from your organization settings, upload the assets that define your brand and product. Claude analyzes them and extracts a reusable design system.

  • Codebases: If your design system lives in code, like a React component library, link or upload the repository. Claude reads the components and styles.

  • Prototypes: Screenshots, web flows, and existing design files.

  • Slide decks or documents: Even a well-designed PowerPoint or PDF that reflects your brand can work. Claude extracts colors, layout patterns, and typographic choices.

  • Individual assets: Logos, color palette files, typography specimens.

You only need one source to get started, but more sources give Claude more to work with.

Review the generated design system

After uploading, Claude generates a design system for your organization. This typically includes:

  • Color palette: Primary, secondary, and accent colors extracted from your assets.

  • Typography: Font families, sizes, and weights.

  • Components: Buttons, cards, navigation elements, and other reusable UI patterns.

  • Layout patterns: Spacing, grid systems, and page structures.

To validate it, create a test project and check whether the output matches your brand. Try prompts like:

  • "Create a landing page for [your product]."

  • "Design a dashboard showing [relevant metrics]."

  • "Make a one-pager about [a topic your team commonly presents on]."

Make it available to your team

When you're happy with the design system, turn on the "Published" toggle. After publishing, projects created from the Claude Design home screen in your organization use your design system instead of the default.

Update your design system

When your design system changes, you can update it within Claude Design. From your Claude Design organization settings, click the “Open” button next to the design system you want to edit. Click the “Remix” button in the upper right corner to open the chat interface on the left side of the window. From here, you can work with Claude to change your design system.


Tips for best results

  • Include real examples, not just specs. A finished landing page or marketing site tells Claude more about your brand’s feel than a color palette alone.

  • Iterate. If the first extraction doesn’t capture your brand well, try uploading additional or different assets.

Did this answer your question?