Skip to main content

Claude Design admin guide for Team and Enterprise plans

Claude Design lets your team create on-brand designs, prototypes, and interactive microsites through conversation with Claude. Presentations now have their own tool, Claude Slides.

Claude Design is available on Free, Pro, Max, Ultra, Team, and Enterprise plans. It's on by default on Team and Enterprise plans.

Note: Settings for artifacts, templates (including Design), design systems, and sharing live in one place now. Learn more in the Artifacts admin guide for Team and Enterprise plans. This guide covers how to roll out Claude Design with a design system in place.

Claude Design works best when a design system is set up for your organization first. This ensures every project your team creates stays true to your brand, typography, color palette, and component patterns. This guide walks you through enabling Claude Design, setting up the right foundation, and rolling it out to your team.


Turn on Claude Design for your organization

Claude Design in conversations and the Artifacts tab

To turn on the Design template, see the instructions in Artifacts admin guide for Team and Enterprise plans.

Projects from the standalone version

The standalone version of Claude Design closed on December 14, 2026. People use the Artifacts page in Claude to move or download projects that haven't moved. For that to work, keep these settings on:

On Enterprise plans with custom roles, each user's role needs these capabilities too.

With the HIPAA-ready configuration, moved projects and design systems aren't covered under your BAA, so keep protected health information (PHI) out of them.

Important: If your organization has a retention period that covers artifacts, a project or design system that moves, or has already moved, to Claude can be permanently deleted if nobody opens it for that period. Learn more in Move from standalone Claude Design to Claude and Configure custom data retention controls for Enterprise plans.

Before you turn on broad access, read through the rollout approach below. Turning on Claude Design without a design system in place means your team gets functional but generic output.


The design system: why it comes first

The single most important thing you can do before rolling out Claude Design is have an experienced designer set up your organization’s design system. Once in place, every project your team creates automatically reflects your brand.

This means your rollout has a natural sequence: design system setup first, then broader access.

Who should set up the design system

For best results, we recommend pulling in designers across both brand and product design. Together they can ensure the design system covers both brand identity and product UI patterns.

What they’ll do

  1. Ask an Owner to turn on Design systems in Organization settings > Artifacts, if it's off.

  2. Gather brand assets, such as codebases, slide decks, or other design references.

  3. Create the design system from a chat or from Claude Code. See Set up your design system in Claude Design.

  4. Validate that Claude generates designs consistent with your brand.

Anyone with access to design systems can create one. Only an Owner or Primary Owner can share a design system with everyone in your organization or set the default.


Recommended rollout phases

On Enterprise plans, you can phase access to Claude Design using custom roles, with the Design capability (under Artifacts).

Phase 1: Design system setup

  • Who: 2–4 trusted designers and design leads across brand and product design.

  • Goal: Create and validate your organization’s design system, including product templates everyone can use as a starting point.

  • Checkpoint: Review generated output for brand consistency before proceeding.

Phase 2: Design team onboarding

  • Who: Full design team.

  • Goal: Build familiarity with Claude Design; stress-test the design system across real projects.

  • Checkpoint: Gather feedback on design quality and refine the design system if needed.

Phase 3: Product and UX onboarding

  • Who: Product managers, UX researchers, and adjacent functions.

  • Goal: Enable faster prototyping and design collaboration beyond the design team.

  • Checkpoint: Observe usage throughout the organization and gather feedback on usability.

Phase 4: Broader organization

  • Who: Entire organization or specific departments.

  • Goal: Make design creation available widely while maintaining brand consistency.

  • Checkpoint: Observe usage throughout the organization and gather feedback on usability.

Rollout tips

  • Announce each phase clearly so people know when their turn is coming.

  • Consider running a short training session or office hours during early phases.

  • Establish a feedback channel for design system improvements.

  • Share examples of creative uses of Claude Design internally to help foster creativity.


What your team can do with Claude Design

Once set up, your team can use Claude Design to:

  • Create prototypes and mockups: Describe a UI and get a working interactive prototype.

  • Build presentations with Claude Slides: Make on-brand decks from notes, reports, or an existing conversation, and export them to PowerPoint or PDF. Claude Slides has its own setting in Organization settings > Artifacts.

  • Design microsites and landing pages: Create polished single-page sites.

  • Iterate with inline comments: Annotate designs directly on the canvas and ask Claude to implement changes.

  • Hand off to engineering: Export design intent for use with Claude Code or your existing development workflow.


Frequently asked questions

Do all team members need to upload brand assets?

No. Once an Owner or Primary Owner sets your design system as the default, it's preselected when people start a new design. Team members just start creating.

Can we have multiple design systems for different brands or sub-teams?

Yes. Organizations can have multiple design systems.

What happens if someone starts using Claude Design before the design system is set up?

They’ll get functional designs, but the designs won’t reflect your brand. We strongly recommend completing design system setup first for the best team experience.

How many users can we onboard at once?

There are no strict limits, but we recommend the phased approach outlined above to ensure quality and successful adoption across your organization.

Can we export or archive generated designs?

Claude Design supports export to HTML, PDF, PNG, and ZIP, hand-off to Claude Code, and sending designs to the partner tools listed in Get started with Claude Design.

Did this answer your question?