Skip to main content

Claude Design admin guide for Team and Enterprise plans

Claude Design lets your team create on-brand designs, prototypes, and interactive microsites through conversation with Claude. Presentations now have their own tool, Claude Slides.

Claude Design is available on Free, Pro, Max, Team, and Enterprise plans. It's on by default on Team plans. On Enterprise plans, it turns on by default on October 15, 2026, and owners can turn it on before then.

Note: Settings for artifacts, templates (including Design), design systems, and sharing live in one place now. Learn more in the Artifacts admin guide for Team and Enterprise plans. This guide covers how to roll out Claude Design with a design system in place, and what to do before standalone Claude Design at claude.ai/design closes.

Claude Design works best when a design system is set up for your organization first. This ensures every project your team creates stays true to your brand, typography, color palette, and component patterns. This guide walks you through enabling Claude Design, setting up the right foundation, and rolling it out to your team.


Turn on Claude Design for your organization

Your team can use Claude Design in two places, and each has its own setting. Turning one on doesn't turn on the other.

Claude Design in conversations and the Artifacts tab

To turn on the Design template, see the instructions in Artifacts admin guide for Team and Enterprise plans.

Standalone Claude Design at claude.ai/design

  1. Find the Enable for your organization toggle under Claude Design [standalone] and switch it on.

On Enterprise plans, you can control access to standalone Claude Design with custom roles.

Important: Standalone Claude Design closes on [placeholder: close date for Team and Enterprise plans]. Before then, check that Artifacts and Design systems are on in Organization settings > Artifacts, so users can migrate their design systems. On Enterprise plans, Design systems is off by default. Learn more in Migrate from standalone Claude Design to Claude.

Before you turn on broad access, read through the rollout approach below. Turning on Claude Design without a design system in place means your team gets functional but generic output.


The design system: why it comes first

The single most important thing you can do before rolling out Claude Design is have an experienced designer set up your organization’s design system. Once in place, every project your team creates automatically reflects your brand.

This means your rollout has a natural sequence: design system setup first, then broader access.

Who should set up the design system

For best results, we recommend pulling in designers across both brand and product design. Together they can ensure the design system covers both brand identity and product UI patterns.

What they’ll do

  1. Create your organization in Claude Design (see Set up your design system in Claude Design).

  2. Complete the onboarding flow.

  3. Upload brand assets (codebases, slide decks, or other design references).

  4. Validate that Claude generates designs consistent with your brand.

Any member with Claude Design access can create and edit design systems. On the Enterprise plan, you can restrict who can publish design systems, set the organization default, and delete design systems.


Recommended rollout phases

On Enterprise plans, you can phase access to standalone Claude Design using custom roles, with the Design capability (under Artifacts).

Phase 1: Design system setup

  • Who: 2–4 trusted designers and design leads across brand and product design.

  • Goal: Create and validate your organization’s design system, including product templates everyone can use as a starting point.

  • Checkpoint: Review generated output for brand consistency before proceeding.

Phase 2: Design team onboarding

  • Who: Full design team.

  • Goal: Build familiarity with Claude Design; stress-test the design system across real projects.

  • Checkpoint: Gather feedback on design quality and refine the design system if needed.

Phase 3: Product and UX onboarding

  • Who: Product managers, UX researchers, and adjacent functions.

  • Goal: Enable faster prototyping and design collaboration beyond the design team.

  • Checkpoint: Observe usage throughout the organization and gather feedback on usability.

Phase 4: Broader organization

  • Who: Entire organization or specific departments.

  • Goal: Make design creation available widely while maintaining brand consistency.

  • Checkpoint: Observe usage throughout the organization and gather feedback on usability.

Rollout tips

  • Announce each phase clearly so people know when their turn is coming.

  • Consider running a short training session or office hours during early phases.

  • Establish a feedback channel for design system improvements.

  • Share examples of creative uses of Claude Design internally to help foster creativity.


What your team can do with Claude Design

Once set up, your team can use Claude Design to:

  • Create prototypes and mockups: Describe a UI and get a working interactive prototype.

  • Build presentations with Claude Slides: Make on-brand decks from notes, reports, or an existing conversation, and export them to PowerPoint or PDF. Claude Slides has its own setting in Organization settings > Artifacts.

  • Design microsites and landing pages: Create polished single-page sites.

  • Iterate with inline comments: Annotate designs directly on the canvas and ask Claude to implement changes.

  • Hand off to engineering: Export design intent for use with Claude Code or your existing development workflow.


Preview sandbox isolation

Claude Design project previews run inside a sandboxed iframe on a separate content domain that Anthropic operates. These sandboxed iframes help each project preview stay in its own space, separate from others. The code in a preview can't reach your Claude account, your login, or the editor.
​
Access to a preview is controlled by signed tokens—short-lived passes that prove someone's allowed in. Claude re-checks these tokens against your sharing permissions every time someone opens the preview, so when you remove someone's access, they're locked out right away.


Frequently asked questions

Do all team members need to upload brand assets?

No. Once a designer sets up your organization’s design system, all projects created within that organization automatically use it. Team members just start creating.

Can we have multiple design systems for different brands or sub-teams?

Yes. Organizations can have multiple design systems.

What happens if someone starts using Claude Design before the design system is set up?

They’ll get functional designs, but the designs won’t reflect your brand. We strongly recommend completing design system setup first for the best team experience.

How many users can we onboard at once?

There are no strict limits, but we recommend the phased approach outlined above to ensure quality and successful adoption across your organization.

Can we export or archive generated designs?

Claude Design supports export to HTML bundles, PPTX, PDF, and Google Slides, hand-off to Claude Code, and sending designs to the partner tools listed in Get started with Claude Design.

Did this answer your question?