Skip to main content

Get started with Claude Design

Claude Design lets you create designs, interactive prototypes, one-pagers, and other visual work by chatting with Claude. It's one of the templates you can start an artifact from, so you can use it in any chat, in Claude Code, and from the Artifacts tab, with on-canvas editing and your design system included. This guide walks you through creating your first design, iterating on it, and getting the most out of it. Learn more about what artifacts are and how to use them.

Claude Design is available on Free, Pro, Max, Ultra, Team, and Enterprise plans, and it's on by default. The standalone version of Claude Design closed on December 14, 2026. Learn more in Move from standalone Claude Design to Claude.

This guide assumes your organization’s design system has already been set up, so everything you create will automatically use your brand’s colors, typography, and component patterns. If you’re a design lead who needs to set up or modify the design system itself, see Set up your design system in Claude Design.

Where you can use Claude Design

  • In a conversation: Ask Claude for a design, like "Make a one-pager from this proposal" or "Mock up the onboarding flow we just discussed." Claude builds it beside your conversation, and you refine it there. You can also select Output > Design in the message box.

  • In the Artifacts tab: Go to the Artifacts tab and pick a Design template. If you see your library instead, open it and select "Artifacts" if you see tabs. If there are no templates on the page, click "New" in the top right.

  • In Claude Code: Ask Claude to turn your idea into a design, or use /design to create a design, on desktop or in the terminal.

  • In the Claude app for iOS and Android: Ask for a design in any conversation and check back later for the result, then view it full screen in the Artifacts tab. You can also edit a design. To change sharing settings, use Claude on web or desktop.


How Claude Design works

Claude Design pairs a conversation with a canvas. You describe what you want, and Claude generates a working design on the canvas beside the conversation. From there, you iterate—refining through conversation, inline comments, and directly on the canvas until it’s right.

The typical flow is:

  1. Start a design from a conversation or the "Artifacts" tab.

  2. Attach or import the design system you want Claude to build with.

  3. Add any relevant context (screenshots, a codebase).

  4. Describe what you want to build.

  5. Review what Claude generates on the canvas.

  6. Refine through chat, edit directly on the canvas, or leave inline comments.

  7. Export or share when you’re happy with the result.

Move between Claude Design and Claude Code

You can move between working in Claude Design and Claude Code while keeping your work synced. Use /design-sync to pull in your design system, so everything you build in Claude Design starts from your existing components. When a design is ready to become software, you can hand it off to Claude Code, which continues from your existing work instead of starting over from a screenshot.

From Claude Code, use /design to create a new design. To build a design in your codebase, open the menu under the design's name and choose "Hand off to Claude Code."


Create a new project

When you create a project, it automatically inherits your organization’s design system. You don’t need to upload brand assets or configure anything—your brand colors, fonts, and components are already in place.

Attach or import your design system

Bring in one or several design systems from a GitHub repo, design files, raw uploads, or your local codebase using the /design-sync command in Claude Code. Claude builds with your real design system components, checks its own output against your design system, and makes corrections before you see them.

On Team and Enterprise plans, only an Owner or Primary Owner can share a design system with everyone in your organization or set the default. Learn more in the Artifacts admin guide for Team and Enterprise plans.

Move a design system from the standalone version

On paid plans, you can move design systems you made in the standalone version from the Artifacts page in Claude. Claude can then use them in any chat, including in Claude Code. With the HIPAA-ready configuration, design systems move only when an Owner or Primary Owner uses "Move everything." The Free plan doesn't include design systems in Claude, but you can download ones you own. Learn more in Move from standalone Claude Design to Claude.

Add context to your project

The more context you give Claude, the better your output will be. You can attach reference material at any point during a project.

  • Screenshots, images, or existing assets: Upload screenshots of existing designs, competitor products, wireframes, or visual inspiration. You can also attach an existing slide deck or document with a design style you want to replicate. Useful for “make it look like this” requests.

  • Codebases and existing design files: Link a code repository so Claude understands your existing components, architecture, and styling patterns. This makes prototypes more production-ready from the start. Import also supports multiple ways to upload existing product design work.

Write effective prompts

You don’t need to be a designer to get great results. Be specific about what you’re building, who it’s for, and what matters most.

A good prompt includes the goal (what you’re building), the layout (how things should be arranged), the content (what information to display), and the audience (who will use it). Claude will also ask clarifying questions if it needs more information.

Here are some examples of prompts that work well:

  • “Create a dashboard showing monthly revenue with filters for region and product line.”

  • “Design a mobile app onboarding flow with 4 screens that walks users through our core features.”

  • “Build a landing page for our new API product with a hero section, code examples, and pricing.”

  • “Create a form for collecting customer feedback with conditional questions based on category.”

  • “Design an internal tool for our ops team to review and approve content submissions.”


Refine your design

The first generation is a starting point. The real value comes from iterating.

Using chat

Chat is best for broad changes that affect the overall design:

  • “Make the color scheme darker and more minimal.”

  • “Rearrange the dashboard so metrics are in the top row and the chart is below.”

  • “Add a settings panel on the right side.”

  • “Show me 2–3 alternative layouts for this page.”

You can also ask Claude to explain its design decisions, suggest improvements, or review the design for accessibility.

Using inline comments

Inline comments let you click directly on a specific part of the canvas and request a targeted change. This is faster than describing the location in chat.

Examples of good inline comments:

  • “Make this button padding larger.”

  • “Change this to a dropdown instead of radio buttons.”

  • “Use the primary brand color here.”

  • “Make this section collapsible.”

Note: If your comments aren’t being picked up, paste the feedback directly into the chat instead. This is a known workaround for an intermittent issue where comments can disappear before Claude reads them.

Edit directly on the canvas

Use rich layout controls for quick visual and aesthetic shifts, specifically to drag, resize, and align elements directly.

When to use chat vs. comments vs. edit directly

Use comments for targeted, component-level changes (“fix this button,” “adjust this spacing”). Use chat for structural changes, new sections, or anything that requires explanation or context. Edit directly for quick visual and aesthetic changes.


Use Claude Design with a keyboard

To get into and out of the artifact panel, and to comment from the panel's header, see Use artifacts with a keyboard or screen reader. That article also explains what focus means, what to do on a Mac laptop or in Safari, and how the tables show keys.

A design is a canvas of artboards. Each artboard holds layers, such as text, shapes, and images, and a layer can hold other layers inside it.

Move between the editor's areas

Press F6 to move to the next area and Shift+F6 to move to the previous one. Cmd+F6 (Ctrl+F6 on Windows) works in place of F6, with or without Shift. The areas are the top bar, the canvas, and the properties panel. When something is selected and the properties panel is closed, F6 also stops at the toolbar that floats over the selection.

Note: Finish editing text before you press F6. Press Escape or Tab to end the edit first. F6 moves you out of a text edit without ending it.

Work inside an artboard

Press Tab until you reach an artboard's title. Its name includes its position, such as artboard 1 of 7. From the title, Space selects the artboard, and Return goes inside it, to its layers. Once inside:

  • Tab and Shift+Tab move between layers. Home and End move to the first and last layer.

  • Return on a layer that holds other layers moves inside it. On a text layer, Return starts editing.

  • Shift+Return goes up one level.

  • Escape leaves the artboard, and the artboard stays selected. Escape again clears the selection.

When you're editing a text layer, press Escape or Tab when you're done. As you move, the editor tells screen readers what's selected and its position, such as 1 of 5.

Move, duplicate, and delete

To move an artboard, select it (Space on its title) and press the arrow keys. It moves one pixel at a time, or 10 with Shift. Inside an artboard, the arrow keys do something else: with or without Shift, they move you to the next or previous layer and never move the layer itself. To move the layer you're on, hold Option (Alt on Windows) and press an arrow key. A freely placed layer moves one pixel, or 10 with Shift. A layer that's part of a row, column, or grid swaps places with its neighbor instead: Up or Left moves it earlier, and Down or Right moves it later. The editor sends a short confirmation of the move to screen readers.

With an artboard or layer selected, press Cmd+D (Ctrl+D on Windows) to duplicate it, and Delete or Backspace to delete it. Press Cmd+Z (Ctrl+Z on Windows) to undo. The editor sends a short confirmation of each of these to screen readers.

Use the toolbar over a selection

The toolbar that floats over a selection is there only while the properties panel is closed, and F6 reaches it. In it, the arrow keys move between its controls, Home and End move to the first and last, and Escape goes back to the canvas with your selection kept. You can also reach each control with Tab.

Use the properties panel and the list of layers

Cmd+\ (Ctrl+\ on Windows) opens the properties panel and moves focus into it. Pressing it again closes the panel, and focus returns to the "Properties" button in the top bar. Color, font, and other pop-ups in the panel take focus when they open, and Escape closes them. When you choose a text color, the color picker tells you whether its contrast against the background is good or poor.

In the properties panel's list of layers: the Up arrow and Down arrow keys move between rows, the Right arrow key expands a row and then moves inside it, the Left arrow key collapses it and then moves out, Return or Space selects that layer on the canvas, and Return again on a text layer edits it.

Warning: In the list of layers, Delete, Backspace, and Cmd+X (Ctrl+X on Windows) act on whatever is selected on the canvas, which might not be the row you moved to. Press Return on the row first.

Claude Design keyboard shortcuts

Action

Mac

Windows

Next area

F6 or Cmd+F6

F6 or Ctrl+F6

Previous area

Shift+F6 or Cmd+Shift+F6

Shift+F6 or Ctrl+Shift+F6

Move to an artboard's title

Tab

Tab

Select the artboard (on its title)

Space

Space

Go into the artboard, move inside a layer, or edit text

Return

Enter

Next layer, previous layer (inside an artboard)

Tab, Shift+Tab, or the arrow keys

Tab, Shift+Tab, or the arrow keys

First layer, last layer

Home, End

Home, End

Up one level (inside an artboard)

Shift+Return

Shift+Enter

Leave the artboard

Escape

Escape

Move the selected artboard (on its title)

Arrow keys (Shift for 10 pixels)

Arrow keys (Shift for 10 pixels)

Move or reorder the layer you're on (inside an artboard)

Option+arrow keys

Alt+arrow keys

Duplicate

Cmd+D

Ctrl+D

Delete

Delete or Backspace

Delete or Backspace

Copy, paste

Cmd+C, Cmd+V

Ctrl+C, Ctrl+V

Cut (a layer)

Cmd+X

Ctrl+X

Group, ungroup (layers)

Cmd+G, Cmd+Shift+G

Ctrl+G, Ctrl+Shift+G

Flip horizontally, flip vertically

Shift+H, Shift+V

Shift+H, Shift+V

Select all

Cmd+A

Ctrl+A

Undo, redo

Cmd+Z, Cmd+Shift+Z

Ctrl+Z, Ctrl+Shift+Z

Open or close the properties panel

Cmd+\

Ctrl+\

Zoom in, zoom out, fit to the window

Cmd+Plus, Cmd+Minus, Cmd+0

Ctrl+Plus, Ctrl+Minus, Ctrl+0

Show or hide layout guides

Shift+G

Shift+G


Manage versions and revisions

If you want to explore a different direction without losing your current work, tell Claude: “Save what we have and try a completely different approach.” Claude will save your current project and confirm where it’s saved, so you can reference earlier iterations in the conversation easily.


Export and share

Once your design is ready, you can share it with colleagues or export it for use elsewhere. The right format depends on your use case—whether you’re getting stakeholder feedback, handing off to engineering, or presenting to a group.

Use the “Export” button in the upper right corner when viewing your project to choose from the following export formats.

  • Download as .zip

  • Export as PDF

  • Export as PPTX

  • Export to Google Slides

  • Export as standalone HTML

  • Send to the tools you already use: Adobe Experience Manager, Adobe for Creativity, Adobe Journey Optimizer, Base44, Canva, Gamma, HubSpot, Hyperframes, Lovable, Miro, Netlify, Replit, v0, Vercel, and Wix

Designs start private to you. To share one, click "Share" and choose who can open it and what they can do. People you share a design with can view, comment on, or edit it. Learn more about sharing artifacts.


Usage and pricing

Claude Design counts toward the same usage limits as the rest of Claude. Design activity draws from the same pool as the rest of your work with Claude, including Claude Code, so there's no separate Claude Design allowance to track. Complex projects with large codebases or many iterations consume more usage.

If you reach your usage limits, Claude Design is unavailable until your limits reset. If you've enabled usage credits, you can keep working after reaching your included limits. Learn more about how usage and length limits work.

Note: Claude Design previously had its own weekly allowance, separate from your other usage limits. All Claude Design activity now counts toward your plan's shared limits.


Tips for best results

  • Import a complete design system. Import a complete design system that includes your styles, fonts, and components.

  • Start simple, then layer in complexity. Begin with the core layout and content, then add interactions, edge cases, and polish. Claude responds well to incremental requests.

  • Be specific in your feedback. “This doesn’t look right” is hard to act on. “Tighten the spacing between form fields to 8px” gives Claude exactly what it needs.

  • Reference your design system. If you know a component exists in your brand’s system, mention it by name: “Use the Primary Button component” or “Apply the Card layout pattern.”

  • Think about responsiveness early. Mention whether your design needs to work on mobile, tablet, and desktop, or just one of those.

  • Ask for variations. If you’re unsure about a direction, ask Claude to show you 2–3 options. Comparing alternatives is much faster than guessing.

  • Ask Claude for feedback. Claude can review your design for accessibility, contrast ratios, information hierarchy, and general usability. Treat it as a design collaborator, not just a generator.


Known limitations

A few things to be aware of:

  • Comment persistence: Inline comments occasionally don't appear on the page, but you can still see them by opening the comments view.

  • Large codebases: Consider linking very large repositories from Claude Code to avoid lag or browser issues. To sync a design system, use /design-sync from Claude Code.

  • Mobile: It's not possible to change sharing settings on the Claude app for iOS and Android, so you'll need to use Claude on web or desktop for this.

  • Multi-person editing: Two or more people editing a design project at the same time is still basic and may not work reliably.

  • Design system import: Design system import is only as good as its source. A messy codebase or an incomplete file will show up in the output.

  • Version history: Claude Design doesn't have version history yet.

  • Deleting from the list of layers: In the properties panel's list of layers, Delete, Backspace, and cut act on what's selected on the canvas, not the row you moved to. Press Return on the row first.

  • Adding to a design with a keyboard: Placing a new text layer, artboard, shape, or note on the canvas needs a mouse or trackpad. Ask Claude to add it.

Did this answer your question?