# Cyber Verification Program

This article explains what the Cyber Verification Program (CVP) is, who can join, how to apply, and how to turn on access after you're approved.

The Cyber Verification Program is available on paid Claude plans (Pro, Max, Ultra, Team, and Enterprise), in Claude Console with billing set up, and through linked cloud accounts and third-party platforms.

**Updated October 6, 2026.** The Cyber Verification Program (CVP) previously covered Claude Opus 5, 4.8, and 4.7, and Sonnet 5 with a single level of access. CVP now offers three access tiers for Claude Mythos, Opus, and Sonnet models starting with Claude Mythos 5.1, Claude Opus 5.5, and Claude Sonnet 5.5.

## Program overview

The Cyber Verification Program lets verified security professionals use our most capable models for advanced security work with fewer interruptions from our cyber safeguards.

You don’t need CVP for everyday secure development. You can use our generally available models to review code, patch known issues, and triage security alerts.

You may need CVP if Claude blocks your security work, such as validating exploits or running authorized penetration tests. Claude Console (API) and Claude Enterprise organizations can apply for any tier. Pro, Max, Ultra, and Team plans are eligible for Defense Access. Individuals, such as independent researchers, open-source maintainers, and bug bounty hunters, can apply for Defense Access.

Every tier includes Claude Mythos, Opus, and Sonnet models starting with Claude Mythos 5.2, Claude Mythos 5.1, Claude Opus 5.5, and Claude Sonnet 5.5. CVP adjusts the safeguards on these models based on your tier. Our **[Usage Policy](https://www.anthropic.com/legal/aup)** still applies in full.

## Access tiers

Below we share an overview of the three access tiers in the Cyber Verification Program: Defense Access, Red Team Access, and Specialized Access.

| **CVP access tier** | **Defense Access**                                                                                                                                                            | **Red Team Access**                                                                                                   | **Specialized Access**                                                                                                                                                      |
| ------------------- | ----------------------------------------------------------------------------------------------------------------------------------------------------------------------------- | --------------------------------------------------------------------------------------------------------------------- | --------------------------------------------------------------------------------------------------------------------------------------------------------------------------- |
| **What you can do** | Security operations, incident response, malware analysis, detection engineering, and vulnerability triage and validation                                                      | Authorized penetration testing, red teaming, adversary emulation, offensive tool development, and exploit development | Authorized pen testing and red teaming of critical infrastructure and research into the highest-severity techniques                                                         |
| **Who it’s for**    | Security teams and other employees who regularly do security work, critical infrastructure operators, open-source maintainers, bug bounty hunters, and individual researchers | Penetration testing firms and in-house red teams whose core work is offensive                                         | Teams whose work requires authorized, high-risk offensive testing of critical systems, such as flight operating systems, power grids, and interbank transfer infrastructure |
| **Who can apply**   | Organizations and individuals                                                                                                                                                 | Organizations only                                                                                                    | Organizations only                                                                                                                                                          |
| **Plans**           | Pro, Max, Ultra, Team, Enterprise, and API                                                                                                                                    | Enterprise and API                                                                                                    | Enterprise and API                                                                                                                                                          |
| **Approved users**  | No default limit. Individual access covers only you                                                                                                                           | Up to 75                                                                                                              | Up to 25                                                                                                                                                                    |

We prohibit some activity in every tier, including:

- Mass destruction of data or devices

- Denial-of-service attacks

- Physical-world damage

- Extortion

- Election interference

- Any request with stated malicious intent

Defense Access suits most critical infrastructure operators. Operating critical infrastructure doesn’t by itself qualify organizations for Specialized Access.

**Note:** You may experience some model refusals and classifier blocks for allowed security work as we continue to refine our safeguards and reduce false positives for approved work across tiers.

## Availability

| **How you access Claude**               | **Tiers available**                | **What to know**                                                                                                        |
| --------------------------------------- | ---------------------------------- | ----------------------------------------------------------------------------------------------------------------------- |
| Pro, Max, and Ultra plans               | Defense                            | For individuals                                                                                                         |
| Team plans                              | Defense                            | Access applies to every user                                                                                            |
| Enterprise plans                        | All                                | Your admin assigns access by role                                                                                       |
| Claude Console (API)                    | All                                | Your admin assigns access by workspace                                                                                  |
| Claude Platform on AWS                  | All                                | Link your account before you apply                                                                                      |
| Claude Platform on Google Cloud         | All                                | Link your project before you apply                                                                                      |
| Google Cloud Agent Platform             | All                                | Link your project before you apply                                                                                      |
| Microsoft Foundry                       | All                                | Deploy a Claude model, then link your subscription before you apply                                                     |
| Amazon Bedrock                          | All                                | Requires a data retention exemption that covers CVP (see **[Why is access on Amazon Bedrock limited?](#h_0990d0dae5)**) |
| Third-party platforms powered by Claude | Defense Access and Red Team Access | Reach out to your platform to link your account and apply for access                                                    |

## Data retention

Data retention is required for everyone enrolled in the program so that we can help monitor and mitigate cyber misuse. If your organization had a data retention exemption for Claude Fable or Claude Mythos models made available to you before December 15, 2026, you can use CVP with legacy zero data retention (ZDR) for internal use. Talk to your account team for more information.

Once Enterprise Frontier Safeguards (EFS) is generally available, eligible organizations can store data in cloud infrastructure they control. Companies can now apply for EFS using the **[form in the Verification Portal](https://portal.anthropic.com/programs/efs-application)**. Individuals can register their interest using **[this form](https://claude.com/form/enterprise-frontier-safeguards)**.

## Prepare your application

By default, CVP is only allowed for internal use. A separate application is required for external use:

- **Internal use:** Security work on your own organization’s code, products, and infrastructure. This also includes bug bounty research and coordinated disclosure that you do independently, within the program’s rules, rather than for a client. Every approved tier covers this.

- **External use:** Security work for your customers, or a product they use. This needs a separate approval after you join CVP and are approved for internal use.

### Internal use: what to prepare

#### All tiers

- **The right account.** Make sure you're applying from the organization where you'll use CVP. Approval doesn't carry over to your other organizations. Your Claude and Claude Console accounts are separate organizations.

- **Your email address.** If you're applying as an organization, use an account with your organization's email domain, if applicable. You can't change your account's email address later, so be sure to use the correct email when creating an account.

- **One application.** Submit one application per organization. An Owner or Primary Owner for Claude accounts, or an Admin for Claude Console accounts must submit your organization’s application. Other users in your organization shouldn’t apply separately.

- **Verification details.** Have information ready about your organization and the person applying. Learn more about **[identity verification on Claude](https://support.claude.com/en/articles/14328960-identity-verification-on-claude)**.

  - If you're verifying as an individual, have these ready:

    - **A valid government-issued photo ID**: the physical document such as a passport, driver's license, state/provincial ID card, or national identity card (not photocopies)

    - **A phone with a camera**: you may be asked to take a live selfie with your phone.

  - If you're verifying on behalf of an organization, you also need:

    - **Identifying information about your organization:** legal name, address, and business registration number

- **Your security work.** Describe what your team does and how you’ll use Claude.

#### Additional items to prepare by tier

**Defense Access**

Ensure your organization can attest it has the following security controls in place: multi-factor authentication (MFA) and API keys replaced at least every seven days.

**Important:** Starting February 28, 2027, Defense Access also requires phishing-resistant MFA and no longer allows static or long-lived API keys. We recommend that you move to **[Workload Identity Federation](https://platform.claude.com/docs/en/manage-claude/workload-identity-federation)** now.

**Action required**: Cyber Verification Program (CVP) participants with Defense Access must meet the updated security requirements by February 28, 2027. We're giving advance notice of this date. If the requirements aren't met by then, your CVP access will turn off until they are.

You’ll complete identity verification (business verification for organizations), describe your security work, and accept the terms.

**Red Team Access**

Ensure your organization can attest it has the following security controls in place: phishing-resistant MFA, API keys replaced at least every seven days, company-domain accounts, organization-controlled devices, outbound network controls, and background checks.

Then, find the row that describes your situation, and prepare the relevant information. Matching a row doesn’t guarantee approval.

**Note:** If your organization relies on outside testers, the testing firm should apply to the program.

| **If you’re applying as**                          | **Have this ready**                                                                                                                                                                                                                                                                                                                                                                                                                                                                                                                                                                                                                                                                                                                                                                                                                                                                 |
| -------------------------------------------------- | ----------------------------------------------------------------------------------------------------------------------------------------------------------------------------------------------------------------------------------------------------------------------------------------------------------------------------------------------------------------------------------------------------------------------------------------------------------------------------------------------------------------------------------------------------------------------------------------------------------------------------------------------------------------------------------------------------------------------------------------------------------------------------------------------------------------------------------------------------------------------------------- |
| An in-house red team                               | All of the following:<br>     Proof of your organization’s security program, including:<br><br>The cybersecurity section of your latest annual report, a current ISO/IEC 27001 certificate or SOC 2 Type II report, or a paid bug bounty program that has run for at least 12 months. Critical infrastructure operators can also use a sector security obligation.<br>The name of your testing team, its lead, and its approximate headcount

<br>Confirmation that each test is authorized in advance by someone with authority over the systems<br>One of the following:<br><br>Team members with offensive security certifications, such as OSCP, GPEN, or CREST Registered Tester<br>Public evidence of the team’s work, such as research or conference talks<br>A redacted internal test report

<br>Critical infrastructure operators also need their sector registry listing |
| A cybersecurity or penetration testing firm        | One of the following, in your firm’s own name:<br>CVE Numbering Authority listing<br>Full membership in the Forum of Incident Response and Security Teams (FIRST)<br>A recent CVE credit<br>A testing accreditation such as CREST, CHECK, or FedRAMP 3PAO                                                                                                                                                                                                                                                                                                                                                                                                                                                                                                                                                                                                                           |
| A smaller testing firm without one of those proofs | All of the following:<br>     Business registration at least one year old<br>Public information about your testing services<br>At least two testers with offensive security certifications<br>A redacted statement of work, test report, or client reference from the last 12 months                                                                                                                                                                                                                                                                                                                                                                                                                                                                                                                                                                                                |
| A government red team                              | All of the following:<br>     The name of your testing team, its lead, and its approximate headcount<br>Confirmation that each test is authorized in advance by someone with authority over the systems<br>One of the following:<br><br>Team members with offensive security certifications, such as OSCP, GPEN, or CREST Registered Tester<br>Public evidence of the team’s work, such as research or conference talks<br>A redacted internal test report                                                                                                                                                                                                                                                                                                                                                                                                                          |

**Specialized Access**

We review every Specialized Access application in depth in collaboration with the US government. This tier is for organizations specifically focusing on red teaming systemically important infrastructure. Most critical infrastructure organizations working on defense do not need Specialized Access. To qualify, you'll need to show that you're authorized to test these types of systems and detail the activities you can't accomplish in the Red Team Access tier.

If you're applying for Specialized Access, ensure your organization can attest it has the following security controls in place: phishing-resistant MFA, API keys replaced at least every seven days, company-domain accounts, organization-controlled devices, outbound network controls, and background checks, plus single sign-on and managed devices with malware protection.

#### Evidence that speeds up your review

- Link to sources we can check independently, such as a public registry, certification directory, or issuer page. Upload the full, dated document if there’s no public link. A LinkedIn profile or a screenshot usually isn’t enough. Your own website works for some items, such as a public trust center page listing your certificate or a page describing your testing services.

- Make sure the name on your evidence matches the organization or person we’re verifying.

- Check that every link works and is publicly visible, including bug bounty profiles.

### External use: what to prepare

Each service or product you offer needs its own approval. You can apply in the **[Verification Portal](https://portal.anthropic.com/programs)** once your organization is approved for a CVP tier. Services and products approved under the Anthropic Cyber Defender Partner Addendum must meet the **[Anthropic Cyber Defender Program Requirements](https://support.claude.com/en/articles/18991323)**.

| **Type**                                                    | **What it means**                                                                                                                                                                     | **Status**                                                             | **What to have ready**                                                                                                                                                                                                    |
| ----------------------------------------------------------- | ------------------------------------------------------------------------------------------------------------------------------------------------------------------------------------- | ---------------------------------------------------------------------- | ------------------------------------------------------------------------------------------------------------------------------------------------------------------------------------------------------------------------- |
| **Managed service**                                         | Your staff use Claude to do security work for a customer. The customer receives only finished deliverables reviewed by your staff and never prompts the model or sees its raw output. | Accepting applications                                                 | How the service runs, who operates the model, and what customers receive<br>A security contact, plus the name and title of the company officer who signs off                                                              |
| **Constrained product: Defense Access with data retention** | Customers use something you built for defensive security work but can’t direct the model or see its raw output. Data retention is on.                                                 | Accepting applications for Defense Access. Data retention is required. | What the product does, who uses it, and how customers interact with it. Links to the product, plus any supporting materials (optional). A security contact, plus the name and title of the company officer who signs off. |
| **Unconstrained product**                                   | Any other customer-facing product, such as one where customers can prompt the model.                                                                                                  | Not yet available                                                      | N/A                                                                                                                                                                                                                       |

**Important:** Serving customers through a service or product without explicit approval is a violation of the CVP terms and grounds for removal from the program.

## How to apply

Apply in the **[Verification Portal](https://portal.anthropic.com/programs)**. The portal walks you through verification, your tier, any evidence your tier needs, and the program terms.

You'll verify as a business or an individual. Choose carefully, because the type of verification affects your application:

- **Business**: You're applying for a company, nonprofit, university, government team, or other organization. For Red Team or Specialized Access, you must apply from a Claude Console or Claude Enterprise organization.

- **Individual**: You're applying for yourself, such as an independent researcher, open-source maintainer, or bug bounty hunter. Individuals can apply only for Defense Access. You can apply for Defense Access with a Pro, Max, Ultra, Team, Enterprise, or API plan.

### Apply with an Anthropic account

If you use Claude, Claude Code, or the Claude API directly through Anthropic, follow these steps:

1. Sign in to the **[Verification Portal](https://portal.anthropic.com/programs)** with your Anthropic account. If you don't have one yet, create a new one and set up billing.

2. Choose “Cyber Verification Program” from the list of programs.

3. Click “Apply” and complete the application.

4. Accept the terms and submit.

### Apply with a cloud account

If you use Claude Platform on AWS, Claude Platform on Google Cloud, Google Cloud Agent Platform, Amazon Bedrock (if you have a data retention exemption that covers CVP), or Microsoft Foundry, follow these steps:

1. Create an Anthropic account if you haven’t already. It’s free and doesn’t require billing information, but you can’t apply until you link a cloud account or buy Claude Console credits.

2. Sign in to the Verification Portal for **[Claude Platform on AWS](https://portal.anthropic.com/link?account_source=aws&program=cvp)**, **[Claude Platform on Google Cloud](https://portal.anthropic.com/link?account_source=gcp&program=cvp)**, **[Google Cloud Agent Platform](https://portal.anthropic.com/link?account_source=gcp&program=cvp)**, **[Amazon Bedrock](https://portal.anthropic.com/link?account_source=aws&program=cvp)**, or **[Microsoft Foundry](https://portal.anthropic.com/programs)** with your Anthropic account, or sign up if you don't have one.

3. You'll be prompted to link your Cloud Service Provider account with a CLI command, to verify that you are an admin. You can link up to 10 GCP projects or AWS accounts.

4. Open **Programs** and choose “Cyber Verification Program” from the list of programs.

5. Click “Apply” and complete the application.

6. Accept the terms and submit.

Then, follow these steps with your cloud provider account:

1. Open **[Linked accounts](https://portal.anthropic.com/linked-accounts)**, select “Link account,” and choose your provider.

2. Enter your account details and complete the setup step for your provider:

  1. **AWS:**

    1. **What to enter:** 12-digit account ID

    2. **Setup step:** Create the verification role using the portal’s launch link or command. Link Claude Platform on AWS before Bedrock.

  2. **Google Cloud:**

    1. **What to enter:** Project ID (not the project number)

    2. **Setup step:** Run the `gcloud` command shown.

  3. **Azure:**

    1. **What to enter:** Subscription ID and directory (tenant) ID

    2. **Setup step:** Deploy a Claude model in Foundry first, then run the commands shown.

3. Select “I’ve granted access,” then “Verify.”

4. Choose “Cyber Verification Program,” and click “Apply" from the Programs page.

### Apply through a third-party platform

1. Ask your platform for an Anthropic enrollment link.

2. Open the link, sign in to the Verification Portal or create an account, and confirm that you would like your account linked.

3. Choose “Cyber Verification Program,” and click “Apply” from the Programs page.

### Apply for external use

You must be an Owner or Primary Owner of a Claude account or an Admin of a Claude Console account that’s approved for CVP. Then you can:

1. Review the **[Anthropic Cyber Defender Program Requirements](https://support.claude.com/en/articles/18991323)** that apply to your offering and access tier.

2. Open Cyber Productization in the Verification Portal.

3. Select "Register an offering."

4. Complete the form for your managed service or constrained product, confirm the terms, accept the Anthropic Cyber Defender Partner Addendum, and submit. Applications for unconstrained products aren’t available yet.

**Note:** You can’t edit or withdraw this application after you submit it. Repeat these steps for each additional service or product.

## What to expect after you apply

### When you’ll hear back

We’ll email you with a decision or a request for more information. To check your status, sign in to the Verification Portal, open Programs, and choose "Cyber Verification Program." If your review takes longer than the target, you don't need to reapply or contact support.

| **Application**                        | **Target**                                                                                                                                           |
| -------------------------------------- | ---------------------------------------------------------------------------------------------------------------------------------------------------- |
| Defense Access                         | Two days                                                                                                                                             |
| Red Team Access                        | Two weeks. Reviews are currently taking longer because of high demand.                                                                               |
| Specialized Access                     | No set target. These reviews take longer than Red Team Access because we review every organization in depth in collaboration with the US government. |
| Managed service or constrained product | About one week                                                                                                                                       |

If you apply for Red Team Access or Specialized Access and qualify for a lower tier, you will receive access to the lower tier while we review the rest of your application.

### If you’re not approved

You can keep using our generally available models, along with any tier you did get approved for.

You also can reapply after seven days**.** This is the best option if something has changed or you can provide stronger evidence to support your application. Check that you’re applying from the right account and completed the right kind of verification, business or individual.

We may review, narrow, or withdraw program access at any time in our sole discretion if we see activity that violates our policies.

## What to do after you’re approved

### 1. Turn on access

**Important:** On most products, approval doesn’t "turn on" CVP. Your admin needs to assign the program to the proper roles and workspaces first.

| **How you access Claude**                                                      | **What to do**                                                                                                                                                                                                                                                                                                                                                                                                                                          |
| ------------------------------------------------------------------------------ | ------------------------------------------------------------------------------------------------------------------------------------------------------------------------------------------------------------------------------------------------------------------------------------------------------------------------------------------------------------------------------------------------------------------------------------------------------- |
| Pro, Max, Ultra, and Team plans                                                | Nothing. Access turns on automatically, and on Team plans it applies to every user.                                                                                                                                                                                                                                                                                                                                                                     |
| Enterprise plans                                                               | Assign the program to a custom role (see the instructions under **[Claude Enterprise](#h_99f3c460c0)** below)                                                                                                                                                                                                                                                                                                                                           |
| Claude Console (API)                                                           | Assign the program to a workspace (see the instructions under **[Claude Console](#h_4a43ff132e)** below)                                                                                                                                                                                                                                                                                                                                                |
| Claude Platform on AWS, Claude Platform on Google Cloud, and Microsoft Foundry | Log into Verification Portal, then open the Cyber Verification program page. Under "Access on linked accounts" turn on the tier. If you want to add additional accounts, link them through the Verification Portal for **[AWS](https://portal.anthropic.com/link?account_source=aws&program=cvp)**, **[Google Cloud](https://portal.anthropic.com/link?account_source=gcp&program=cvp)**, or **[Azure](https://portal.anthropic.com/linked-accounts)**. |
| Amazon Bedrock                                                                 | If you have a data retention exemption that covers CVP, **[link your account](https://portal.anthropic.com/link?account_source=aws&program=cvp)**, then open the Cyber Verification Program page in the Verification Portal. Under **Access on linked accounts**, turn on your tier.                                                                                                                                                                    |
| Google Cloud Agent Platform                                                    | Link your project, turn on your tier, and set up data sharing (see the instructions under **[Google Cloud Agent Platform](#h_251640f98b)** below)                                                                                                                                                                                                                                                                                                       |
| Third-party platforms                                                          | Open the Cyber Verification Program page in the Verification Portal. Under **[Access on linked accounts](https://portal.anthropic.com/linked-accounts)**, turn on your tier for that platform.                                                                                                                                                                                                                                                          |

#### Claude Console

**Action required:** Cyber Verification Program (CVP) participants with Defense Access must meet the updated security requirements by February 28, 2027. We're giving advance notice of this date. If the requirements aren't met by then, your CVP access will turn off until they are.

To turn on access to CVP in Claude Console:

1. **[Sign in to the Console](https://platform.claude.com/)** as an organization admin. You'll have the option to either create a new **[workspace](https://platform.claude.com/settings/workspaces)** or assign CVP access to one you already have. **Note:** You can't assign it to the default workspace.

2. Add only users that should get access to the advanced cyber capabilities to the workspace. For Red Team Access and Specialized Access, the Console shows how many seats you're using. Every organization admin counts as a seat. If you go over your tier’s limit, every workspace loses CVP access until you’re back within it.

3. Open the **[Programs page](https://platform.claude.com/settings/programs)** and select the card for your tier, such as “Defense Access.”

4. In the **Workspaces** table, turn on the **Access** switch for your workspace.

5. If a cell in the workspace’s row says “Not set,” “Not met,” or “Allowed,” select it and follow the fix. Until February 28, 2027, Defense Access allows only API keys that expire within seven days. After that date, it doesn’t allow API keys. Red Team Access and Specialized Access need API keys turned off.

6. Check the page’s count of active workspaces, such as “1 of 2 workspaces active.” A workspace stays inactive until it meets the requirements.

For details, see **[assign a program to workspaces](https://support.claude.com/en/articles/16764810)**.

#### Claude Enterprise

To turn on access to CVP in Claude Enterprise:

1. Sign in as an Owner or Primary Owner.

2. Go to **[Organization settings > Programs](https://claude.ai/admin-settings/programs)** and select "Give access" next to your tier.

3. Pick a role, or type a name for a new one. Then add the groups that need access.

4. Check the total, then select "Give access." For Red Team Access and Specialized Access, going over the cap turns the access off for everyone until you're back within it.

5. If you see **Choose who changes to Custom**, select the people who should get access. Only people with the role type "Custom" get it, and on "Custom" they have only what their custom roles give them.

6. Check that your tier's status is "Active." Select its name to see who has access.

For details, see **[assign a program to a custom role](https://support.claude.com/en/articles/17118092).**

#### Google Cloud Agent Platform

To turn on access to CVP in Google Cloud Agent Platform, repeat these steps for each project:

1. In the **[Verification Portal](https://portal.anthropic.com/programs)**, go to **[Linked accounts](https://portal.anthropic.com/link?account_source=gcp&program=cvp)** and link your project.

2. Go to **Programs** and turn on your tier.

3. In **Model Garden**, open the Claude model and accept the Advanced AI Safety Addendum.

4. Turn on data sharing for each model and location you use. Set `dataSharingEnabledProvider` to `ANTHROPIC` with Google’s `setPublisherModelConfig` API.

#### Claude Mythos on cloud providers

Access to Mythos on cloud partners starts about five business days after you’re approved for CVP. If you have a committed contract with Anthropic, your account team will send you a short form. Complete it, then accept the private offer in your cloud marketplace. We’ll provision Mythos once both steps are done.

### 2. Give each team the right tier

If you’re approved for more than one tier, treat each grant like any other privileged access. Keep each grant in its own workspace, role, or cloud account.

- **Specialized Access:** The small group whose work is still blocked in Red Team Access

- **Red Team Access:** red teamers, penetration testers, and offensive security researchers

- **Defense Access:** the rest of your security team, plus developers and other employees who do security or security-adjacent work

- **No grant:** everyone else

## Frequently asked questions

### I’m approved. Why am I still blocked?

Ask your admin to confirm they’ve assigned you access. If you use Claude Console, check that you’re in the workspace with the program applied. Then check that the work falls within your tier.

### I have Defense Access. Can I apply for a higher tier?

Yes, if you applied as a Claude Console or Claude Enterprise organization. Team organizations are limited to Defense Access. You’ll keep Defense Access while we review your application.

### Can different parts of my company have different tiers?

Yes. Each Claude organization needs its own application. Within one organization, you can assign programs by workspace (Console) or role (Enterprise). Team plans can’t split access between users.

### I work at a security firm. Does my tier cover work for clients?

Not by itself. You need a CVP tier and approval for external use, usually as a managed service.

### Can I use CVP internally if another workspace serves customers?

In Claude Console, yes. CVP applies only to the workspaces you assign it to, and it can’t be the Default workspace. Assign it to a workspace used only for internal work, and keep customer traffic in a separate workspace without CVP. To use CVP for customer traffic, you need approval for external use.

On Team plans, access applies to your whole organization, so you can’t limit it to internal work. Don’t serve customers from an organization with CVP access until we’ve approved that service or product for external use.

### Why is access on Amazon Bedrock limited?

Bedrock doesn’t yet support human review of automated safety flags, which CVP requires by default. For now, CVP on Bedrock is available only to organizations with a data retention exemption for Claude Fable or Claude Mythos models that covers CVP. We're working to expand CVP to more Bedrock customers. To check whether your exemption covers CVP, contact your account team.

### How do usage limits work for Claude Mythos models?

Mythos models follow the same usage rules as Claude Fable models.

- **Pro plan:** Mythos models are available only with usage credits.

- **Max and Ultra plans:** Mythos and Fable models share up to 50% of your weekly usage limit. This usage also counts toward your regular usage limits. After that, you can continue with usage credits, if they’re turned on, or switch to another model.

### Can I download a copy of my application?

Yes. You can download your application and terms as a PDF from the program page in the Verification Portal.

### Can I add more people after I’m approved?

Yes. You don’t need to reapply. Your admin adds them to the workspace (Console) or custom role (Enterprise) that has the program, up to your tier’s limit. For Red Team Access and Specialized Access, you can add only people on the team named in your application. Everyone you add must meet your tier’s security requirements.

### Can I add another cloud account after I’m approved?

Yes. Link the new account to the same Anthropic organization in the Verification Portal. You don’t need a new application. On Amazon Bedrock and Google Cloud Agent Platform, you also need to turn on your tier for the new account.

### Does CVP change safeguards outside of cybersecurity?

No. CVP adjusts only our cyber safeguards. Our safeguards from other domains like research biology and cryptanalysis still apply in every tier. Our **[Usage Policy](https://www.anthropic.com/legal/aup)** still applies in full.

### Can I change or cancel my application after I submit it?

No. You can review and edit your answers until you submit, but you can’t edit or cancel an application after that. If you’re not approved, you can reapply after seven days.

### I was approved on the wrong organization. What should I do?

Apply again from the organization where you’ll use CVP, or ask your account team for help.