Skip to main content

Claim and migrate accounts on your domain

Domain claiming lets Enterprise admins discover, claim, and migrate existing personal Claude accounts (Free, Pro, and Max) on a verified company domain into their Enterprise workspace. This gives your organization a clean path to consolidate accounts on day one of an Enterprise deployment, and allows people using Claude on personal accounts to keep their work. Domain claiming is available for Enterprise plans, whether purchased directly through Anthropic or through the AWS Marketplace, and works the same in both cases.

Domain claiming is supported on Claude Enterprise plans only.

Team plans can verify a domain and block new personal accounts from being created, but admins can't claim or migrate existing accounts. People on a Team plan can still migrate their own personal accounts voluntarily—see Move your personal Claude account to a Team or Enterprise organization.


Prerequisites

Before you can enable domain claiming, your organization must have all of the following in place:

  1. Restrict organization creation on your verified domain.

  2. Complete domain verification (DNS).

  3. Enforce SSO (not just configured—SSO must be actively enforced). See Set up single sign-on (SSO).

  4. Enable JIT provisioning or SCIM. See Set up JIT or SCIM provisioning.

These prerequisites exist to prevent people from being locked out of Claude during the migration process. If SSO is enforced and provisioning is active, everyone on your domain will have a path to sign in after their accounts are migrated.


How domain claiming works

Review accounts on your domain

After verifying your domain, you can view all existing personal accounts (Free, Pro, and Max) on that domain that aren’t already in your organization. For each account, you’ll see the email address, plan type, account creation date, and last active date. You can also export this list as a CSV.

Use this view to understand the scope of migration before initiating a claim. Check which accounts are in your identity provider (IdP) and which aren’t—people not in the IdP won’t be able to sign in after migration unless you add them.

Enable domain capture

Navigate to Organization settings > Organization and access, scroll down to Security and toggle Migrate accounts using your domain on to enable domain capture. This is an organization-level setting that enforces a policy: no non-Enterprise accounts can exist on your verified domain.

Warning: Domain capture is a one-way door. Once enabled, it can’t be reversed. The admin UI will display a prominent confirmation before you proceed. Make sure your prerequisites are fully in place and you’ve reviewed the affected accounts before enabling.

Initiate the claim

When you enable domain capture, you’ll walk through a flow that shows you the migration impact:

  • A preview of all accounts that will be affected (with CSV export)

  • Which accounts are in your IdP and which aren’t

  • Warnings about any potential issues

Once confirmed, all affected accounts receive notification immediately—both by email and through an in-product banner. The migration window is 30 days from the date you initiate the claim.

The 30-day migration window

The migration deadline is a single date for the claim, not a rolling per-user timer. Every account covered by the claim shares that deadline. If you claim an additional domain later, that claim gets its own 30-day window (see Add a domain after you've started a claim below).

During this window, each person on the domain can sign in and choose how to migrate:

  • Merge and join: Bring existing chats, projects, files, and memory into a new account within your Enterprise workspace. See the full list: What moves when you migrate.

  • Join fresh: Start with a clean Enterprise account.

What happens at the deadline

  • Any remaining personal accounts that haven’t been migrated are deactivated.

  • Paid subscriptions (Pro and Max) are automatically canceled with a prorated refund. Any usage credits remaining on the account will also be refunded.

  • Once all accounts are migrated or deactivated, no personal accounts exist on your domain.

  • People who don’t choose before the deadline are given a fresh Enterprise account by default and their data will be emailed to them, but their personal account will not be accessible.

New accounts created on the domain after domain capture is enabled go directly through SSO and your Enterprise workspace—no personal account is created.

Add a domain after you've started a claim

Each claim covers the domains that were verified on your organization at the moment you initiated it. A domain you verify after starting a claim won't be added to the claim in progress, and accounts associated with that domain aren't notified or migrated as part of it.

To migrate accounts on a domain you verified later:

  1. Wait for the current claim's 30-day window to end. Only one claim can be in progress at a time.

  2. Verify the new domain if you haven't already. See Set up single sign-on (SSO).

  3. Review the accounts on the new domain, then initiate a new claim. This claim has its own 30-day window, and the accounts on the new domain receive the same email and in-product notifications.

Note: If you're onboarding several domains in phases, verify all of them before you initiate a claim when possible. That way, one claim and one deadline cover every account. Otherwise, each phase needs its own claim, and each claim has to finish its 30-day window before the next one can start.

What’s not supported

  • Migrating data into organizations with HIPAA readiness or customer-managed encryption keys (CMEK) turned on. You can still claim your domain, and people on it are notified as usual, but they can only join fresh. Nothing from their personal accounts moves over. Learn more about HIPAA-ready Enterprise plans and customer-managed encryption keys.

  • Claiming Team plan accounts. Only individual accounts (Free, Pro, Max) can be claimed.

  • Setting a custom migration deadline. The window is always 30 days.

  • Canceling App Store subscriptions. People who purchased Pro or Max through the Apple App Store need to cancel their subscription themselves through their Apple ID settings. For details, see Respond to an Enterprise domain claim on your Claude account.

SSO and provisioning sequencing

Domain claiming integrates with your existing SSO and provisioning setup:

  • If SSO is already enforced: After an organization admin enables a claim for all personal Claude accounts using their verified domain, users will see a banner upon logging into their personal accounts and receive an email telling them to migrate. If a user is not added to your organization’s IdP, they will be locked out, so admins should ensure any users who need access are added before enabling a claim.

  • SCIM and JIT: If SCIM is enabled, provisioned accounts are linked to migrated accounts by email match. Don’t enable SCIM and JIT provisioning simultaneously—SCIM takes precedence if both are active.

Important: To prevent lockouts, make sure all affected users are in your IdP before the migration deadline. Anyone not in the IdP won’t be able to sign in to the Enterprise workspace, and their personal account will be deactivated at the 30-day deadline. Your IT team will need to add them to the IdP.


Frequently asked questions

What happens if my organization doesn’t have enough seats available for migrated users?

If you purchased your Enterprise plan directly through Anthropic, you'll see an error message in organization settings prompting you to buy more seats.

If you purchased your Enterprise plan through the AWS Marketplace, migrated users will see a message asking them to contact their admin when they try to log in after the migration.

Did this answer your question?