Skip to main content

Respond to an Enterprise domain claim on your Claude account

If your organization has set up Claude Enterprise, they may claim your existing personal Claude account (Free, Pro, Max, or Ultra). This article explains what to expect and what your options are.

Note: If your admin hasn't claimed your domain yet and you're exploring your options, see Move your personal Claude account to a Team or Enterprise organization.

What it means when your domain is claimed

Your organization’s admin has initiated a process called domain claiming. This means all personal Claude accounts tied to your company’s email domain (for example, @yourcompany.com) will close. Before a deadline, you choose whether to bring what you can into your organization’s Enterprise workspace.

You’ll receive an email and an in-product notification letting you know that your account has been claimed, along with a deadline to choose what happens to your data. This deadline is at least 30 days from the date your admin initiates the claim.

The notification is a banner at the top of Claude, on the web and in Claude Desktop, titled "Choose what happens to your personal data." Click "See options" to make a choice. The banner appears in your personal account, and in your organization if you’ve already joined.

Your two options

Note: If your organization has turned on HIPAA readiness or customer-managed encryption keys (CMEK), the Bring what you can option isn't available. Your only option is to start fresh. Export your data before the deadline if you want a copy. The export doesn’t include copies of your artifacts or the original files you uploaded. Your subscription is still handled as described below. Learn more about HIPAA-ready Enterprise plans and customer-managed encryption keys.

Bring what you can

Bring your existing data into your organization's Enterprise workspace. Some things don't move. Most importantly, custom skills, Claude Docs, Cowork tasks in the cloud, and your connected apps are left in your personal account. To bring your data, you need a seat in your organization. Ask your admin for one. Before you confirm, you’ll see the list of what will and won’t move from your account. Save what won’t move first (see Before you migrate). For the full list of what does and doesn’t move, see What moves when you migrate.

After the move, your personal account closes and will be deleted, along with anything that didn’t move, per our data retention practices. This can’t be undone. If you subscribed through the Apple App Store, your personal account closes a few weeks after you move, then it's deleted, per our data retention practices. What moved stays in your organization’s workspace. Learn more about how long Anthropic stores your data.

Start fresh

Your existing data won’t move to your organization’s Enterprise workspace. Your personal account closes, and its data will be deleted, per our data retention practices.

If you want a copy, you can get one in two ways:

  • Before you choose "Start fresh," sign in to your personal account, go to Settings > Privacy, export your data, and download the file.

  • After you choose "Start fresh," pick "Download your data." We’ll email you a link after your personal account closes. The link expires after 24 hours and may work only once, so download the file right away. Claude for Teachers and FERPA-covered accounts don’t get a download link. Export and download your data before you choose Start fresh. For Claude for Teachers, go to Organization settings > Data and privacy. For FERPA-covered accounts, go to Settings > Privacy. If you can’t export, contact Support before you choose Start fresh.

Note that exported data can’t be imported into your organization’s workspace, and it’s for your personal records only. Neither copy includes the files in your artifacts or the original files you uploaded.

What happens if you don’t choose

If you don’t make a choice before the deadline, your personal account closes and will be deleted, along with its data, per our data retention practices. You’ll get an email with a link to download your data. The download doesn’t include your artifacts or the original files you uploaded.

Download the file right away: the link expires after 24 hours and may work only once. It opens only when you’re signed in to Claude with the same email address. If it has expired or won’t open, contact Support (an Owner of your organization may need to reach out for you). Claude for Teachers and FERPA-covered accounts don’t get a download link. Export and download your data before the deadline.

For Claude for Teachers, go to Organization settings > Data and privacy. For FERPA-covered accounts, go to Settings > Privacy. If you can’t export, contact Support before the deadline. To use Claude in your organization, sign in with single sign-on (SSO). If you can't sign in or don’t see your organization after you sign in, ask your admin to add you. The download link won’t open until you can sign in.

Sign in before the deadline to make your choice.

What happens to your paid subscription

If you bought a Pro, Max, or Ultra subscription directly from us, it will be automatically canceled when you choose an option or when the deadline passes. You’ll receive a prorated refund for any unused time. If you subscribed through Google Play, we ask Google Play to cancel your subscription and refund your unused time. Check Google Play, and cancel there if your plan is still active. See How do refunds work for migrated accounts?

Apple App Store subscriptions: If you purchased your Pro, Max, or Ultra plan through the Apple App Store, we can’t cancel or refund it directly. You’ll need to cancel it yourself through your Apple ID settings:

  1. Open the Settings app on your iPhone or iPad.

  2. Tap your name at the top, then tap "Subscriptions."

  3. Find your Claude subscription and tap "Cancel Subscription."

If you don’t cancel your App Store subscription, Apple will continue to charge you even though your personal account has been closed.

How to sign in after migration

After migration, you’ll sign in to Claude using your organization’s single sign-on (SSO) provider. Go to claude.ai and sign in with your work email—you’ll be redirected to your company’s login page. When a move finishes or your personal account closes, you’re signed out on all your devices, so you’ll need to sign in again.

Can’t sign in? You may not be set up in your company’s identity provider yet. Contact your IT admin for help.

If you chose "Bring what you can," what moved will be waiting in your organization’s workspace.


Frequently asked questions

Can I undo a move?

No. Moving is permanent. Once your personal account data is transferred to your organization’s workspace, it can’t be moved back to a personal account. Start fresh can’t be undone either.

Can I keep my personal account and also join the Enterprise workspace?

No. Once your domain is claimed, personal accounts on that domain can’t coexist with the Enterprise workspace. You’ll need to choose "Bring what you can" or "Start fresh."

What if I use my personal email, not my work email?

Domain claiming only affects accounts tied to your organization’s verified domain (your work email). If you have a separate Claude account on a personal email address (like Gmail or Yahoo), that account isn’t affected.

Will my organization be able to see my old conversations?

Yes. Your organization can access what moves, the same way it can access the rest of its data. For example, its Primary Owner can export it. Your organization’s data retention policies apply to it too. For more information, see Who owns and manages the data of my team?

What if I’m not in my company’s identity provider?

If you’re not in your organization’s IdP, you won’t be able to sign in to the Enterprise workspace after migration. Contact your IT admin to make sure you’re added before the deadline. Your admin must add you, with a seat, before you can bring your data.

I have both a personal account and an existing Enterprise account. What happens?

You can choose "Bring what you can." What can move is added to your organization’s workspace. If your personal and organization settings conflict, your organization’s settings apply.

Did this answer your question?