# Use live artifacts in Claude Cowork

Live artifacts are artifacts made in Claude Cowork before August 19, 2026. They stay in your **Artifacts** view and keep working, and you can still open and share them, but you can't edit them in place. This article explains what you can do with a live artifact and how to republish one so you can keep editing it.

Artifacts made in Cowork on or after August 19, 2026 work like any other artifact. Learn more about **[creating and working with artifacts](https://support.claude.com/en/articles/9487310)** and **[sharing artifacts](https://support.claude.com/en/articles/9547008)**.

If your organization uses customer-managed encryption keys (CMEK), zero data retention (ZDR), or a HIPAA-ready configuration, you'll keep using live artifacts.

The new Claude experience, which combines chat and Cowork, is rolling out to Pro, Max, and Ultra plans. On Team and Enterprise plans, it's available where **Chat and Cowork unified** is turned on. If your message box no longer shows "Chat" and "Cowork" options, you have the new experience, and some steps in this article may look different. Learn more in **[Claude Cowork and chat are one Claude](https://support.claude.com/en/articles/16761823)**.

---

## Find your live artifacts

Select "Artifacts" from the sidebar. Live artifacts are marked with a "Cowork" label. Use the "Filter by" dropdown at the top right to narrow the view.

## Update a live artifact

To make changes, republish the live artifact as a new artifact:

1. Open the live artifact and click "Share."

2. Choose to republish it as a new artifact.

3. If you already shared the live artifact, the dialog shows its existing link. People with that link see the new version.

People who have the link see the new version without needing a new link. From there, you can edit it like any other artifact.

## Share a live artifact

Sharing a live artifact works the way it always has:

- **Sharing stays within your organization.** There are no external or public links and no per-person recipient selection. Anyone in your organization who has the link can open the artifact.

- **Shared artifacts use the viewer's access, not yours.** When someone opens your artifact, it connects to their connectors and data sources. If they don't have access to an underlying data source, that part of the artifact shows an error instead of your data.

**Important:** Only open shared artifacts from people you trust. Treat someone else's artifact the way you'd treat a file from an unknown sender.