Skip to main content

Use analytics chat to ask Claude about usage

Analytics chat lets you ask Claude questions about your organization’s usage in plain language. Instead of clicking through dashboard tabs or exporting data, type a question. Claude runs the right query against your organization’s data and responds with a chart and a short summary of what it found.

Analytics chat is available on the Enterprise plan. Access requires the same permissions as the rest of the analytics dashboard.

Access analytics chat

If you can already see the All activity view under Analytics, you have access to analytics chat.

  1. Sign in to your Claude account.

  2. Click your name in the lower-left corner and select “Analytics.”

  3. Click the “Analytics Chat” tab.


How it works

Type a question, or select one of the suggested prompts below the input box. Claude matches your question to the closest supported query, runs it against your organization’s pre-aggregated usage data, and returns:

  • A chart, table, or stat card rendered directly in the conversation, which you can expand, drill into, and export.

  • A brief written summary calling out the key trend or numbers.

You can follow up in the same conversation. Claude keeps context, so you can refine a result ("what about just last week?"), drill in ("break that down by product"), or pivot to a related metric without starting over.


What you can ask

Analytics chat answers questions across these areas.

Active users and adoption

  • "Show me daily, weekly, and monthly active users"

  • "How did our key metrics change week over week?"

  • "Is our stickiness going up or down?"

Spend

  • "Show me daily spend for the last 30 days"

  • "Break down spend by model"

  • "Compare spend on Claude vs Claude Code"

  • "What's our cost per active user?"

  • "What will we spend this month at the current rate?"

Seats and users

  • "What's our seat utilization rate?"

  • "Which seats haven't been used in 30 days?"

  • "Who are our top spenders?"

  • "Who are our least active users?"

  • "How many pending invites do we have?"

Groups and teams

  • "Which teams doubled their Claude usage this month?"

  • "Where are we getting the most value per seat?"

  • "Show me spend by group"

Claude Code and Claude Cowork

  • "Show me Claude Code adoption"

  • "What percentage of our users are using Claude Code?"

  • "Show me Cowork adoption"

  • "Which connectors are Cowork users using?"

Connectors and skills

  • "Which connectors are being used?"

  • "Which skills are being used most?"

By default, results cover the last 30 days, but you can specify a different range in your question. For example: "show me daily spend since January 1."


Review the results

The chart is the answer

It renders inline, and Claude’s summary below it calls out direction and magnitude of change—for example, "spend dropped roughly 40% starting March 12." Claude won’t judge whether a number is good or bad for your organization, but you can ask it to compare against a prior period.

Data is refreshed daily

Analytics chat reads from tables that are typically updated within one to two days. The date shown on each result reflects the most recent data available and isn’t real-time.

User-level results are capped

Queries that list individual users (top spenders, inactive seats, least active users) return up to 20 users at a time.


Export and share results

When Claude returns a chart, hover over it and click to download it. You can share the exported file with stakeholders who don't have access to the analytics dashboard.


Limitations

  • Analytics questions only. Analytics chat is scoped to your organization’s usage data. If you ask an unrelated question, Claude will suggest starting a regular conversation instead. Web search, file uploads, and connectors aren't available here.

  • Your organization only. Results are always scoped to the organization you’re signed into. Cross-organization comparisons aren’t available.


Tips

  • Start with a suggested prompt. The chips below the input show common starting points. Selecting one is the fastest way to see what's available, and you can refine from there.

  • Ask follow-ups instead of starting over. After any chart, "now compare that to last month" or "show me just Claude Code" will refine the result in place.

  • Be specific about dates. "Last 30 days" is the default; say "for March" or "year to date" to change the window.


Troubleshooting

A query times out or shows raw data instead of a chart

Queries can take up to two minutes for large organizations. If one repeatedly fails, try a shorter date range, or contact support and include a screenshot of the result.

Data looks out of date

Check the date shown on the result. The underlying data typically lags by one to two days. If it’s more than two days behind, contact Support.

The Analytics Chat tab is missing

Confirm your organization is on the Enterprise plan and that your account has access to the analytics dashboard. If you’re an admin and still don’t see it, contact your Anthropic account team.

Did this answer your question?