Skip to main content

How Claude suggests connected apps

When you connect an app like Spotify or Instacart to Claude, you don’t have to ask for it by name every time. Claude can bring up a connected app on its own when it fits what you’re doing. This article covers when that happens, how Claude picks between apps, and how you stay in control.

Connected apps are available on Claude, Claude Desktop, and Claude for iOS/Android. Installing an app on mobile is currently in beta.


When Claude suggests an app

Claude pays attention to what you’re asking about in the conversation. When a connected app matches that context, Claude suggests it in the thread without you having to name it.

For example, if you’ve connected AllTrails and ask about a weekend hike, Claude can pull up trails nearby. If you’ve connected Instacart and ask for help putting together a dinner, Claude can start building a cart.

Claude also uses context you’ve shared in earlier conversations—through memory—to make the suggestion more relevant. If you’ve told Claude you have a dog, a trail search can filter for dog-friendly options by default.

Stay in control

Before Claude books, buys, or reserves something on your behalf, it checks with you first. For connected apps with a booking or purchase flow, you confirm the details before anything is finalized. Claude doesn’t transact on its own.

Connecting an app gives Claude access on your behalf. Your data from that app isn’t used to train Claude’s models, and the connected app can’t see your other conversations. You can disconnect at any time.

When more than one app could help

Sometimes more than one of your connected apps can handle what you’re asking for. If you have both Booking.com and TripAdvisor connected and ask for help planning a trip, Claude shows both and lets you pick. Claude doesn’t silently default to one over the other; you choose which app to use, and Claude proceeds from there.

No paid placements

Claude doesn’t take payment to recommend any connected app. There are no sponsored rankings, no paid placements, and no advertising. When Claude brings up an app, it’s because the app matches what you’re asking for.

When more than one app could help, the order you see them in reflects what’s likely useful to you, not partnership arrangements.


Turn off suggestions or disconnect an app

You control which of your connected apps Claude can bring into a conversation.

Disable an app for one conversation: Click the “+” in the lower left of the chat, hover over Connectors, and toggle the app off. Claude won’t use it for that conversation.

Disconnect an app entirely: Go to Customize > Connectors, find the app, and disconnect it. Claude stops accessing it immediately.

For more on managing connected apps, see Use connectors to extend Claude’s capabilities.

Did this answer your question?