Skip to main content

Claude Enterprise consumption guide

Claude Enterprise gives your organization access to powerful AI across chat, Claude Code, Claude Cowork, Claude Design, and Claude in the tools your teams already use, including Microsoft 365, Chrome, and Slack. With that access comes the responsibility of managing consumption effectively—ensuring your team gets maximum value while keeping usage predictable and within budget.

This guide walks Enterprise admins through the key levers available to control and optimize token consumption: setting spend caps, configuring role-based access controls, educating users, choosing the right model and effort level for the right task, and measuring what your spend produces.


Why consumption management matters

Claude Enterprise is priced on a per-seat, usage-based model. Your org's consumption pool is shared across all users, and some surfaces—particularly Claude Code and Cowork—consume tokens at a significantly higher rate than standard chat.

Admins who proactively configure spend limits and educate users can reduce waste and ensure that high-value use cases get the capacity they need.


Understanding token intensity across surfaces

Surface

Token intensity and what drives it

Core Chat

Lower intensity. Standard back-and-forth conversation, summarization, drafting, and Q&A. Token usage scales with message length and conversation history.

Claude Code

Higher intensity. Each coding session includes system prompts, file context, tool calls, and multi-turn reasoning—more tokens per session than chat.

Claude Cowork

Higher intensity. Agentic workflows, multi-step task execution, and Skills generate significant intermediate token usage that may not be visible to end users.

Other surfaces also draw on your organization's usage and appear as separate products in Analytics, the spend export, and the Analytics API: (a) Claude for M365 (Excel, PowerPoint, Word, Outlook add-ins), subject to the same org, group, and per-user spend limits and model restrictions; (b) Claude Design (beta), which bills from your organization's consumption at standard API rates with org, group, and per-user limits applying; (c) Claude in Chrome, whose side panel runs as a Claude Cowork session, so multi-step browsing tasks consume like other Cowork agentic work (manage under Organization settings > Cowork); (d) Claude Tag (Claude in Slack, beta), whose channel work bills to the organization's usage balance rather than to individual seats, so per-user and group limits don't cap it; set the Claude Tag spend limit (and optional per-channel limits) at claude.ai/admin-settings/usage/claude-tag. DMs with Claude Tag bill to the sender's own seat.

Admin tip: Set expectations with your team

Users running Claude Code or Cowork workflows may not realize how token-intensive their sessions are. A single Cowork task or Claude Code debug session can consume many more tokens than chat. Include this context in any user onboarding you send.


Role-based access controls

Role-based access controls (RBAC) let you group users and manage their access to Claude surfaces and consumption budgets as a unit rather than individual by individual. This is the most scalable way to govern usage in larger organizations.

How to structure groups

Think about groups in terms of job function and use case, not organizational hierarchy. A few principles:

  • Create groups that map to distinct usage patterns, not org chart boxes. "Engineering" and "Sales" are more useful than "North America" and "EMEA" for consumption management. Functional groups also make smart reports more useful, since reports scoped to a team produce findings specific enough to act on.

  • Limit group proliferation. More than 8–10 groups becomes hard to manage. Start with 4–6 and split only if usage patterns clearly diverge.

  • Use groups to gate access to high-intensity surfaces. For example: only members of the "Engineering" group can access Claude Code; other users see Chat and Cowork only. Access is granted by the custom roles you assign to each group, and it only takes effect for members whose organization role is set to Custom. Members left on the built-in User role keep everything enabled org-wide. Groups can be created manually or synced from your identity provider. See Set up role-based permissions on Enterprise plans.

  • Assign group-level spend caps as a starting point, then override at the user level for outliers (e.g., a non-technical PM who needs Claude Code for a specific project).

Group spend management

Once groups are configured:

  • Review group consumption weekly during initial rollout, monthly thereafter.

  • When a group consistently approaches its limit (see Time at limit on the Usage page), investigate before automatically raising it. A smart report scoped to that group shows what the spend is producing, or you can send that group a short survey to ask directly. The right response might be a lower effort cap or clearer model guidance. If the report shows high-value work, raise the limit, because members at their limit are often your top adopters.

  • Consider assigning a "group owner" in each department who is responsible for reviewing usage and fielding questions from their team. This distributes the admin burden and puts someone with business context in the loop. You don't need to make these people Owners or Admins: create a custom role that grants the Analytics (Can view) admin permission—and optionally Billing (Can view) so they can see the Usage page—and assign it to a small 'usage reviewers' group. Admin permissions only apply to members whose role is set to Custom, and Analytics view access is organization-wide rather than limited to their group.

  • To give a group owner a view of just their team, you can let them run smart reports scoped to their groups. See Let team members run smart reports for specific groups.

Governance tip: Surface access as a first gate

Before worrying about token-level limits, make sure the right people have access to the right surfaces. Giving everyone Claude Code and Cowork access on day one is the fastest way to generate unexpected consumption. Roll out higher-intensity surfaces in waves, starting with the teams most likely to use them productively.


Set spend limits

Spend limits are your primary tool for controlling consumption. Claude Enterprise lets admins set limits at three levels: the organization level, the group level (with RBAC), and the individual user level, plus optional pooled budgets that give a group one shared monthly amount. Our recommended approach is to start with RBAC group-level limits and per-user limits—these give you precise, targeted control without the risk of cutting off your entire org if a limit is hit.

Org-level spend limits

The org-level limit is available as a hard ceiling across all users and surfaces, but use it carefully: hitting it affects everyone simultaneously, which can be disruptive. Most admins find that managing consumption at the group and user level gives them better outcomes with less operational risk.

Group spend limit

Group spend limits let you assign a per-user monthly spend limit to an entire group, so every member of that group inherits the same limit without setting it individually. This is the most scalable way to manage consumption in mid-to-large orgs, and it's where admins should start.

Note the following precedence rules:

  • Individual limits always override group limits, regardless of which is higher.

  • If a user belongs to multiple groups with different limits, the Multi-group spend limit setting under Spending defaults controls whether the higher or lower limit applies. The seat-type default limit is included in this comparison.

  • Org-wide limits remain the hard ceiling.

  • No limit anywhere = no limit. If a member has no individual limit and none of their groups have a limit, their spend isn't capped.

How to configure: Organization settings → Usage → By group/tier. Set limits to either a specific dollar amount or "Unlimited."

Pooled group budgets

A group spend cap gives each member the same individual limit. A pooled budget gives the whole group one shared monthly amount that every member draws from. Use it when a team has a fixed budget but uneven usage across members.

Every request counts against both the member's own monthly limit and the group's pool. The member stops when their own limit runs out, or when every pooled budget they can use is used up. Usage can go slightly over a limit before it pauses. Set the per-member limit as a guardrail, not an equal share of the pool. When the pool runs out, usage pauses for group members with no other pooled budget left until an admin raises the pool or it resets the next month. Billing admins get email alerts at 50%, 75%, 95%, and 100% of the pool.

If a member belongs to more than one pooled group, the largest pool is used first. You can set a custom order under Pooled budget priority.

How to configure: Organization settings > Usage > Spend limits > By group/tier. Open the group's menu, select "Edit limit," and set a Monthly pooled budget. A Member monthly limit is optional. If the group doesn't have a spend limit yet, click the add button on the same tab and set the pooled budget when you add the group. Owners, Primary Owners, the Billing role, and custom roles with Billing (Can manage) can set pools. The Billing permission applies to the whole org, so anyone who can edit one group's pool can edit every group's pool. Pools aren't available through the Admin API yet. See Manage pooled group budgets on Enterprise plans.

User-level spend caps

User-level caps let you set consumption limits for individual accounts. These are essential for organizations where usage varies significantly across roles—a developer using Claude Code daily has very different needs than a marketer using chat for copywriting.

Best practices for user-level caps:

  • Define consumption tiers based on role type before rollout. A tiered structure—e.g., light, standard, power—makes it easier to assign and adjust caps consistently.

  • Start conservatively. It's easier to increase a cap based on a user's request than to walk back an overage conversation.

  • Give power users (engineers, data scientists, researchers) higher or uncapped individual limits, but offset this by ensuring they use the right Claude model for the right task.

  • Check Time at limit on the Usage page monthly to see how often members are reaching their limits. Also watch for users consuming very little, who may not be activated yet.


Model selection guidance

One of the most impactful things an admin can do is set clear guidance for users on which model to use for which tasks. Model choice has a direct and significant impact on spend.

Effort level is a second consumption lever. Users can choose how much thinking Claude applies to each response, and higher effort levels consume more tokens than lower ones. Encourage users to reserve Max effort for only the most demanding tasks and to use lower effort for routine tasks.

The right model for the right task

Model

Best for

Token intensity

Recommended use

Claude Fable

The hardest, open-ended work: deep research, complex analysis, and long-running agentic work

Very High

Our most advanced generally available model, for your hardest and highest-value work.

Claude Opus

Complex reasoning, research, writing, analysis, coding, and multi-step tasks

High

A strong default for most roles, and for complex, multi-step work

Claude Sonnet

Everyday tasks, writing, analysis, Q&A

Moderate

A fast option for lighter everyday tasks, or a default for groups doing high-volume, simpler work.

Claude Haiku

Simple lookups, summaries, fast responses

Low

High-volume, lightweight automation tasks

Set your organization's default model

Beyond guiding users toward the right model, you can set the model that new conversations start with for everyone in your org. This is one of the most direct consumption levers available—the default shapes what the majority of users run day to day.

You have two options:

  • Anthropic recommended — automatically updates as new models ship, so your org always starts on our current recommended model for each product with no manual upkeep. Today, that's Sonnet in chat and the unified Claude experience, and Opus in Claude Code and Claude Cowork.

  • Choose your own — sets a specific model as the org default and holds it there until you change it. Use this when you want to standardize on a known model for consumption predictability (for example, defaulting to Opus and giving Fable to the roles that do the hardest work).

This setting applies to new conversations in chat, Claude Cowork, the unified Claude experience, Claude Code (CLI 2.1.199 or later), and Claude for Microsoft 365. If the selected model isn't available in a product, Anthropic's recommended default is used. If you also pin a model for Claude Code through managed settings, that setting takes precedence for the CLI and IDE. See Set a default model for your organization.

Sticky defaults - always start with the default model and effort level. By default, the model picker is sticky: new conversations start on whatever model a member last used. To change that, turn on Always start with the default model and effort level in Organization settings > Models. Every new conversation then starts on the org's default model and default effort level. Members can still change both within a conversation.

Sticky defaults upgrade automatically. When a launch changes the default model, the sticky model moves to the new default, so no one is left on an older model. Roles that set their own default model have the same switch in the role editor. It works in chat, Claude Cowork, Claude Code, Claude for Microsoft 365, Claude Design, and Claude Science. See Set a default model for your organization.

You can also set defaults by role through Custom Roles. For example, you might make Claude Opus the org default and Claude Fable the default for your research and analysis roles. This builds on the RBAC groups you've already set up (see Role-based access controls above).

How to configure: Organization settings > Models for the org default. For role defaults, go to Organization settings > Roles > select a role > Models tab.

Manage model access for your organization

Beyond setting a default, you can restrict which models are available at all—a firmer lever than guidance alone. This works at two levels:

  • Organization level: each model is enabled or disabled for everyone, including Owners and Admins. Disabling a model here removes it from every picker org-wide.

  • Custom role level: for members on Custom roles, each role grants access to a subset of what's enabled at the org level. A role can't grant a model the org has disabled — the org setting is always the ceiling.

If a member belongs to multiple groups with different custom roles, access is additive — they get every model any of their roles grants (as long as it's enabled org-wide).

Capping effort level by role

Beyond restricting which models a role can use, you can cap the maximum effort level members on that role can select per model — a more granular version of the effort guidance already covered above. You can also set an effort cap for the whole organization, which is the highest level any role can allow. If a member has multiple roles, the highest effort cap across those roles wins.

You can also set a default effort level for a role's default model, so new conversations start at the level you choose, either Anthropic's recommended default or a specific level. The default can't be higher than the effort cap for that model. See Set a default model for your organization to learn more.

Where this applies

Model access and effort restrictions are enforced across most Claude products, including chat (web, desktop, mobile), Claude Cowork, and Claude Code (CLI 2.1.199 or later—earlier versions still show restricted options but requests using them are rejected). Claude in Chrome and Claude Security don't support this yet. For the current list of supported products, see Manage model access for your organization.

How to configure: Organization settings > Roles > select a role > Models tab. Set model access, an optional effort cap per model, an optional role-level default model, default effort level, and the Always start with the default model and effort level switch. To manage configuration across the org, go to Organization settings > Models. More details in Manage model access for your organization.

Admin configuration recommendations

  • If you have high-volume, low-complexity workflows (e.g., summarizing support tickets, generating first-draft emails), evaluate whether Haiku is a better fit—it can significantly reduce consumption for these use cases.

  • Periodically audit which models your users are actually selecting. If usage is far from your defaults, check whether your model guidance is landing.

What to tell your users about model choice

Sonnet is for everyday work. It's fast, highly capable, and is designed for well-scoped tasks—writing, analysis, and Q&A.

Opus is for the harder, more complex work, including coding and agentic tasks. Use it when you're working on a genuinely complex multi-step problem, or when quality matters more than speed.

When in doubt, start with your organization's default. The Anthropic recommended default is Sonnet in chat and the unified Claude experience, and Opus in Claude Code and Claude Cowork. You can always switch the model mid conversation if you need more depth.


Using organization instructions to shape user behavior

Organization instructions let admins inject standing guidance into every Claude conversation across your organization—effectively giving Claude a system prompt that reflects your team's norms, best practices, and guardrails. This is a high-leverage tool for shifting user behavior without adding friction, because the guidance shows up in-product at the moment of use rather than in documentation users have to go find.

A few ways you can use organization instructions to manage consumption and usage patterns:

  • Nudge-against token-intensive output formats. If you've noticed proliferation of a particular artifact type (e.g., HTML dashboards being shared in cross-functional threads where a simpler format would do), you can instruct Claude to confirm with the user before generating one. This adds a lightweight check without removing the capability entirely.

  • Point users to internal resources. Reference your team's wiki, best-practices docs, or usage guidelines directly in the preference. Claude will surface them when relevant—steering users toward the right internal context instead of reinventing it each time.

  • Reinforce model selection norms. Remind Claude (and by extension, users) which model is your default and which workflows need a different one. This complements user education without requiring everyone to internalize it up front.


Track usage and spend

Analytics page

The Analytics page within the user menu (claude.ai/analytics) is the fastest way to get a read on your org. It shows weekly active users, seat utilization, top connectors, total spend (MTD/QTD/YTD), spend by model, and a top-10 users-by-spend leaderboard. Product-specific views for chat, Claude Code, Cowork, and Claude Design break down activity for each surface. Learn more.

Skills analytics and per-skill ROI

Each skill represents a repeatable workflow—prepping a sales call, reviewing a contract—so its cost can be weighed directly against what that workflow is worth. The Skills view in Analytics shows users, cost per use, and total uses for every skill in your org, filterable by group ("what skills is my legal team using?") or product surface.

To run an ROI analysis:

  1. Export the skills table to CSV from the Skills view.

  2. Assign a value per run to each skill—a rough estimate of what the completed task is worth, such as the employee time it replaces (e.g., "prepping a sales call is worth ~$20 to us").

  3. Compute in your spreadsheet: (value per run − cost per use) × total uses gives the net value each skill has generated.

The calculation currently happens outside the product, but the CSV export makes it a quick spreadsheet exercise. Even rough estimates tell a compelling story: a call-prep skill costing $0.90 per run against $20 of value returns 20x on every use.

Spend report CSV export

If you need a one-off detailed breakdown, you can export a per-user, per-model spend report as a CSV from the Analytics page: in the spend section ("How much is Claude costing?") on the Overview tab, click "Export spend report" and choose MTD, last month, last 90 days, or a custom range up to 90 days back.

Spend by project (beta)

Eligible organizations can add project tags, such as a WBS code or client-matter number, to see spend by tag in Organization settings > Usage > Spend by project. Project tags only work inside projects, and not every Claude product is covered. Tag names and values are visible to all users in your organization, and amounts may not match your invoice. Learn more about tracking spend by cost code with project tags.

Analytics chat

Analytics chat lets you ask questions about your org's usage in plain language. Type a question—"show me daily spend for the last 30 days," "who are our top spenders," "what's our seat utilization rate"—and Claude returns a chart and a short written summary of what it found. You can follow up to refine, drill in, or pivot without starting over.

Use this when you have a specific question and don't want to navigate the dashboard, or when you're exploring trends and want fast back-and-forth. Results cover the last 30 days by default; specify a different range in your question if you need it. Data refreshes daily. Learn more.

Analytics API

For programmatic access, use the Claude Enterprise Analytics API. Pull a ranked list of users by tokens used or dollars spent, or look at usage and cost trends over time broken down by product, model, RBAC group, context window, region, or service tier (standard vs. fast). Grouping the cost report by RBAC group gives per-department spend for chargeback without exporting per-user rows. Each request is capped at 31 days wide, starting within the last 365 days, and no earlier than January 1, 2026.

Your Primary Owner can create a key with the read:analytics scope under Organization settings > API. Cost and usage data typically lands within about four hours (occasionally up to 24) and can be revised until seven days after the end of the month it belongs to. For final totals, wait until that window closes before you query a month. Engagement endpoints such as users, skills, plugins, and connectors update daily with roughly a one-day lag. Learn more and review the API reference guide.

Per-user skills, plugin, and connector usage

The Analytics API also breaks skill, plugin, and connector usage down per user. The skills, plugins, and connectors endpoints each support a group_by[]=user_id parameter, turning the org-wide totals you see in the dashboard into one row per user per skill (or plugin, or connector)—so you can see exactly who is running a given skill, how often, and which team members have actually invoked a plugin you rolled out. You can also group by RBAC group or product surface, or filter down to a single skill, plugin, or connector by name.

This is useful for the same per-skill ROI questions above, just broken down by individual user instead of exported to a spreadsheet—for example, confirming a plugin rollout actually landed with the team it was distributed to, rather than just checking that it was installed. Learn more in the API reference: skills, plugins, connectors.

Admin API

For organizations managing limits across many groups, the Admin API moves cost-control workflows into scripts — automating increase-request reviews, flagging members near their limits, and surfacing rapidly changing usage at scale. The API reads every member's effective limit and month-to-date spend and sets or clears per-user overrides. Group, seat-type, org-level limits, and pooled group budgets are still configured in Organization settings. The Admin API's user-management endpoints (currently in beta for Enterprise organizations) also let you create groups, add or remove members, and read your custom roles programmatically. See User management.

The Admin API can also list project tags (beta), add values to a tag's list, and set a project's tags. Learn more about tracking spend by cost code with project tags.

Spend-threshold alerts

Spend-threshold alerts notify admins at 75% and 90% of an org-level spend limit, giving you time to raise the cap before anyone is blocked mid-task. Pooled group budgets send their own alerts to billing admins at 50%, 75%, 95%, and 100% of the pool.

In-product surveys

The analytics above tell you how much your team uses Claude; surveys tell you what they're doing with it and what's getting in their way. From Analytics > Surveys, admins can send users a short survey that appears in Cowork or chat at a natural break in their work. Pick the audience by group, set a window, and review aggregated results in the console, including response rate, a breakdown by surface and group, and a feed of written answers, with a CSV export per survey. Learn more about creating surveys for your organization.

Time at limit (Usage page)

The Usage page in Organization settings > Usage opens with a view of how often members are reaching their spend limits. It shows time at limit per active seat this month, for all members and for your power users (the top 10% by spend), plotted against prior months with a forecast. It also calls out which group or limit type accounts for the most time at limit, so you know where to look first.

Use this view as your check on whether limits fit how people work. Rising time at limit means members are getting blocked mid-task. You can adjust limits from the same page: raise a default, or increase the limits of the members who reached them.

Smart reports

Analytics shows how much each team spends. Smart reports show what that spend is producing. Scope a report to a team, a date range, and the products you want to include. Claude reviews a sample of transcripts and breaks down spend, at list price, by workstream and output type.

For consumption management, focus on these sections:

  • Cost per session by type of output. See which kinds of work are expensive to produce, and whether that cost matches their value.

  • Most common frictions and Inefficiencies. Rework loops and sessions with no usable output are spend with no return. Repeated friction often points to a connector or setting you can turn on in minutes.

  • Recommendations. See the recurring workflows you can turn into skills. Packaging repeated work as a shared skill gets the whole team a consistent result faster. Once it's rolled out, track its cost and ROI in the Skills view.

  • Most expensive sessions. See where spend concentrates.

Smart reports are designed to help you understand adoption and plan investment, not to evaluate individual performance. For availability, setup, and how to create and share reports, see Get started with smart reports.

Surveys

You can run a short survey inside Claude to learn what people use Claude for, what it's worth to them, and where they're stuck. Then compare their answers with your spend data.

Surveys show up as a card between tasks in Claude Cowork, or after a reply in chat, and never interrupt a running task. You can send one to all members or to specific groups, pick Cowork, chat or both, and set start and end dates. Each user sees a survey only once. Results update while the survey is live: response rate, bar charts for multiple-choice questions, and a feed of written answers you can filter by group. You can also export them to CSV.

For consumption management, surveys are useful for:

  • Checking value behind high spend. When a group is often at its limit, ask what it's using Claude for before you raise or lower the cap.

  • Filling in your ROI numbers. Ask how much time Claude saves on key workflows, and use the answers as your value-per-run estimates in the Skills ROI analysis.

  • Finding friction. Ask where Claude isn't helping. Answers often point to a connector, skill, or model setting to change.

How to configure: Analytics > Surveys > New survey. Primary Owners, Owners, Admins, and custom roles with Analytics view access can create surveys and see results. Responses go to your org's admins, and Anthropic accesses them only as needed to run the service. Don't put regulated data such as PHI in responses. Responses aren't anonymous: the export includes each respondent's email. Surveys aren't available yet for organizations using customer-managed encryption keys (CMEK). See Create surveys for your organization.


End user education

Technology controls will get you most of the way, but user behavior drives the rest. A team that understands how consumption works will make better choices independently—and surface fewer edge cases for you to troubleshoot.

What to communicate to end users

When you onboard users, share the following:

How Claude is billed

  • Usage is measured in tokens. Long prompts and long conversations consume more tokens.

  • Claude Code and Cowork sessions are significantly more token-intensive than chat. A single long coding session can use many more tokens than a typical chat session.

  • Check your usage in settings by toggling to Settings → Usage.

How to choose a model

  • Sonnet handles most everyday tasks well. Use Opus for complex, multi-step work, such as coding.

  • Your org has a default model set for new conversations; you can still pick a different model. Choose it at the start of a task.

  • The model selector is visible in the interface—remind users to check it, especially if they're running complex tasks.

  • Unless your admin has turned on Always start with the default model, the model selector remembers your last choice, so check it before you start a task.

  • The effort level appears next to the model name. Higher effort means more thorough responses but higher token consumption, so match it to the task.

What happens when they hit a cap

  • Users are notified in-product as they approach their spend limit and, once they hit it, can click "Request more usage" to send an increase request to admins without leaving Claude. Tell users who their approver is and your expected turnaround.

  • Nothing they've already produced is lost. The request that's already in flight completes, but further requests are blocked, so a multi-step Claude Code or Claude Cowork task may pause before it finishes. They can pick the work back up as soon as an admin raises the limit, or when limits reset at 00:00 UTC on the 1st of the month.

  • If your group uses a pooled budget, usage can pause when the shared pool runs out, even if you haven't reached your own limit.

Resources to share with users

Did this answer your question?