Skip to main content

Find and join a Console organization

Organization discovery lets you find and join your company’s existing Console organization when you start the sign-up flow with a business email address. Instead of creating a personal account, you can request to join—or be added automatically—depending on your organization’s configuration.

Note: Organization discovery only applies to organization accounts on the Console, not individual accounts, and must be enabled by an Admin before the capability is available. It’s unavailable for organizations that have single sign-on (SSO) enabled. If your organization uses SSO, your existing provisioning settings remain in effect.

Admin setup

Enable discoverability

Admins can manage organization discovery from the Security page.

To enable discoverability:

  1. Log in as an Admin.

  2. Go to the Security page.

  3. Your organization’s domains are listed at the top of the page.

  4. Find the domain you want people to search for and click the toggle under Discoverable.

  5. Find New member approval under User provisioning and choose either "Approve automatically" or "Require admin approval."

Configure allowed domains

Admins can specify which email domains are allowed to discover and join the organization by clicking “Add domain” under Domains on the Security page. The organization owner’s domain appears on the Domains list automatically. Admins can configure additional allowed domains by adding them to the list, verifying them, and toggling Discoverable on. Personal email domains (like Gmail) and .edu domains can’t be added to the list.

Choose an approval mode

Admins select how join requests are handled:

  • Approve automatically: People are added to the organization automatically when they ask to join. They can immediately access the workspaces and resources their role permits.

  • Require admin approval: An admin reviews and approves each join request individually. People aren’t added to the organization until an admin approves the request.


How to find and join an organization

When someone signs up for the Console with a business email address that matches a discoverable organization, they’ll see the option to join during the signup flow. They can choose to join or continue with a personal account.

  • If the organization uses “Approve automatically” to handle join requests, they’re added to the Console organization immediately.

  • If the organization uses “Require admin approval” for join requests, a request is sent to the admin for review. The requester can choose to continue with a personal account until the request is approved or denied.

If multiple organizations share the same email domain and are all discoverable, the requester sees all of them and can choose which one to join.


Other ways to join an organization

In addition to organization discovery, there are a few other ways to join a Console organization:

  • Email invitation: An Admin or existing member of the organization may send you an email invitation to join.

  • Admin invitation: An Admin can add you directly from the Members page (platform.claude.com/settings/members).


SSO and organization discovery

Organization discovery isn’t available for Console organizations with single sign-on enabled. If your organization uses SSO, the feature doesn’t apply—your existing provisioning settings (including any just-in-time provisioning) remain unchanged. To enable organization discovery, SSO must be turned off first.

Did this answer your question?