Skip to main content

Use the Claude Agent SDK with your Claude plan

Claude subscription plans are now eligible to receive a monthly Agent SDK credit. This credit covers Claude Agent SDK usage, the claude -p command, and third-party apps built on the Agent SDK. This article explains what the credit covers, how it works, and how to claim it.

Available on Pro, Max, Team, and Enterprise plans starting on June 15, 2026. Claude Platform accounts using an API key don’t receive a credit. Pay-as-you-go billing continues as before.

What’s changing

Starting June 15, 2026, Claude Agent SDK and claude -p usage no longer counts toward your Claude plan’s usage limits. Your subscription usage limits stay the same and stay reserved for interactive use of Claude Code, Claude Cowork, and Claude.

To support Agent SDK use, eligible Pro, Max, Team, and Enterprise plan users can claim a separate monthly credit. The credit applies only to Agent SDK usage and refreshes with your billing cycle.

Monthly credit by plan

Plan

Monthly credit

Pro

$20

Max 5x

$100

Max 20x

$200

Team (Standard seats)

$20

Team (Premium seats)

$100

Enterprise (usage-based)

$20

Enterprise (seat-based Premium seats*)

$200

*Members of seat-based Enterprise plans on Standard seats aren’t eligible to claim the Agent SDK monthly credit.


What the credit covers

The Agent SDK monthly credit applies to:

  • Claude Agent SDK usage in your own projects (Python or TypeScript)

  • The claude -p command in Claude Code (non-interactive mode)

  • The Claude Code GitHub Actions integration

  • Third-party apps that authenticate with your Claude subscription through the Agent SDK

The credit doesn’t apply to:

  • Interactive Claude Code in the terminal or IDE

  • Claude conversations on the web, desktop, or mobile apps

  • Claude Cowork

  • Other features that draw from usage credits


How the credit works

Per-user, not pooled. Credits belong to individual accounts. They can’t be shared or pooled across teammates.

Refreshes monthly. Your credit resets at the start of each billing cycle. Unused credits don't roll over to the next billing cycle.

One-time opt-in. You claim your credit through your Claude account once. After that, it refreshes automatically each cycle.

Drains first. Agent SDK usage draws from your monthly credit before any other source.

Past the credit, usage moves to usage credits. When your monthly credit runs out, additional Agent SDK usage flows to usage credits at standard API rates—but only if you've enabled usage credits. If usage credits aren't enabled, Agent SDK requests stop until your credit refreshes.


What stays the same

This change doesn’t affect:

  • Subscription usage limits. Your plan usage limits haven’t changed as part of this update.

  • Interactive Claude Code. Using Claude Code in the terminal or your IDE continues to use your subscription usage limits exactly as before.

  • Claude conversations. Web, desktop, and mobile chat continue to use subscription usage limits.

  • API key users. If you use the Agent SDK with an API key from the Claude Platform, nothing changes. Pay-as-you-go billing continues, and you don’t receive an Agent SDK monthly credit.


For Team and Enterprise admins

If you administer a Team or Enterprise account, here’s what to know:

Credits are per-user. Each eligible user on your team claims their own credit. Credits can’t be pooled, transferred, or shared across the organization.

Production automation at scale. The Agent SDK monthly credit is sized for individual experimentation and automation. Teams running shared production automation should use Claude Platform with an API key for predictable pay-as-you-go billing.

What you need to do. Nothing right now. Eligible users on your team will receive an email with details and instructions to claim their credit before June 15, 2026.

Did this answer your question?