Skip to main content

Get started with Claude Compliance API integrations

Security and compliance platforms have built integrations on top of the Claude Compliance API, so your team can monitor Claude activity within the tools you already use. Integrations are available from security and compliance providers across the categories enterprises rely on, spanning DLP, SASE, data security, SIEM and security operations, identity, eDiscovery, AI security posture management, and AI observability and telemetry infrastructure.

This article lists available Compliance API integrations with a link to their setup documentation. If you're a security, compliance, or IT platform that has built a Compliance API integration, apply here to join the program.

The Claude Compliance API is available to Claude Enterprise plans and Claude Platform customers.

What data you can access

The Compliance API provides access to different data depending on the product:

  • Claude Enterprise:

    • Conversation content including chats, uploaded files, and projects

    • Session content from Cowork (via Claude, Claude Desktop, and Claude Mobile) and Claude Code (via CLI and Claude Desktop). Includes prompts and responses, tool calls content, and skills and artifacts content captured as transcript text.

    • Session content from the Claude for Microsoft 365 add-ins (Excel, Word, PowerPoint, and Outlook) and Claude Science, in beta. Includes prompts and responses, plus drafted emails, formulas, and document text from the Microsoft 365 add-ins.

    • Activity feed events covering user logins, admin actions, and configuration changes

  • Claude Platform:

    • Activity feed events, including admin and system events (such as member and workspace changes, API key creation, and account settings) and resource events (such as file creation, downloads, and skill changes)

    • Note: Conversation content (prompts and model responses) is not available through the Compliance API for the Claude Platform.

How to set up an integration

For Claude Enterprise customers, using an integration is straightforward:

  1. Ask your organization's Primary Owner to enable the Compliance API (only the Primary Owner can do this), then create an access key—Owners can create keys limited to their own organization. Learn how to access the Compliance API.

  2. Connect your instance to a supported security platform. Setup guides are available in the Available integrations section.

Claude activity will flow into the same dashboards and workflows your team uses for every other application.

Important: For Claude Enterprise organizations, only your organization's Primary Owner can enable the Compliance API, from Organization settings > API. You can create a key on the same page by clicking "+Create key" under Keys: the Primary Owner can create a key covering every linked organization, and Owners can create keys limited to their own organization. Owners see this page but not the Compliance API toggle—only the Primary Owner can turn the API on or off. Admins don't see the page at all. If your organization is linked to a parent organization, the parent organization's Primary Owner enables it and the setting applies to every linked organization.

For Claude Platform, contact your Anthropic sales team. Review Compliance API documentation on Claude API Docs.

Available integrations

  • Above Security: Above Security brings enterprise Claude activity - claude.ai chats and Claude Code, Cowork, and remote Cowork sessions - into its AI-powered insider risk platform via the Claude Compliance API. Read-only and privacy-preserving, it gives security teams evidence-grounded, automated investigations of how people use Claude across the organization. To set up this integration, see the Above Security setup guide.

  • Air: Air utilizes the Claude Compliance API as a core part of its agentic security platform, giving security teams unified posture management, real-time runtime protection, and supply-chain governance across all of their endpoint, cloud, and SaaS agents from a single control plane. To set up this integration, see the Air setup guide.

  • Airia: Airia's integration with the Compliance API gives security and risk teams policy enforcement, automated compliance reporting, and continuous audit trails across Claude usage, so enterprises can detect risky behavior, enforce governance policies, and demonstrate regulatory compliance with confidence. To set up this integration, see the Airia setup guide.

  • aizome: aizome discovers and inventories how Claude is used across your organization—users, agents, projects, skills, MCP servers, and connectors—surfacing governance risks, producing audit reports, and deciding which agents to onboard into an identity-aware control plane with scoped permissions, just-in-time access, and full auditability. Learn more about aizome's integration with the Claude Compliance API.

  • Akeyless Security: Akeyless gives Claude agents secretless, just-in-time access to the systems they act on—databases, cloud services, and SaaS APIs—removing standing credentials and ensuring each agent performs only its permitted task, with a full audit trail of every action. To set up this integration, see the Akeyless Security setup guide.

  • Akto: Akto's Claude Compliance API integration gives security teams visibility into Claude Enterprise chats, files, connectors, and projects across AI agents, MCP servers, and human users—detecting prompt injection, sensitive-data exposure, and policy violations. To set up this integration, see the Akto setup guide.

  • Alignmt AI: Alignmt AI transforms Compliance API activity into a risk-scored inventory of every AI resource, surfacing autonomous automations, write-capable connectors, and sensitive-data exposure, with provenance on every fact and human attestation for what evidence can't resolve. Learn more about Alignmt AI's integration with the Claude Compliance API.

  • Apiiro: Apiiro uses the Compliance API activity feed to give security teams visibility into the AI coding agents, MCP servers, skills, and plugins active across their organization, correlating that activity with Apiiro's software supply chain risk model to surface unsafe or unauthorized components. Learn more about Apiiro’s integration with the Claude Compliance API.

  • Artemis Security: Artemis ingests Claude Compliance API data to detect and investigate malicious behavior, correlating Claude activity with the rest of the environment for machine-speed detection and response. To set up this integration, see the Artemis setup guide.

  • Axonius: Axonius brings Claude Enterprise into the Axonius Asset Cloud, reconciling directory and access artifacts against every other asset and exposure in your stack. Decision-grade asset intelligence surfaces coverage gaps, drift, and identity risk across the environment, mapped to the assets and owners behind them. To set up this integration, see the Axonius setup guide.

  • Bay: Bay secures AI agents in the enterprise—providing real-time visibility and enforcement for Claude across all endpoints, containers, and browsers. To set up this integration, see the Bay setup guide.

  • Beacon Security: Beacon is the platform for AI-native SecOps, serving as the data and context layer for security teams. Its Claude connector ingests Claude Enterprise activity and compliance data, normalizes and enriches it, and makes it available to security agents, SIEMs, data lakes, and compliance archives. Learn more about Beacon's integration with the Claude Compliance API.

  • BigID: BigID secures Claude usage by giving security teams visibility into every file shared with Claude, pinpointing exactly which sensitive attributes are present the moment a risky file is uploaded. Learn more about BigID's integration with the Claude Compliance API.

  • Bloom Security: Bloom is the endpoint security platform for the AI-native era, giving security teams visibility and governance over every AI tool, plugin, and MCP server across their organization. The Claude Compliance API integration deepens that coverage—into every session, file, and configuration change across every user—so security teams can enable Claude at scale without losing control. To set up this integration, see the Bloom Security setup guide.

  • Bluebear Security: Bluebear uses the Compliance API to continuously check a Claude Enterprise organization's security settings—including SSO enforcement, trusted devices, permission bypass, network egress, data retention, and connector auto-approval—against a secure baseline, opening an incident with remediation steps when a control drifts and tying Claude activity to what AI coding agents executed on developer machines. To set up this integration, see the Bluebear Security setup guide.

  • Bold Security: Prevent sensitive data from being misused by users or AI agents with real-time protection directly on the endpoint. To set up this integration, see the Bold Security setup guide.

  • Brava Security: Brava ingests the Claude activity feed via the Compliance API and turns it into fully-leveraged security telemetry—routed into your existing SIEM, data lake, and archive, and searchable for investigation—so one feed powers monitoring, insider risk, retention, and governance with no custom collectors. To set up this integration, see the Brava Security setup guide.

  • C1.ai: C1.ai integrates with the Claude Compliance API to bring usage-informed access reviews, dormant-account detection, and automated lifecycle workflows to Claude Enterprise and Claude Platform—extending the same identity governance customers already run across the rest of their stack. To set up this integration, see the C1.ai setup guide.

  • Capsule Security: Capsule connects to the Claude Compliance API to turn your organization's members, conversations, and activity into an auditable AI inventory, giving security and compliance teams continuous visibility, data-leakage detection, rogue-agent detection, and audit-ready governance over Claude usage. To set up this integration, see the Capsule Security setup guide.

  • Cato Networks: Cato AI Security integrates with the Compliance API to secure, govern, and audit all Claude interactions, enforcing real-time policies, preventing data leakage, and maintaining comprehensive compliance visibility. To set up this integration, see the Cato Networks setup guide.

  • Check Point: Check Point's Workforce AI Security integration with the Claude Compliance API gives enterprises audit-grade visibility into Claude usage across surfaces and organization-level MCP servers—per-user and per-surface usage analytics plus content-level exposure analysis across chats and uploaded files, flagging PII, credentials, and regulated data for existing security workflows. To set up this integration, see the Check Point setup guide.

  • CloudEagle.ai: CloudEagle.ai integrates with the Compliance API to give IT and security teams first-party visibility into who uses Claude and whether their access is current, pairing activity data with usage and spend analytics and automated provisioning and deprovisioning—so Claude is governed alongside every other SaaS and AI tool. To set up this integration, see the CloudEagle.ai setup guide.

  • Cloudflare: Cloudflare’s CASB integration provides security teams agentless visibility into posture, data, and compliance risks across their organization’s use of Claude. To set up this integration, see the Cloudflare setup guide.

  • Clover Security: Clover uses the Compliance API to give security teams organization-wide visibility into Claude Code usage—who's building with Claude Code, how much is already protected by Clover, and where the gaps are—then extends Clover's security controls to every developer. Learn more about Clover Security's integration with the Claude Compliance API.

  • Concentric AI: Concentric AI Semantic DLP gives organizations visibility into the AI tools employees use, including shadow AI. Through its integration with the Compliance API, it captures every prompt, response, and attachment—including historical activity across Claude's browser and desktop apps—to strengthen governance, accelerate investigations, and demonstrate compliance. Learn more about Concentric AI's integration with the Claude Compliance API.

  • Cribl: The Claude Compliance API lets you ingest audit activity from Claude Enterprise and Claude Platform into Cribl Stream over HTTPS as a first‑class telemetry stream. It pulls user activities including authentication, chat interactions, file uploads, and administrative actions so you can normalize, enrich, mask, and route that data alongside the rest of your observability and security pipelines. To set up this integration, see the Cribl setup guide.

  • CrowdStrike: CrowdStrike built an integration with the Claude Compliance API that brings Claude activity into the Falcon platform, delivering real-time visibility, detection, and automated response through Falcon Next-Gen SIEM and CrowdStrike’s Agentic SOAR. It will further extend protection with Falcon AIDR and Falcon Shield to continuously detect, govern, and secure AI usage at scale. To set up this integration, see the CrowdStrike setup guide.

  • Cyberhaven: Cyberhaven integrates with the Compliance API to give enterprise security teams visibility into the data their employees share with Claude, applying Cyberhaven's data classification engine to chats, files, and projects so customers can adopt Claude confidently while meeting their security and compliance requirements. To set up this integration, see the Cyberhaven setup guide.

  • Cyera: Cyera integrates with Claude Enterprise through the Claude Compliance API, giving security teams comprehensive visibility into conversations, files, and user activity across the platform. Every interaction is analyzed through OmniDLP and enriched with Cyera’s 95%-precision data classification and risk scoring, helping teams identify sensitive data exposure, detect risky or unsanctioned behavior, and maintain audit-ready oversight from day one. Deployment takes just minutes. Learn more about the integration and contact your Cyera Sales Rep to get started.

  • Dash Security: Dash Security provides real-time, intent-aware monitoring and policy enforcement over Claude Enterprise conversations, detecting sensitive-data exposure, prompt injection, and risky behavior. By extracting conversational intent, Dash understands what users are actually doing with AI and distinguishes real threats from false positives and benign activity. To set up this integration, see the Dash Security setup guide.

  • Datadog: Datadog’s Claude Compliance ingests audit logs from the Claude Platform into Datadog, giving security teams visibility into admin activity, API key lifecycle events, and authentication events across their Claude organization for SIEM and compliance use cases. To set up this integration, see the Datadog setup guide.

  • Daylight Security: Monitor Claude usage in an organization for security investigations and compliance purposes. To set up this integration, see the Daylight Security setup guide.

  • Elastic: Collect Claude audit and usage activity to detect security risks, support compliance requirements, and investigate AI-related incidents. To set up this integration, see the Elastic setup guide.

  • Endor Labs: Endor Labs AI Governance uses the Compliance API to pull Claude Enterprise users, roles, and groups, attributing Claude Code activity to real developer identities so security teams can apply role- and group-aware guardrails across their AI coding agents. To set up this integration, see the Endor Labs setup guide.

  • Eon: Eon provides AI governance for Claude through automated data classification and natural-language security queries, helping enterprises maintain visibility and control over sensitive data shared with AI tools. Learn more about Eon's integration with the Claude Compliance API.

  • eSentire: eSentire Atlas integrates with the Compliance API to deliver 24/7 managed detection and response for Claude usage. eSentire ingests activity events and conversation content, correlates them with endpoint, identity, and cloud telemetry, and investigates and responds to threats and policy violations on customers' behalf. Learn more about eSentire's integration with the Claude Compliance API.

  • Evoke Security: Evoke Security provides runtime threat detection and response for AI agents, covering Claude Code and Cowork. Its Compliance API integration extends that coverage to the Claude Enterprise conversation layer, joining chats, files, projects, and activity events with endpoint telemetry in Evoke's detection and response platform. To set up this integration, see the Evoke Security setup guide.

  • Exaforce: Exaforce ingests Claude Compliance API activity, chat, and file data into the Exaforce Agentic SOC Platform, giving security teams a governed, SOC-ready view of Claude usage to monitor, detect, and investigate risky activity alongside their broader security signals. To set up this integration, see the Exaforce setup guide.

  • ForceAI Security: ForceAI PineSMITH integrates with the Anthropic Claude Compliance API to provide enterprise visibility into Claude activity, users, chats, files, projects, governance events, and audit-ready compliance data. To set up this integration, see the ForceAI Security setup guide.

  • Forcepoint: Forcepoint's solution to securely enable AI now extends to Claude Enterprise via the Claude Compliance API, ingesting every conversation, file upload, generated content and user activity into a unified AI governance dashboard. Security teams can apply existing DLP and DSPM policies across all Claude interactions, detecting sensitive data exposures, enforcing compliance, and maintaining a complete audit trail, with historical activity backfilled the moment the connector is deployed. To set up this integration, see the Forcepoint setup guide.

  • Forever: Forever uses the Compliance API to bring Claude Enterprise conversations and activity logs into its record of agent activity, giving security teams visibility into what Claude agents and chats are doing so they can apply their security standards and investigate risky actions. Learn more about Forever's integration with the Claude Compliance API.

  • Fortinet: The Fortinet data security posture management integration with the Claude Compliance API enables organizations to monitor and analyze user interactions within Claude Enterprise, including prompts and uploaded files, to detect potential exposure of sensitive data such as PII, PHI, CHD, and authentication data. The integration provides visibility, alerting, and auditability for AI usage, helping security teams strengthen governance, compliance, and data protection across enterprise AI workflows. To set up this integration, see the Fortinet setup guide.

  • Geordie AI: Geordie, the agentic security and governance platform, extends its existing coverage of the Claude suite, including Claude Code and Claude Cowork, across the full Claude Enterprise deployment surface through the Claude Compliance API. Together, this gives security and compliance teams a single, coherent view of every Claude use case and activity across the enterprise, with the visibility and controls to govern it. To set up this integration, see the Geordie AI setup guide.

  • Global Relay: Global Relay uses the Compliance API to capture Claude Enterprise conversations, files, artifacts, and projects in a compliant archive, supporting eDiscovery, supervision, and retention requirements under regulations such as SEC Rule 17a-4 and FINRA rules. To set up this integration, see the Global Relay setup guide.

  • Glow: Glow ingests the Compliance API activity feed to complete its picture of AI adoption and security posture across an organization's Claude workspace, enabling consistent governance and security controls across every form of Claude adoption, from individual users to managed deployments and agentic integrations. To set up this integration, see the Glow setup guide.

  • Grip Security: Grip integrates with the Anthropic Compliance API to deliver SSPM checks, remediation, and AI agent visibility for Claude. To set up this integration, see the Grip Security setup guide.

  • Hadrius: Hadrius is the agentic compliance infrastructure for SEC- and FINRA-regulated firms. Its Claude integration captures conversations and activity into a compliant books-and-records archive with automated surveillance, so advisers and broker-dealers can adopt Claude while meeting their recordkeeping and supervision obligations. To set up this integration, see the Hadrius setup guide.

  • Harmonic Security: Harmonic Security uses the Anthropic Compliance API to govern Claude use across every surface (Desktop, Web, Mobile, Claude Code, Cowork), classifying every interaction with proprietary detection models to surface sensitive-data exposure, prompt injection, and AI usage and adoption insights broken down by team, department, and location. To set up this integration, see the Harmonic Security setup guide.

  • IBM Guardium: IBM Guardium helps organizations monitor data access and usage by agentic AI systems and help ensure autonomous activities remain within approved security boundaries. With ready-to-use templates, customizable policies, continuous audit workflows, and compliance reporting aligned to frameworks such as EU AI Act, AIDA, PCI, SOX, HIPAA, GDPR, and CPRA, Guardium helps security and compliance teams confidently demonstrate oversight of AI-driven activity. Learn more about IBM Guardium.

  • Island: Island's Claude Compliance API integration gives security and compliance teams visibility into every Claude session—user-driven or autonomous—covering conversation topics, tool/model/skill usage, and continuously enriched detection of sensitive-data exposure and policy violations for posture assessment and anomaly detection. Learn more about Island's integration with the Claude Compliance API.

  • Kapalins: Kapalins uses the Compliance API to bring Claude Enterprise activity into one timeline with every other AI tool an organization uses, attributing each event to a user and evaluating it with the same policy engine and detection rules to raise incidents backed by an evidence chain. To set up this integration, see the Kapalins setup guide.

  • KnowBe4: KnowBe4 Agent Risk Manager uses the Compliance API to inventory AI agents and Claude usage, map activity back to its human, system, or agent source, and detect risks such as prompt injection, sensitive information disclosure, excessive agency, and unbounded consumption—with no on-device software to deploy. Note on availability: General availability is planned for November 2026. To set up this integration, see the KnowBe4 setup guide.

  • Lasso Security: Lasso integrates with the Compliance API to give security teams centralized visibility into Claude activity—who is using Claude, what they are doing, and which MCP servers and skills they invoke—classifying each interaction against customer-defined policies with a full audit trail for compliance. To set up this integration, see the Lasso Security setup guide.

  • Linx Security: Linx integrates with the Claude Compliance API to govern access across human, non-human, and agent identities in Claude—delivering visibility, risk detection, access reviews, and least-privilege enforcement. To set up this integration, see the Linx Security setup guide.

  • Lumia Security: Lumia Security uses the Compliance API to analyze Claude Enterprise conversations, files, and session transcripts against organization-specific policies written in natural language, detecting sensitive-data exposure, risky behavior, and policy violations to support security investigations and compliance oversight. Learn more about Lumia Security's integration with the Claude Compliance API.

    • Note on availability: This integration is available in beta, with general availability planned for December 2026.

  • Microsoft Purview: Purview's integration with the Claude Compliance API extends Purview's enterprise security and compliance coverage by surfacing insights from Claude activity feed and chat conversations, enabling scenarios within Purview Data Security Posture Management and Audit. It provides centralized visibility of activities across Claude Enterprise and Claude Platform, allowing organizations to understand how data is accessed and used across their Claude systems. Surfacing this signal within Purview helps close a critical governance gap as enterprises rapidly adopt AI across multiple platforms. The same comprehensive visibility Purview provides for Copilot and the broader Microsoft AI ecosystem, is now available for Claude Enterprise users. To set up this integration, see the Microsoft Purview setup guide.

  • Mimecast: Mimecast's Governance, Compliance & Insights (GCI) platform now integrates with the Claude Compliance API to bring Claude Enterprise conversations into the same unified governance and compliance experience organizations already use for email and collaboration data, with no new interfaces or workflows required. To set up this integration, see the Mimecast setup guide.

  • Mind Security Inc: MIND integrates with the Compliance API to discover Claude usage across the organization, correlate it with user identities, and classify the data shared in chats and files, so security teams can detect data risk in Claude alongside SaaS, endpoint, and GenAI activity. Learn more about Mind Security Inc's integration with the Claude Compliance API.

  • Mint Security: Mint provides contextual runtime security for AI agents, using the Claude Compliance API to apply organization-specific visibility, context, and policy controls to how teams use Claude. To set up this integration, see the Mint Security setup guide.

  • Neo Security: Neo uses the Compliance API to bring Claude Enterprise conversation content and audit log events into its console, giving security teams a user-attributed view of how Claude, Claude Code, and Cowork are used alongside Neo's endpoint view of AI agents, MCP servers, and extensions. To set up this integration, see the Neo Security setup guide.

  • Netskope: Netskope's integration with the Claude Compliance API lets organizations connect Claude Enterprise directly into the enhanced AI security features of the Netskope One platform, delivering full asset, identity, and activity visibility, robust policy enforcement, advanced data security, and comprehensive security posture management, all within the workflows security and compliance teams already rely on. Note: Available in private preview. To set up this integration, see the Netskope setup guide.

  • Nightfall AI: Nightfall integrates with the Claude Compliance API to detect sensitive data (PII, PHI, PCI, secrets, source code) in Claude Enterprise chats and file uploads. Monitor-only, with admin alerts, end-user notifications, and an audit trail in the same workflow as other SaaS connectors. To set up this integration, see the Nightfall AI setup guide.

  • Noma Security: Noma's AI Detection and Response (AI-DR) integration with the Compliance API gives security teams continuous visibility into Claude Enterprise usage, detecting sensitive-data exposure, risky prompts, and policy violations with full behavioral context—so teams can say yes to Claude with governance in place. Learn more about Noma Security's integration with the Claude Compliance API.

  • Obsidian Security: Obsidian extracts posture and activity from the Compliance API and 200+ other applications. That data is normalized and used by enterprise customers for continuous governance, drift detection, and identifying and investigating potential threats. Learn more about Obsidian Security's integration with the Claude Compliance API.

  • Okta: Okta's integration with the Claude Compliance API brings Claude usage within Okta Identity Security Posture Management, allowing security and compliance teams to contextualize Claude user activity with signals from other identity platforms, SaaS tools, and cloud providers and surface identity blind spots from one unified view. This enables organizations to continuously assess identity risk posture, detect misconfigurations and risks—such as overprivileged users, dormant accounts, and unused admin keys—remediate issues by severity, and securely deploy AI at scale. Learn more about Okta's integration with the Claude Compliance API.

    • Note on availability: This offering will soon be available in beta to select customers using Okta Identity Security Posture Management alongside either Anthropic’s Claude Enterprise or Claude Platform.

  • Onyx Security: Onyx is the secure AI control plane that gives enterprises observability, security, and governance over AI agents across SaaS, cloud, endpoint, and code. This integration extends Onyx's guardrails and audit trail to Claude deployments—letting security teams monitor usage, enforce policies, prevent data exfiltration, and meet compliance requirements without slowing Claude adoption. To set up this integration, see the Onyx Security setup guide.

  • Opal Security: Opal uses the Compliance API to show security and IAM teams how their organization uses Claude—including MCP server connections and API keys—and to tighten what Claude agents can reach by adjusting entitlements in connected systems, before over-broad access becomes an incident. To set up this integration, see the Opal Security setup guide.

  • Opsin: AI risk and agent governance for Claude Enterprise: Opsin's Compliance API integration surfaces data oversharing, risky user behavior, and agent sprawl within 24 hours, using a context graph that connects identity, data, and model for root-cause remediation. To set up this integration, see the Opsin setup guide.

  • Orca Security: Orca Security extends its unified platform to Claude Enterprise, giving security teams complete visibility into Claude identities, access, AI workspaces, and the sensitive data within them—to surface risk, enforce least privilege, and track compliance. To set up this integration, see the Orca Security setup guide.

  • Origin: Origin is endpoint observability for agentic AI: every AI agent on your fleet, what it did, and where your AI spend goes. The Compliance API adds Claude Enterprise usage from claude.ai and Claude Desktop, attributed to each user and folded into the same record as the agents Origin observes. To set up this integration, see the Origin setup guide.

  • Palo Alto Networks: The Claude Compliance API integration enables organizations to understand what data is being shared with Claude, detect sensitive content and policy violations, identify threats and anomalous behavior, and guide users toward safer AI usage. To set up this integration, see the Palo Alto Networks setup guide.

  • Pi Security: Pi Security uses the Compliance API to understand how engineering teams build with Claude - the tasks they delegate, the workflows they follow, and where security-relevant decisions happen - so its agentic application security guidance reflects real development practice and catches risk earlier in the SDLC. Learn more about Pi Security’s integration with the Claude Compliance API.

  • Pluto Security: Pluto provides real-time visibility and enforcement across the Anthropic ecosystem—Claude Code, Cowork, and Office Agents. It monitors agent activity, detects risks like prompt injection and sensitive-data exposure, identifies malicious ecosystem components, and enforces policies on agent actions, MCPs, connectors, and tool usage. Learn more about Pluto Security's integration with the Claude Compliance API.

  • Proofpoint: Proofpoint’s integration with the Claude Compliance API brings security and governance together across AI interactions. Sensitive data in prompts, responses, and files is protected with DLP, AI-aware classifiers, and Insider Threat signals, while activity is captured and retained for eDiscovery, supervision, and compliance purposes. The result is comprehensive visibility, control, and retention for organizations leveraging Claude, consistent with the controls protecting the rest of their tech stack. To set up this integration, see the Proofpoint setup guide.

  • Radware: Radware Agentic AI Protection integrates with the Compliance API to inspect Claude Enterprise chat interactions for sensitive-data exposure, OWASP LLM and agentic AI violations, and other agentic security threats, helping security teams evaluate posture across agents and tools and prioritize risk. Learn more about Radware's integration with the Claude Compliance API.

  • Rapid7: Rapid7 Surface Command uses the Compliance API to bring Claude Enterprise organizations, users, roles, groups, and settings into its unified asset and identity inventory, correlating each Claude account with identity provider, endpoint, and cloud data so security teams can see who has access to Claude and where privileged access creates risk. To set up this integration, see the Rapid7 setup guide.

  • Reco: Reco monitors Claude Enterprise for AI security threats, posture risks, and identity anomalies. Using the Compliance API, it ingests activity logs and conversation data to detect MCP server abuse, permission escalations, and unauthorized access, surfacing violations mapped to MITRE ATT&CK, OWASP LLM Top 10, and more. Learn more about Reco's integration with the Claude Compliance API.

  • RelativityOne: RelativityOne enables legal, compliance, and security teams to collect Claude Enterprise data directly from the source via the Claude Compliance API. This includes conversation prompt and response data—such as chats, uploaded files, and projects. Collected data is automatically mapped, preserved, and processed into a reviewable format, including normalization into Relativity Short Message Format (RSMF). This ensures teams can quickly analyze conversational evidence with full context while maintaining the metadata and transparency required for defensibility. To set up this integration, see the RelativityOne setup guide.

  • ReliaQuest: The ReliaQuest GreyMatter platform now integrates with the Claude Compliance API, bringing Anthropic’s Claude Enterprise activity data into GreyMatter, giving security and IT teams visibility into activity logs to detect threats or unwanted behavior. To set up this integration, see the ReliaQuest setup guide.

  • Reva.ai: Reva brings runtime authorization to Claude Code and Claude Enterprise agents, evaluating policy at the moment of action through pre-tool hooks and Inference Hooks, and checking each request against the agent's purpose and normal patterns to catch drift and misuse that permission checks alone miss. Learn more about Reva.ai's integration with the Claude Compliance API.

  • Rubrik: Rubrik Agent Cloud integrates with the Claude Compliance API to help organizations control how Claude is used at work. Teams can see who is using Claude, review activity when needed, flag risky behavior, and use Rubrik SAGE to create natural-language policies that route alerts to their security tools. To set up this integration, see the Rubrik setup guide.

  • Safeguard: Safeguard integrates with the Claude Compliance API to monitor Claude usage as part of AI-native software supply chain security—surfacing vulnerabilities and risks with AI-driven remediation across the lifecycle. To set up this integration, see the Safeguard setup guide.

  • SailPoint: The SailPoint Claude Compliance API integration streamlines identity and access management by aggregating Organizational users, groups, and roles. To set up this integration, see the SailPoint setup guide.

  • Salt Security: Salt Security's Claude Compliance API integration gives security teams a continuous, authoritative inventory of every MCP server connected to Claude Enterprise—tracking added, removed, and active servers through a single read-only scope that never touches prompts or conversation content. To set up this integration, see the Salt Security setup guide.

  • Saviynt: The Saviynt Claude Compliance API integration streamlines identity governance for Claude Enterprise by aggregating users, groups, and roles to enable centralized visibility, automated access certifications, and seamless lifecycle management. To set up this integration, see the Saviynt setup guide.

  • SentinelOne: Give security teams visibility and control to adopt Claude across the enterprise with SentinelOne's Anthropic Compliance API integration. Prompt Security scans every prompt and response against your policies, flagging violations in real time. Singularity AI SIEM correlates Claude activity across your security telemetry to accelerate investigation, detection, and response. Learn more about SentinelOne's integration with the Claude Compliance API.

  • Sentra: Discover sensitive data across projects, chats, prompts, and files, identify data exposure risks, and extend data security and compliance controls to your AI environments. To set up this integration, see the Sentra setup guide.

  • Shield: Shield uses the Compliance API to capture Claude Enterprise chats, files, projects, and artifacts into compliant long-term storage, surveilled with behavioral analytics and NLP-based risk detection—giving regulated financial institutions an examination-ready recordkeeping and eDiscovery layer for their Claude usage. To set up this integration, see the Shield setup guide.

  • Silverfort: Silverfort uses the Compliance API to map Claude identities and activity into its unified identity graph, helping security teams investigate access and surface risks such as dormant privileged users, incomplete offboarding, SSO bypass, public artifacts, exposed tunnel secrets, and ungoverned MCP servers. Learn more about Silverfort's integration with the Claude Compliance API.

  • Smarsh: Smarsh Capture helps organizations monitor and retain Claude Enterprise interactions, so you can adopt and govern AI with confidence and support compliance workflows. By connecting directly to the Claude Compliance API, you gain structured access to Claude conversations, consistent complete records, and support for audit and regulatory response. This enables company-wide Claude Enterprise adoption and governance while staying ahead of evolving regulations. To set up this integration, see the Smarsh setup guide.

  • Snyk: This new integration gives security and compliance teams a complete inventory of their Claude Enterprise environment including models, approved MCP servers, and tool-level permissions, in the platform they already use to govern the rest of the stack. To set up this integration, see the Snyk setup guide.

  • Sola Security: Sola connects to the Compliance API to bring Claude Enterprise activity, user access, and conversation data into Sola's AI-powered security platform, where security teams can query their Claude environment in plain language, correlate it with identity tools, and surface governance risks like overprivileged users and orphaned accounts. To set up this integration, see the Sola Security setup guide.

  • Splunk, a Cisco Company: Splunk ingests Claude Enterprise audit, usage, cost, and spend-limit data through the Compliance API and related Claude APIs, with CIM-normalized events, ready-made detections, and dashboards for security auditing, governance, and usage and spend analytics. To set up this integration, see the Splunk setup guide.

  • Strac: Strac helps enterprises safely adopt Claude by using the Compliance API to detect sensitive-data exposure, monitor usage, and generate audit-ready security insights. To set up this integration, see the Strac setup guide.

  • Straiker: Straiker provides real-time security for Claude Enterprise—detecting prompt injection, data exfiltration, and agentic misuse across Claude chat and Claude Code. Security teams get unified visibility, enforcement, and forensic investigation across all Claude surfaces in a single platform. Learn more about Straiker's integration with the Claude Compliance API.

  • Sumo Logic: Sumo Logic’s integration with the Claude Compliance API brings Claude Enterprise activity logs and Claude platform activity logs into the Sumo Logic Intelligence Operations Platform, so teams can transform AI governance into a transparent, enterprise-ready operation that reduces risk through real-time monitoring and automated detection, investigation, and response capabilities within Sumo Logic. To set up this integration, see the Sumo Logic setup guide.

  • Sun Security: Sun Security uses the Compliance API to discover and inventory the agents, MCP servers, skills, and plugins in use across Claude, Claude Code, and Cowork, enriching that activity with endpoint, SaaS, cloud, and identity context to surface sensitive-data exposure and risky agent behavior. To set up this integration, see the Sun Security setup guide.

  • Surf AI: Surf reads Claude usage from the Compliance API to detect unsanctioned MCP connections, tie each to an accountable owner, and drive remediation. Learn more about Surf AI's integration with the Claude Compliance API.

  • Sysdig: Sysdig detects suspicious Claude credential activity and correlates it with runtime and security events on the same machine, turning isolated API alerts into clear evidence of misuse and allowing security teams to respond to real threats with full context. To set up this integration, see the Sysdig setup guide.

  • Teleskope: Teleskope uses the Compliance API to scan Claude Enterprise conversations and files for sensitive data already present, helping security teams find and investigate exposure and enforce their data security policies. To set up this integration, see the Teleskope setup guide.

  • Tenable: The integration with the Claude Compliance API will leverage visibility into user interactions to detect malicious and suspicious activity. This capability allows organizations to safely adopt Claude Enterprise across the organization without losing visibility into how users engage with it. To set up this integration, see the Tenable setup guide.

  • Theta Lake: As enterprises deploy Claude across their workforce to unlock productivity and ROI at scale, AI interactions between AI and humans and AI agents are causing entirely new user behaviors and generating a new class of communications. Security, compliance, and legal teams need complete visibility into how Claude is being used. This integration empowers organizations to use Theta Lake’s Investigation, Analytics, and Regulatory Compliance capabilities, each of which received the tops scores in the Gartner® Critical Capabilities. To set up this integration, see the Theta Lake setup guide.

  • Token Security: Token Security integrates with Anthropic's Compliance API to discover, govern, and secure the non-human identities powering Claude usage, surfacing stale keys, ownership gaps, and agent activity within a unified NHI security platform. Learn more about Token Security's integration with the Claude Compliance API.

  • Torch Security: Torch brings Claude Enterprise under identity governance: it reads the Claude org directory and activity feed via the Compliance API, correlates every account to a real identity, and runs access reviews that flag out-of-band (non-SCIM) group grants, orphaned accounts, and dormant access—read-only, never touching conversation content. To set up this integration, see the Torch Security setup guide.

  • Trellix: The Trellix Claude Compliance API integration checks all chat content, artifacts, and responses against customer-defined privacy policies using their Data Security Engine and creates detection and audit events in Trellix Helix. This includes customer-specific patterns and policies that are defined for their endpoint, server, and collaboration software and applies it to Claude as well. To set up this integration, see the Trellix setup guide.

  • TrendAI: TrendAI's integration with the Claude Compliance API automatically collects and monitors Claude chat activity across your organization, scans for prompt injection, harmful content, and sensitive-data leakage, and correlates findings with your broader security signals through SIEM and XDR for investigation and audit-ready compliance and governance. To set up this integration, see the TrendAI setup guide.

  • Twine Security: Twine's AI digital employee, Alex, uses the Compliance API to bring identity governance to Claude Enterprise - mapping who has access, which roles, groups, and connectors they hold, and flagging risks such as accounts provisioned outside the identity provider, with remediation routed for human approval. To set up this integration, see the Twine Security setup guide.

  • Valence Security: Valence integrates with the Compliance API to give security teams visibility into how Claude Enterprise and Claude Platform are used, including users, agents, MCP servers, connectors, and tools. Valence correlates this activity with identities and configurations across the rest of the environment, helping teams detect risky behavior and remediate exposure. To set up this integration, see the Valence Security setup guide.

  • Vanta: Vanta uses the Compliance API to build an AI inventory from Claude Enterprise chats and Claude Code and Cowork sessions in its AI Governance product, so compliance teams can monitor Claude usage and produce audit-ready reports against their policies and controls. Note on availability: This integration is available in beta to select Vanta AI Governance customers using Claude Enterprise, with general availability planned for January 2027. To set up this integration, see the Vanta setup guide.

  • Varonis: The Compliance API integration deepens Varonis' support for Claude, enabling security and governance teams to monitor usage, investigate misuse across full sessions, and assess AI-related risk with data context. To set up this integration, see the Varonis setup guide.

  • Vega: Vega ingests your organization's Compliance API activity feed, normalizes it to a common security schema, and lets your team search, detect, alert, and investigate Claude audit events alongside the rest of their security telemetry. Learn more about Vega's integration with the Claude Compliance API.

  • Venice: Venice uses the Compliance API to discover Claude Enterprise users and correlate AI agents with their owners' identities, scoring each one's blast radius and flagging standing privilege so security teams can move it to just-in-time access. Learn more about Venice's integration with the Claude Compliance API.

  • Vero Security: Vero Security integrates with the Compliance API to provide security insights for enterprises, enabling full context for governance and policy enforcement so teams can monitor, manage, and safely scale Claude adoption across the organization. Learn more about Vero Security's integration with the Claude Compliance API.

  • Willow: Willow gives every AI agent an identity and permissioned access to the right tools and skills, with a full audit trail. Through its integration with the Compliance API, Willow extends that governance to Claude usage so security teams can see and control agent activity across the organization. To set up this integration, see the Willow setup guide.

  • WithWings: WithWings uses the Compliance API to discover the AI agents and sessions across a Claude Enterprise environment, map their identities, permissions, and integrations, and assess whether each agent's actions stay aligned with its original purpose—detecting drift between intent and behavior. To set up this integration, see the WithWings setup guide.

  • Wiz: The Wiz connector for the Claude Compliance API allows organizations to discover AI projects, models, and users while identifying security risks like elevated roles or sensitive data within knowledge bases. It maps identity relationships and tracks model usage across the enterprise by integrating via the Claude Compliance API. Learn more about Wiz's integration with the Claude Compliance API.

  • Zenity: Zenity automatically discovers and inventories all Claude agents, MCP servers, connected resources, and non-human identities—mapping their relationships and security posture from the moment a session starts. To set up this integration, see the Zenity setup guide.

  • Zscaler: By integrating with the Claude Compliance API, Zscaler is now able to provide deep visibility and granular control over every Claude prompt created by an enterprise user. Zscaler Data Security and DLP workflows help administrators strengthen their data protection programs through detailed analysis of organizational data and activity logs extracted from Claude. This solution enables faster enforcement actions to prevent data loss across multiple exfiltration channels. To set up this integration, see the Zscaler setup guide.

Did this answer your question?