Skip to main content

Connect to Microsoft 365

Connecting Microsoft 365 lets Claude search, analyze, and act on your Outlook email, calendar, and your OneDrive files, plus SharePoint and Teams with a work or school account. Ask Claude for what you need, and it pulls the right information or takes the action.

The Microsoft 365 connector is available on all Claude plans: Free, Pro, Max, Ultra, Team, and Enterprise. You can connect a personal Microsoft account on Free, Pro, Max, and Ultra plans.

You can connect one Microsoft account at a time. Go to the section for your account:

The sections after those two apply to both account types.

Work or school account

Your company or school gives you this account, which is tied to a Microsoft Entra tenant. It connects SharePoint, OneDrive, Outlook, and Teams. If your admin has enabled write tools, Claude can also draft and send emails, manage calendar events, create and update files, and send Teams messages. If you're not sure whether your account qualifies, check with your IT administrator.

Before you connect

Before anyone in your organization can connect, an admin needs to set up Microsoft 365. On Team and Enterprise plans, your Claude organization Owner or Primary Owner enables Microsoft 365 for the organization. In every tenant, a Microsoft Entra Global Administrator also needs to grant a one-time consent. For details on the admin side, see Set up the Microsoft 365 connector.

Connect your account

Once your admin has finished setup:

  1. Find Microsoft 365 in the list and click “Add.”

  2. Choose “Work or school account,” if you're asked.

  3. Sign in with that account when prompted.

Note: Once you've connected Microsoft 365 to your Claude account, you can also use it on Claude for iOS and Claude for Android.

What Claude can do

SharePoint and OneDrive

  • Search documents across SharePoint sites and libraries to locate project specifications, strategic plans, and other business documents.

  • Access files stored in your OneDrive and have Claude analyze content without manually uploading them.

  • Consolidate information from distributed file locations and analyze trends across multiple documents.

Outlook email

  • Search email threads and conversations to track project status, client feedback, and team alignment.

  • Access message content and metadata, filtering by date, sender, subject, and other criteria.

  • Find specific information from past correspondence.

Outlook Calendar

  • Review meeting summaries, attendee information, and content to prepare for upcoming meetings or catch up on ones you missed.

  • Analyze scheduling patterns and track project decisions.

Teams

  • Access Teams chat messages and channel discussions where you're a participant.

  • Review team collaboration patterns and find decisions made across conversations.

Write tools

If your admin has enabled write tools for your organization, Claude can also:

  • Draft, send, and organize email, including managing categories, inbox rules, and automatic replies.

  • Create, update, and delete calendar events, and send invitations to attendees.

  • Create and update files in OneDrive and SharePoint.

  • Send a Teams chat message, post or reply in a channel, or start a new chat.

When Claude sends an email, it includes a message header identifying it as agent-initiated. Teams messages, file writes, and calendar writes aren't currently tagged. Write tools are subject to per-user limits.

Note: Attachments aren't currently supported in write tools. Claude can't send, forward, or draft emails with attachments.

Note: On Team and Enterprise plans, your admin can set each Teams write tool separately. If your organization added the Microsoft 365 connector before the Teams write tools launched in September 2026, these tools may be blocked by default until your admin turns them on.

On Team and Enterprise plans, in chat and Cowork, Claude asks you to confirm each time before it sends a chat message or posts or replies in a channel, unless your admin has set the Teams tool for that action to Always allow on or after November 9, 2026, or your organization added the Microsoft 365 connector for the first time after November 9, 2026. In those cases, Claude asks by default, and you can choose Always allow for the tool if your admin allows it. If you chose Always allow for the tool in the past, that earlier choice can take effect right away, so Claude can stop asking you.

On or after December 9, 2026, you can choose Always allow for any of these tools your admin sets to Always allow.

These exceptions don't apply in organizations that have enabled HIPAA. On Free, Pro, Max, and Ultra plans, outside “Automatically approve” mode, Claude asks by default, and you can choose Always allow for these tools, as for any other tool. "Automatically approve" mode and scheduled tasks are different: if your admin sets one of these tools to Always allow, Claude may use it without asking anyone first. This applies in "Automatically approve" mode and in some scheduled tasks, such as a cloud scheduled task set to "Automatically approve" or a Claude Code routine.

Claude can always search and analyze your data. Your admin decides whether Claude can also take actions like sending email, updating your calendar, creating files, or sending Teams messages. Claude can't change Teams settings or permissions.

For the full list of permissions the integration requests, see Set up the Microsoft 365 connector or the Microsoft 365 connector security guide.

Disconnect your account

Disconnecting removes Claude's access to your Microsoft 365 data. Reconnecting later doesn't require admin reapproval as long as your admin's consent is still active.

  1. Find Microsoft 365 in your connected services.

  2. Click “Disconnect.”

Fix authentication issues

  • Confirm you chose “Work or school account,” or sign in with a work or school account if you weren't asked which account to connect. A work or school account can't sign in through “Personal account.”

  • Confirm your Microsoft 365 license is active.

  • If you're not a Microsoft Entra Global Administrator, check with your admin that tenant-wide consent has been granted for Microsoft 365. Without this, you'll see an error during authentication.

  • Your IT team may need to approve third-party app access. If your organization restricts unapproved apps, ask your admin to check organizational policies.

  • If Microsoft keeps asking you to verify or sends you back to sign in, a Conditional Access policy may be blocking the connection. Ask your Microsoft Entra admin to see Conditional Access is blocking the connection.

  • Try a different browser, or disable ad blockers and privacy extensions that might block authentication popups.

  • Clear cookies and cache and try again.

Frequently asked questions

Can Claude modify my Microsoft 365 data?

Only if your admin has enabled write tools. When they're enabled, Claude can draft and send emails, manage calendar events, create and update files, and send Teams messages (a chat message, a post or reply in a channel, or a new chat), always within your existing Microsoft 365 permissions. When they're not enabled, the integration is read-only. Either way, Claude can't change Teams settings or permissions. Attachments also aren't supported in write tools, so Claude can't send, forward, or draft emails with attachments.

Does Claude search shared drives and team sites?

Yes. Claude can search any SharePoint sites and shared drives you have permission to access, including team sites, communication sites, document libraries, and shared OneDrive folders.

Can I point my project at a specific Sharepoint site?

No, Sites.Selected is not supported, so you can't scope the Microsoft 365 connector to an allowlist of specific SharePoint sites. The connector searches across all SharePoint content you already have permission to access.

Can Claude search shared mailboxes?

Yes. Claude can search shared mailboxes you have delegate access to in Microsoft 365. This includes full access shared mailboxes and folder-level delegation, such as when you can see only the inbox of another mailbox. Search access follows your existing Microsoft 365 permissions: if you can open a shared mailbox in Outlook, Claude can search it.

Why don't I see write tools?

Write tools require extra setup on the admin side: a Microsoft Entra administrator needs to consent to updated permissions, and your organization needs to enable write tools for your account. If you connected before write tools, or the Teams write tools, launched, ask your admin to complete both steps. On or after December 9, 2026, write tools that are still blocked by default will be turned on and set to Needs approval, unless your admin has set them, or the whole connector, to Blocked. For details, see Set up the Microsoft 365 connector.

Why does Claude ask me to confirm before it sends or changes something?

By default, outside “Automatically approve” mode, in chat and Cowork, Claude asks you to confirm each time it sends or forwards an email, sends a Teams message, creates, changes, deletes, or responds to a calendar event, or sets an automatic reply. In “Automatically approve” mode, these actions can run without asking you, unless an automated check flags them as risky or your organization requires approval. The check can miss risky actions. To approve them yourself, use Manual or set the tool's permission to "Always ask" if that option is available. On Free, Pro, Max, and Ultra plans, you can choose Always allow for any of these tools, and Claude will then use it without asking you each time.

On Team and Enterprise plans, Claude asks each time for these tools, unless your admin has set that tool to Always allow on or after November 9, 2026, or your organization added the Microsoft 365 connector for the first time after November 9, 2026. In those cases, you can choose Always allow for the tool if your admin allows it. If you chose Always allow for the tool in the past, that earlier choice can take effect right away, so Claude can stop asking you. These exceptions don't apply in organizations that have enabled HIPAA.

"Automatically approve" mode and scheduled tasks are different: if your admin sets one of these tools to Always allow, Claude may use it without asking anyone first. This applies in "Automatically approve" mode and in some scheduled tasks, such as a cloud scheduled task set to "Automatically approve" or a Claude Code routine.

Can Claude access private Teams channels?

Only ones you're a member of. Claude mirrors your Microsoft 365 permissions, so if you can see a private channel, Claude can search it; if you're not a member, it can't.

Why can't Claude open a file or email I can open?

Your organization may block some Microsoft Purview sensitivity labels in Claude (Enterprise plans). The connector then refuses a file or email with a blocked label, or one whose label can't be determined, even when you can open it in Microsoft 365. Mail folder lists leave these emails out. Learn more in Block files and email from Claude by sensitivity label.

What if I try to connect before my admin has set things up?

You'll see an error indicating that an administrator must grant app permissions before you can connect. Ask your organization’s Microsoft Entra Global Administrator to complete consent. If you're on a Team or Enterprise plan, your Claude organization owner also needs to enable Microsoft 365 in organization settings.


Personal account

On Free, Pro, Max, and Ultra plans, you can connect a personal Microsoft account, such as an Outlook.com, Hotmail, Live, or MSN account. It connects Outlook and OneDrive, and Claude can also draft and send emails, manage calendar events, and create and update files. You don't need an admin to set it up. Team and Enterprise plans aren’t shown this option.

Connect your account

  1. Find Microsoft 365 in the list and click “Connect.”

  2. Choose “Personal account.”

  3. Sign in with that account when prompted.

Note: Choose a personal account in Claude on the web. Once you've connected Microsoft 365 to your Claude account, you can also use it on Claude for iOS and Claude for Android.

What Claude can do

OneDrive

  • Access files stored in your OneDrive and have Claude analyze content without manually uploading them.

  • Consolidate information from distributed file locations and analyze trends across multiple documents.

Outlook email

  • Search email threads and conversations to track project status, client feedback, and team alignment.

  • Access message content and metadata, filtering by date, sender, subject, and other criteria.

  • Find specific information from past correspondence.

Outlook Calendar

  • Review attendee information and content to prepare for upcoming meetings or catch up on ones you missed.

  • Analyze scheduling patterns and track project decisions.

Write tools

Write tools are included. Claude can always search and analyze your data, and when you ask, it can also:

  • Draft, send, and organize email, including managing categories and moving messages to Deleted Items.

  • Create, update, and delete calendar events, and send invitations to attendees.

  • Create, update, rename, move, and delete files in OneDrive (deleted files go to the recycle bin).

In chat, outside “Automatically approve” and “Skip all approvals” modes, Claude asks before it sends, creates, changes, moves, or deletes anything. In “Automatically approve” mode, these actions can run without asking you, unless an automated check flags them as risky or your organization requires approval. The check can miss risky actions. To approve them yourself, use Manual or set the tool's permission to "Always ask" if that option is available. Searching and reading run without asking. You can change each tool under Tool permissions.

Emails Claude sends, forwards, or drafts include a header identifying the emails as agent-initiated. Drafts Claude didn’t create and calendar invitations aren’t tagged. Write tools are subject to per-user limits.

Note: Attachments aren't currently supported in write tools, so Claude can't send, forward, or draft emails with attachments.

A personal account doesn't include SharePoint, Teams, meeting summaries, inbox rules, automatic replies, shared mailboxes or calendars, or finding times when other people are free. Claude searches your own OneDrive, including shared items you've added to it.

For the full list of permissions a personal account requests, see Personal Microsoft accounts in the security guide.

Disconnect your account

  1. Find Microsoft 365 in your connected services.

  2. Click “Disconnect.”

Disconnecting removes Claude's access, and Claude no longer reads or changes anything in that Microsoft account. The permission you gave Claude stays active in your Microsoft account until you remove it there. Learn more about managing apps that have permissions for your Microsoft account (Microsoft sign-in required).

Fix authentication issues

  • Confirm you chose “Personal account.” A personal account can't sign in through “Work or school account.” If you weren't asked which account to connect, Microsoft 365 may already be connected. To switch accounts, disconnect and connect again.

  • Try a different browser, or disable ad blockers and privacy extensions that might block authentication popups.

  • Clear cookies and cache and try again.

Frequently asked questions

Can Claude modify my Microsoft 365 data?

Only through write tools, which are on unless you turn them off under Tool permissions. Attachments aren't supported in write tools, so Claude can't send, forward, or draft emails with attachments.

Does Claude search shared drives and team sites?

No. Claude searches your own OneDrive, including shared items you've added to it.

Why don't I see write tools?

Check that the tools are on under Tool permissions.


Use Microsoft 365 with Claude

Ask Claude a question that needs information from your Microsoft 365 data. Claude detects which tools it needs and retrieves the relevant content.

Example queries:

  • "Find the Q4 strategic planning document in SharePoint."

  • "Summarize email conversations about the product launch."

  • "What discussions happened in the Teams channel about the marketing campaign?"

  • "Review meeting notes from last week's leadership sync."

  • "Draft a reply to the latest email from the vendor, but don't send it."

  • "Schedule a 30-minute sync with the design team next Tuesday."

  • "Post a summary of this thread in the #project-updates channel in Teams."

Examples that name SharePoint or Teams need a work or school account.


Supported file types

When reading files from SharePoint and OneDrive, Claude can open these formats:

  • Word, Excel, and PowerPoint, including older .doc, .xls, and .ppt files

  • PDF

  • Plain-text files: .txt, .md, .csv, .tsv, .json, .xml, .html, .htm, and .log

Files in any other format can't be read. They still appear in search results because they're ordinary files in your libraries, but when Claude tries to open one, you'll see a "mime type '...' is not allowed" error.

Note: OneNote isn't supported. With a work or school account, notebooks show up in search results, but read attempts return a "mime type 'application/msonenote' is not allowed" error. To bring OneNote content into Claude, export pages or sections to Word or PDF in the same library.


Manage your connection

Turn individual tools on or off

You can selectively turn off specific tools within Microsoft 365. For example, you might keep document search on but turn off email access. To do this:

  1. Click on “Microsoft 365.”

  2. Toggle the tool on or off under Tool permissions.

Turn the connector on or off per chat

You can also enable or disable Microsoft 365 in a specific conversation.

  1. Click the “+” button on the lower left corner of the chat window.

  2. Hover over “Connectors.”

  3. Find Microsoft 365 in the list and toggle it on or off.

Switch accounts

On Free, Pro, Max, and Ultra plans, to switch between a work or school account and a personal account, disconnect and connect again.


What Claude can access

Microsoft 365 stays under your control once connected. A few things to keep in mind:

  • Your permissions apply. Claude can only access data you can already see in Microsoft 365. If you don't have access to a SharePoint site or aren't a member of a private Teams channel, Claude can't reach that content either.

  • On your request. Claude accesses Microsoft 365 when you ask, or when a scheduled task you set up needs it.

  • You can disconnect any time. Use the steps for your account to remove Claude's access.


Troubleshooting

Claude says it can't find a document I know exists

  1. Verify you can access the document directly in Microsoft 365.

  2. Make sure the document is in SharePoint or OneDrive, not stored locally on your machine.

  3. Recently uploaded files may take time to become searchable.

  4. With a work or school account:

    1. Your organization may block the document's sensitivity label (Enterprise plans), which can leave it out of search results. See Why can't Claude open a file or email I can open? in Frequently asked questions.

    2. Try specifying the SharePoint site or library name in your prompt.

  5. Search by exact file name or unique keywords from the document.

  6. If SharePoint’s own search finds a file but Claude doesn’t, ask your Microsoft 365 admin to see Claude doesn’t find files that SharePoint search finds.

Search results are incomplete or irrelevant

  • Be specific about what you're looking for.

  • Specify locations, such as site names, date ranges, or document types.

  • Use exact phrases for better matching.

  • Break complex questions into simpler, more focused ones.

  • Double-check spelling of names, projects, or technical terms.


Frequently asked questions

How do I tell Claude to search a specific place?

Be specific in your prompts:

  • "Search the Engineering team site in SharePoint for architecture documents."

  • "Find emails from the last week about the Q4 budget."

  • "Show me Teams discussions with Sarah about the product roadmap."

  • "Find PowerPoint presentations in SharePoint about sales strategy."

Prompts that name SharePoint or Teams need a work or school account.

Why can't Claude read OneNote notebooks?

OneNote isn't currently a supported file type. With a work or school account, notebooks show up in SharePoint search results because they're ordinary files in your libraries, but Claude can't open them, so read attempts return a "mime type 'application/msonenote' is not allowed" error. To work with OneNote content in Claude, export pages or sections to Word or PDF. For the full list of formats Claude can read, see Supported file types above.

Can Claude search archived emails?

Yes, but only if they're in your primary mailbox. Claude can search every folder in your primary Outlook mailbox, including its Archive folder. Claude doesn't search the separate Online Archive mailbox (also called the In-Place Archive), so messages that a retention policy has moved there won't appear in results. To work with one of those messages, move it back into a folder in your primary mailbox, or open it in Outlook and paste the content into your chat.

Can Claude summarize long email threads?

Yes. Try a prompt like "Summarize the email thread about the vendor selection process." Claude will read the thread and provide a summary with key points and decisions.

Did this answer your question?