Skip to main content

Designate support contacts for human support

Choose which members of your organization can open tickets with Anthropic's human support team by designating support contacts. Users who aren't configured as support contacts get help from AI support, which can answer many common questions instantly.

Available on the Enterprise plan, and configurable by Primary Owners and Owners.

Support contacts control who can reach Anthropic's human support team. To tell members whom inside your organization to contact for help with Claude, use the internal help contact setting (see Set an internal help contact for your organization).

How support routing works

When support contacts are turned on, members of designated groups can reach human support. Everyone else in your organization gets AI support, which handles most questions instantly.

When support contacts are turned off, everyone in your organization gets AI support and no one is routed to a human.

You can also extend human support to all Admins and Owners by checking Always include Admins and Owners when configuring support contacts.

Default settings at launch

When the support contacts setting becomes available, the feature is turned on and Always include Admins and Owners is checked. This preserves existing behavior: your Admins and Owners keep human support access without any configuration work, and other users get AI support unless you add them to a designated group.

To grant human support access to additional users (such as a central IT team), designate them in a group through organization settings. To remove human support access for Admins and Owners, uncheck Always include Admins and Owners.

Configure support contacts

Before configuring support contacts, make sure the groups you want to designate already exist in organization settings. Groups can be synced from your identity provider through SCIM or created manually. For more information, see Manage groups and group spend limits on Enterprise plans.

To configure support contacts:

  1. Find the Support contacts section and toggle the feature on.

  2. Select the groups whose members should receive human support.

  3. Check or uncheck Always include Admins and Owners to control whether your organization’s Admins and Owners can reach human support.

  4. Save your changes.

To stop routing anyone to human support, turn the Support contacts toggle off. All users in your organization will receive AI support only.

When changes take effect

The Support contacts setting will be available in organization settings starting on June 1, 2026. Settings configured between June 1 and June 8 don't affect support routing during this window. Organization settings will show a notice that changes are pending until the feature takes effect.

On June 8, 2026, this setting will take effect for all Enterprise plan organizations. After this date, users who aren't designated as support contacts can only access AI support.

Did this answer your question?