Skip to main content

Set a default model for your organization

This guide explains how to choose the Claude model that new conversations start on across your organization. You can set one default for your whole organization, or set different defaults for specific custom roles. You can also make every new conversation start on your default model and effort level, even after users pick a different model.

Default model settings are available for Enterprise plan organizations. Primary Owners, Owners, and members whose custom role grants the Identity & Access permission can manage them in Organization settings > Models.

You can also set the default effort level that new conversations start on, or leave it on Anthropic's recommended default effort. To control which models members can use and cap the effort level they can select, see Manage model access for your organization.


How default models work

When you set or change a default model, it replaces the model currently selected in each member’s model picker. New conversations in chat, Cowork, Claude Code, Claude for Office, Claude Design, and Claude Science then start on the model you’ve chosen.

Note: Not all models are available in every product. If the selected model is not available in the product, Anthropic’s recommendation is used as default.

Users can still select a different model for any conversation. By default, Claude remembers each user's last selection, so their next conversation starts on whichever model they last used. When you update the default again, the new default replaces their selection. To have every new conversation start on the default instead, see Always start new chats on the default model below.

For example: you set the organization default to Claude Sonnet 4.6, and every member’s new conversations start on Sonnet 4.6. A member switches a conversation to Claude Opus 4.7, so their next conversations start on Opus 4.7. When you later change the organization default, the new default replaces their selection again. If you turn on Always start with the default model and effort level, their next chat starts on Sonnet 4.6 no matter which model they used last.

You can set a default at two levels:

  • Organization default: applies to every member of your organization.

  • Custom role default: applies to members assigned to that role and takes precedence over the organization default.

If you turn on the model router (beta), Auto becomes the default in the unified Claude experience for members who have it, in place of the organization or custom role default. Your default model still applies in other products, such as Claude Code.

Alongside the default model, you can set a default effort level. New conversations on the default model start at that effort level. Members can still change the effort level for any conversation, within the organization's effort cap for that model and any cap set by their custom role. If the default effort is higher than a cap that applies to a member, their conversations start at the highest level they're allowed.

Note: Members on Claude Code CLI versions earlier than 2.1.199 won't pick up the organization default. Versions 2.1.196 through 2.1.198 also had a bug where setting a specific organization default caused other enabled models to disappear from the model picker in the CLI and VS Code extension; updating to 2.1.199 or later resolves both.

For member-facing CLI instructions, see Claude Code model configuration.

For member-facing instructions on switching models, see Change the model, effort, and thinking settings.


Set the organization default model

The organization default applies to every member. To set it:

  1. Under Default model, select an option under the model dropdown list:

    1. "Use Anthropic’s recommended default": Anthropic’s recommended model that updates automatically when new models are released.

    2. "Choose a specific model": a specific model. When a newer version of that model is released, the default may move to it. The Models page shows the date ahead of time, and your organization can opt out of that update.

  2. If you select "Choose a specific model," choose a model from the list. Only models enabled under Model access on the same page can be selected.

  3. Click "Save changes."


Set the default effort level

The default effort level applies to new conversations on the organization default model. To set it:

  1. Under Default model, select an option under the effort level dropdown list:

    1. "Use Anthropic's recommended default effort": Anthropic's recommended effort level for the default model, which updates automatically when recommendations change.

    2. Choose a level from the list. Available effort levels differ depending on the model, and some models don't support effort level settings at all.

  2. Click "Save changes."

The default effort level can't be higher than the organization's effort cap for the default model. If you lower that cap below the current default effort, the default effort is lowered to match.


Always start new chats on the default model

By default, each user's next conversation starts on the model they last used. Turn on this setting to have every new conversation start on your organization's default model and default effort level instead.

  1. Under Default model, select "Choose a specific model," then choose a model. This setting isn't available with Anthropic's recommended default.

  2. Turn on Always start with the default model and effort level.

  3. Click "Save."

With this setting on:

  • Every new conversation starts on the default model at the default effort level. The exception is members who have Auto through the model router (beta): on web and desktop, their new chats in the unified Claude experience start on Auto, even if they switched models in their last chat.

  • Users can still change the model and effort level within a conversation. Their next conversation starts on the default again.

  • When the default model changes, new conversations move to the new default. For example, if your default moves to a newer version of the model you chose, every user's next conversation starts on the newer version.

This setting applies in chat, Cowork, Claude Code, Claude for Office, Claude Design, and Claude Science.

In projects

Projects keep their own model selection. Claude remembers the model each user last picked in each project, and this setting doesn’t override that choice in existing chat projects. With Always start with the default model and effort level turned on:

  • New projects start on the default model.

  • Existing chat projects start on the model the user last selected in that project.

  • New Cowork tasks in a project start on the default model.

For a custom role

Custom roles that set their own default model have the same switch in the role editor.

  1. Click the role you want to edit.

  2. Select the “Models” tab and choose a default model for the role.

  3. Turn on Always start with the default model and effort level.

  4. Click "Save role."


Set a default model for a custom role

Custom role defaults let you set different starting models for different teams. For example, you can keep most of your organization on the recommended default while a specific group starts on a different model.

  1. Click the role you want to edit, or create a new role.

  2. Select the Models tab, then under Default model, select a model. Roles are set to "Organization default" unless you choose a specific model. Only models the role has access to can be selected.

  3. Click "Save role" to save your changes.

A role’s default model takes precedence over the organization default for members assigned to that role.

If a member belongs to multiple groups whose custom roles set different default models, the most capable model will be the default. Capability is determined first by model family (Haiku, Sonnet, Opus), then release date, so more capable model families take precedence, and newer models within the same family take precedence.

The role's effort cap for the default model, if any, still applies. A role can't set an effort cap higher than the organization's cap for that model. For details, see Limit the maximum effort level for a custom role.

Note: Custom roles only affect members whose role is set to "Custom." Members with the User, Admin, or Owner roles get the default model from the organization setting, not from custom roles.

For details on creating roles and assigning them to groups, see Manage custom roles on Enterprise plans.


Set the default effort level for a custom role

The default effort level applies to new conversations on the role's default model. To set it:

  1. Click the role you want to edit, or create a new role.

  2. Select the Models tab, then under Default model, select a model. Roles are set to "Organization default" unless you choose a specific model. Only models the role has access to can be selected.

  3. Under Default model, select an option under the effort level dropdown list:

    1. Use Anthropic's recommended default effort: Anthropic's recommended effort level for the default model, which updates automatically when recommendations change.

    2. Choose a level from the list. Available effort levels differ depending on the model, and some models don't support effort level settings at all.

  4. Click "Save changes."

The default effort level can't be higher than the organization's effort cap for the default model. If you lower that cap below the current default effort, the default effort is lowered to match.


Default model and Claude Code managed settings

If your organization also configures Claude Code through managed-settings.json, the model setting there takes precedence. When model is set in managed settings, Claude Code CLI and IDE start on that model and ignore the default you set in Organization settings > Models.

If managed-settings.json specifies availableModels that doesn't contain the default model, Claude CLI bypasses availableModels and starts on the selected default model unless enforceAvailableModels is set.

A managed-settings.json file applies only to sessions that run on the device that has the file, including local Cowork tasks. An availableModels list that you set in Organization settings > Claude Code > Managed settings also applies to Claude Code cloud sessions, but not to Cowork or the unified Claude experience. To control which models are available there, use Organization settings > Models. For details on each surface, see Surface coverage in the Claude Code docs. For consistent behavior across all Claude Code surfaces, we recommend setting the default here alone. For more on managed settings, see Claude Code settings.

Did this answer your question?