Skip to main content

Claude Enterprise Admin API reference guide

This guide covers spend limits and spend limit increase requests for your Claude Enterprise organization using the Claude Enterprise Admin API. Spend limits let you cap each member's usage credit spending over a recurring period, see where each member's limit is inherited from, and review or act on members' requests for a higher limit.

For per-user and time-bucketed usage and cost reporting, see the Analytics API reference guide. To set project tags (beta) with the Admin API, see Track spend by cost code with project tags.

Claude Enterprise Admin API is currently in public beta and available to organizations on Enterprise plans with usage credits enabled.

Overview

There are eight endpoints across two resources:

Resource

Endpoints

Use for

Spend limits

GET /v1/organizations/spend_limits/effective

GET /v1/organizations/spend_limits/{spend_limit_id}

POST /v1/organizations/spend_limits

DELETE /v1/organizations/spend_limits/{spend_limit_id}

Read each member's effective limit and period-to-date spend; set or clear a per-user override.

Spend limit increase requests

GET /v1/organizations/spend_limit_increase_requests

GET /v1/organizations/spend_limit_increase_requests/{id}

POST /v1/organizations/spend_limit_increase_requests/{id}/approve

POST /v1/organizations/spend_limit_increase_requests/{id}/deny

List members' requests for a higher limit, with the context needed to decide; approve or deny each request.

Use the spend limits endpoints to answer, “What limit applies to each member, where does it come from, and how close are they to it?" and to set a per-user override. Use the spend limit increase requests endpoints to work the queue of member-submitted requests.

Prerequisites and authentication

  • Your organization must be on a Claude Enterprise plan.

  • Usage credits must be enabled for your organization. Your Primary Owner can enable this under Billing settings in Claude.

  • The Primary Owner needs to mint an Admin API key with one or both of the following scopes:

    • read:spend_limits (required for all GET endpoints)

    • write:spend_limits (required for POST and DELETE endpoints)

Pass the key in the x-api-key header on every request.

Important: Don't share API keys publicly or check them into source control.

Create an Admin API key for your Claude Enterprise organization

  1. Sign in as the Primary Owner—Only the Primary Owner of your Claude Enterprise parent organization can create these keys.

  2. Open API settings—Go to Organization settings > API and find the Keys section.

  3. Click and create key—Name the key and select the scopes you need from the scopes table. You can combine scopes from different APIs (for example, read:analytics and read:spend_limits) on a single key.

  4. Copy and store the secret—Copy the displayed secret (starting with sk-ant-api01-) and store it in your secrets manager. The full secret is shown only once.

Base URL

https://api.anthropic.com

Rate limiting

All eight endpoints share a single per-organization limit of 60 requests per minute. Requests over the limit return 429 Too Many Requests.

Pagination

GET /v1/organizations/spend_limits/effective and GET /v1/organizations/spend_limit_increase_requests are paginated with an opaque cursor. The first request returns up to limit rows plus a next_page cursor. Pass that cursor unchanged as the page parameter on the next request, and repeat until next_page is null.

Important: Don’t change query parameters mid-sequence. Cursors are bound to the filters that issued them. If you change user_ids[], status[], or actor_ids[] and pass an old cursor, you'll get a 400 with "cursor does not match current query parameters". Start a new sequence from the first page instead.

Treat the cursor string as opaque: don't parse, modify, or construct it yourself.

Serializing list parameters

List parameters use bracket notation: repeat the parameter name with [] for each value.

user_ids[]=user_01AbCdEfGh&user_ids[]=user_01JkLmNoPq

Error responses

Status

Meaning

400

Invalid input, unsupported parameter value, page cursor does not match current parameters, or a precondition is not met (see per-endpoint Validations).

401

Missing x-api-key header.

403

API key is missing the required scope (read:spend_limits or write:spend_limits).

404

Resource not found, or API key is unknown, expired, or revoked.

429

Rate limit exceeded.

500

Internal error.

Error bodies have the shape:

{"type": "error", "error": {"type": "<error_type>", "message": "..."}, "request_id": "req_..."}

error.type is a status-dependent discriminator: invalid_request_error (400), authentication_error (401), permission_error (403), not_found_error (404), rate_limit_error (429), api_error (500). request_id is always present and is the value to quote when contacting support. The Validations table under each endpoint lists the specific messages.


Concepts

The spend limit hierarchy

Each member's usage credit spending is capped by an effective spend limit, resolved from a hierarchy of scope levels. When a member has no per-user override, they inherit the limit configured for their seat tier, their group (if your organization uses group-based limits), or the organization-wide default.

Reading GET /v1/organizations/spend_limits/effective returns every current member with their resolved effective limit, where that limit was resolved from (source), and their period-to-date spend. Setting a per-user override via POST /v1/organizations/spend_limits pins a member to a specific limit regardless of what they would otherwise inherit. Deleting the override returns them to the inherited limit.

Scope

A scope identifies the level a spend limit is written or resolved at:

Type

Fields

Meaning

user

user_id

A specific member. user_id matches the IDs returned by the Admin API users endpoints.

seat_tier

seat_tier

A seat tier default. seat_tier values are fully-qualified identifiers such as enterprise_standard or enterprise_tier_1; additional values may be added.

rbac_group

rbac_group_id

A group default, when your organization manages limits by group.

organization

—

The organization-wide default.

scope.type is an open string. Clients should treat unknown values as opaque and fall through rather than fail. Additional scope types may be added in future.

Period

period is the recurring window over which the limit is enforced and spend resets. The only value today is "monthly".

period is an open string. Clients should treat unknown values as opaque and fall through rather than fail. Additional period values may be added in the future.

Amounts and currency

All monetary values are strings in minor units of the organization's billing currency (cents, for USD). For example, "50000" represents 500.00 USD. Parse as a decimal and divide by 100 to display dollars. Avoid binary floating-point for large values.

amount is nullable: null means unlimited (no limit). "0" means usage credits are disabled for that member.

period_to_date_spend is the member's usage credit accrued since the start of the current period, in the same minor-unit format. It may include a fractional part (for example, "41280.125").

Increase request lifecycle

A spend limit increase request is created when a member clicks "request more usage" in claude.ai. Requests are not created via this API.

Status

Meaning

pending

Awaiting admin action. The request normally carries a live spend_summary so you can see the member's current effective limit and period-to-date spend while deciding. spend_summary may be null if it couldn’t be computed, so handle that case.

approved

The request was resolved with approval: either an admin approved it explicitly (writing a per-user spend limit at the admin-supplied amount), another admin action made usage credits available to the member (for example, raising a seat-tier limit or enabling usage credit billing for the organization), or Anthropic support raised a limit on the organization's behalf. spend_summary is null.

denied

An admin declined. spend_summary is null. Claude.ai hides that member's request button for 30 days from resolved_at; an admin can still raise the member's limit directly at any time.

Both approved and denied are terminal. A member has at most one pending request at a time.

Approving via POST …/approve writes the same per-user spend limit row that POST /v1/organizations/spend_limits writes. Setting a spend limit directly does not transition a pending request. Use the approve endpoint to resolve a request.

By default, Anthropic emails the member when their request is approved or denied. Pass suppress_notification: true on approve or deny to suppress that email (for example, when your own system notifies the member).


The SpendLimit object

A configured limit at one scope level.

{
"type": "spend_limit",
"id": "spl_01AbCdEfGhIjKlMnOpQrSt",
"created_at": "2026-05-01T12:00:00Z",
"updated_at": "2026-05-03T09:14:11Z",
"scope": { "type": "user", "user_id": "user_01AbCdEfGh" },
"amount": "50000",
"currency": "USD",
"period": "monthly"
}

Field

Type

Description

type

string

Always "spend_limit".

id

string

Prefixed spl_.

created_at

string (RFC 3339)

When this limit was first set.

updated_at

string (RFC 3339)

When this limit was last changed.

scope

Scope

The level this limit is written at. See the "Scope" section.

amount

string or null

Limit for the period, in minor units. null means unlimited.

currency

string

ISO 4217. The organization's billing currency.

period

string

The recurring window over which amount is enforced. See the "Period" section.

The SpendSummary object

A computed per-member report row: the member's effective limit, where it came from, and their period-to-date spend. Not an addressable resource (no id).

{
"scope": { "type": "user", "user_id": "user_01AbCdEfGh" },
"amount": "50000",
"currency": "USD",
"period": "monthly",
"source": { "type": "seat_tier", "seat_tier": "enterprise_standard" },
"spend_limit_id": "spl_01XyZaBcDeFgHiJkLmNoPq",
"period_to_date_spend": "31402.5"
}

Field

Type

Description

scope

Scope (type: "user")

The member this row is for.

amount

string or null

The effective limit for the period, in minor units. null means unlimited; "0" means usage credits are disabled.

currency

string

ISO 4217.

period

string

The period of the spend limit that source resolved to. See the "Period" section.

source

Scope

Where amount was resolved from in the hierarchy. Equals scope when the member has a per-user override.

spend_limit_id

string

ID of the SpendLimit that source resolved to. Fetch it with GET /v1/organizations/spend_limits/{spend_limit_id}.

period_to_date_spend

string

The member's usage credits accrued since the start of the current period, in minor units.

The SpendLimitIncreaseRequest object

{
"type": "spend_limit_increase_request",
"id": "slir_01AbCdEfGhIjKlMnOpQrSt",
"created_at": "2026-05-04T16:22:09Z",
"status": "pending",
"resolved_at": null,
"resolved_by": null,
"actor": {
"type": "user_actor",
"user_id": "user_01AbCdEfGh",
"name": "Jane Smith",
"email_address": "[email protected]"
},
"spend_summary": {
"scope": { "type": "user", "user_id": "user_01AbCdEfGh" },
"amount": "50000",
"currency": "USD",
"period": "monthly",
"source": { "type": "seat_tier", "seat_tier": "enterprise_standard" },
"spend_limit_id": "spl_01XyZaBcDeFgHiJkLmNoPq",
"period_to_date_spend": "48900"
}
}

Field

Type

Description

type

string

Always "spend_limit_increase_request".

id

string

Prefixed slir_.

created_at

string (RFC 3339)

When the member submitted the request.

status

string

pending, approved, or denied.

resolved_at

string (RFC 3339) or null

When the request was approved or denied. null while pending.

resolved_by

Actor or null

Who approved or denied the request: either a user_actor (an admin acted in claude.ai) or a scoped_api_key_actor (resolved via this API). When a request is auto-resolved by an admin action in claude.ai (for example, raising a seat-tier limit, enabling usage credit billing for the organization, or raising the member's limit), resolved_by is the acting admin's user_actor. null while pending, when the resolving admin's account has since been deleted, or when the request was resolved by Anthropic support. A scoped_api_key_actor may reference a key that has since been deleted or revoked. Treat scoped_api_key_id as a historical reference and tolerate lookup failures.

actor

Actor (user_actor)

The member who submitted the request.

spend_summary

SpendSummary or null

Live decision context for the requester: their effective limit and period-to-date spend. Present while status is pending (may be null if the summary couldn’t be computed); always null once resolved.

Actor

Field

Type

Description

type

string

user_actor or scoped_api_key_actor.

user_id

string

Present on user_actor. The user's ID; same value accepted by actor_ids[].

name

string or null

Present on user_actor. The user's name; null if the account has been deleted or the user has not set a name.

email_address

string or null

Present on user_actor. The user's email; null if the account has been deleted.

scoped_api_key_id

string

Present on scoped_api_key_actor. Prefixed apikey_.


Spend limits

1. List effective spend limits

GET /v1/organizations/spend_limits/effective

Returns every current member of the organization with their resolved effective limit and period-to-date spend. Members without a per-user override appear with source.type of seat_tier, rbac_group, or organization. Ex-members aren’t listed.

Requires scope: read:spend_limits.

Query parameters

Field

Type

Required

Default

Description

user_ids[]

string, max 100 entries

No

all members

Narrow to specific members. Accepts user_... IDs. An entry that isn’t a current member is silently omitted from data.

limit

integer 1–1000

No

20

Rows per page.

page

opaque cursor string

No

—

The next_page value from a previous response.

Response fields

Field

Type

Description

data

array of SpendSummary

One entry per member, ordered by when the member joined the organization (newest first).

next_page

string or null

Opaque cursor for the next page; null when no more pages.

Example request

curl "https://api.anthropic.com/v1/organizations/spend_limits/effective?limit=20" \
-H "x-api-key: $ANTHROPIC_ADMIN_KEY"

Example response

{
"data": [
{
"scope": { "type": "user", "user_id": "user_01AbCdEfGh" },
"amount": "50000",
"currency": "USD",
"period": "monthly",
"source": { "type": "seat_tier", "seat_tier": "enterprise_standard" },
"spend_limit_id": "spl_01XyZaBcDeFgHiJkLmNoPq",
"period_to_date_spend": "31402.5"
}
],
"next_page": "page_..."
}

Validations

Condition

Status

Message

user_ids[] entry malformed

400

user_ids[]: entry is not a valid user ID

user_ids[] has more than 100 entries

400

limit outside 1–1000

400

page cursor invalid

400

page: invalid cursor

page cursor does not match current user_ids[]

400

page: cursor does not match current query parameters

page cursor from a different API version

400

page: cursor was issued by a different API version

Organization is not on an Enterprise plan

400

this endpoint is not supported for this organization type

Usage credit billing not enabled

400

overage billing is not enabled for this organization


2. Get a spend limit

GET /v1/organizations/spend_limits/{spend_limit_id}

Returns a single spend limit by ID. Use this to inspect the row that a SpendSummary.spend_limit_id or a POST response referenced.

Requires scope: read:spend_limits.

Path parameters

Field

Type

Description

spend_limit_id

string

Prefixed spl_.

Response

A SpendLimit object.

Example request

curl "https://api.anthropic.com/v1/organizations/spend_limits/spl_01AbCdEfGhIjKlMnOpQrSt" \
-H "x-api-key: $ANTHROPIC_ADMIN_KEY"

Validations

Condition

Status

Message

spend_limit_id not found in this organization

404

Organization is not on an Enterprise plan

400

this endpoint is not supported for this organization type

Usage credit billing not enabled

400

overage billing is not enabled for this organization


3. Set a spend limit

POST /v1/organizations/spend_limits

Sets a per-user spend limit override. Upsert: setting a limit for a user who already has one overwrites it in place.

Only scope.type: "user" is accepted. Seat-tier, group, and organization-level defaults are configured in claude.ai settings.

Setting a spend limit directly does not transition a member's pending increase request. Use the approve endpoint to resolve a request.

Requires scope: write:spend_limits.

Request body

Field

Type

Required

Description

scope

object

Yes

{ "type": "user", "user_id": "user_..." }.

amount

string or null

Yes

New limit for the period, in minor units, as a non-negative integer decimal string. "0" disables usage credit for the member. null removes the limit (unlimited).

period

string

No

Default "monthly". See the "Period" section.

Response

A SpendLimit object reflecting the written override.

Example request

curl -X POST "https://api.anthropic.com/v1/organizations/spend_limits" \
-H "x-api-key: $ANTHROPIC_ADMIN_KEY" \
-H "content-type: application/json" \
-d '{"scope": {"type": "user", "user_id": "user_01AbCdEfGh"}, "amount": "75000"}'

Example response

{
"type": "spend_limit",
"id": "spl_01RsTuVwXyZaBcDeFgHiJk",
"created_at": "2026-05-11T10:02:44Z",
"updated_at": "2026-05-11T10:02:44Z",
"scope": { "type": "user", "user_id": "user_01AbCdEfGh" },
"amount": "75000",
"currency": "USD",
"period": "monthly"
}

Validations

Condition

Status

Message

scope.type is not "user"

400

scope.type: not yet supported

scope.user_id malformed

400

scope.user_id: malformed

scope.user_id not a member of this organization

400

scope.user_id: not a member of this organization

amount negative, fractional, or not a valid decimal string

400

period is not "monthly"

400

period: not yet supported

Organization is not on an Enterprise plan

400

this endpoint is not supported for this organization type

Usage credit billing not enabled

400

overage billing is not enabled for this organization


4. Remove a spend limit

DELETE /v1/organizations/spend_limits/{spend_limit_id}

Removes a per-user override so the member falls back to the inherited limit (seat tier, group, or organization default). Seat-tier, group, and organization-level rows can’t be deleted via this endpoint.

Requires scope: write:spend_limits.

Path parameters

Field

Type

Description

spend_limit_id

string

Prefixed spl_. Must be the ID of a per-user override.

Response

{ "type": "spend_limit_deleted", "id": "spl_01RsTuVwXyZaBcDeFgHiJk" }

Example request

curl -X DELETE "https://api.anthropic.com/v1/organizations/spend_limits/spl_01RsTuVwXyZaBcDeFgHiJk" \
-H "x-api-key: $ANTHROPIC_ADMIN_KEY"

Validations

Condition

Status

Message

spend_limit_id not found in this organization

404

spend_limit_id is a seat-tier, group, or organization row

400

Only per-user spend limits can be deleted via this endpoint.

Organization is not on an Enterprise plan

400

this endpoint is not supported for this organization type

Usage credit billing not enabled

400

overage billing is not enabled for this organization


Spend limit increase requests

5. List increase requests

GET /v1/organizations/spend_limit_increase_requests

Lists increase requests, most recent first. Requests whose requester is no longer a member of the organization are excluded.

Requires scope: read:spend_limits.

Query parameters

Field

Type

Required

Default

Description

status[]

one or more of pending, approved, denied

No

all

Filter by status. Repeat the parameter for multiple values.

actor_ids[]

string

No

all

Filter by requester. Accepts user_... IDs.

limit

integer 1–1000

No

20

Rows per page.

page

opaque cursor string

No

—

The next_page value from a previous response.

Response fields

Field

Type

Description

data

array of SpendLimitIncreaseRequest

Ordered by created_at descending.

next_page

string or null

Opaque cursor for the next page; null when no more pages.

Example request

curl "https://api.anthropic.com/v1/organizations/spend_limit_increase_requests?status[]=pending&limit=50" \
-H "x-api-key: $ANTHROPIC_ADMIN_KEY"

Example response

{
"data": [
{
"type": "spend_limit_increase_request",
"id": "slir_01AbCdEfGhIjKlMnOpQrSt",
"created_at": "2026-05-04T16:22:09Z",
"status": "pending",
"resolved_at": null,
"resolved_by": null,
"actor": {
"type": "user_actor",
"user_id": "user_01AbCdEfGh",
"name": "Jane Smith",
"email_address": "[email protected]"
},
"spend_summary": {
"scope": { "type": "user", "user_id": "user_01AbCdEfGh" },
"amount": "50000",
"currency": "USD",
"period": "monthly",
"source": { "type": "seat_tier", "seat_tier": "enterprise_standard" },
"spend_limit_id": "spl_01XyZaBcDeFgHiJkLmNoPq",
"period_to_date_spend": "48900"
}
}
],
"next_page": null
}

Validations

Condition

Status

Message

actor_ids[] entry malformed

400

actor_ids[]: invalid tagged user ID

limit outside 1–1000

400

page cursor malformed

400

invalid page cursor format or invalid page cursor

page cursor does not match current status[] or actor_ids[]

400

page cursor does not match current query parameters

page cursor from a different API version

400

page cursor was issued by a different API version; restart pagination

Organization is not on an Enterprise plan

400

this endpoint is not supported for this organization type

Usage credit billing not enabled

400

overage billing is not enabled for this organization


6. Get an increase request

GET /v1/organizations/spend_limit_increase_requests/{spend_limit_increase_request_id}

Returns a single increase request.

Requires scope: read:spend_limits.

Path parameters

Field

Type

Description

spend_limit_increase_request_id

string

Prefixed slir_.

Response

A SpendLimitIncreaseRequest object.

Example request

curl "https://api.anthropic.com/v1/organizations/spend_limit_increase_requests/slir_01AbCdEfGhIjKlMnOpQrSt" \
-H "x-api-key: $ANTHROPIC_ADMIN_KEY"

Validations

Condition

Status

Message

Request not found in this organization

404

Requester is no longer a member of this organization

404

Organization is not on an Enterprise plan

400

this endpoint is not supported for this organization type

Usage credit billing not enabled

400

overage billing is not enabled for this organization


7. Approve an increase request

POST /v1/organizations/spend_limit_increase_requests/{spend_limit_increase_request_id}/approve

Approves a pending request. Writes a per-user spend limit at amount for the requester and transitions the request to approved. The request doesn’t carry a requested amount, the admin supplies the new limit on approval.

Requires scope: write:spend_limits.

Path parameters

Field

Type

Description

spend_limit_increase_request_id

string

Prefixed slir_.

Request body

Field

Type

Required

Default

Description

amount

string

Yes

—

New per-user limit for the period, in minor units, as a non-negative integer decimal string.

period

string

No

"monthly"

See the "Period" section.

suppress_notification

boolean

No

false

If true, Anthropic doesn’t email the member that their request was approved.

Response

The SpendLimitIncreaseRequest in status approved, with an additional spend_limit field containing the SpendLimit that was written.

Example request

curl -X POST "https://api.anthropic.com/v1/organizations/spend_limit_increase_requests/slir_01AbCdEfGhIjKlMnOpQrSt/approve" \
-H "x-api-key: $ANTHROPIC_ADMIN_KEY" \
-H "content-type: application/json" \
-d '{"amount": "75000", "suppress_notification": true}'

Example response

{
"type": "spend_limit_increase_request",
"id": "slir_01AbCdEfGhIjKlMnOpQrSt",
"created_at": "2026-05-04T16:22:09Z",
"status": "approved",
"resolved_at": "2026-05-11T10:05:02Z",
"resolved_by": {
"type": "scoped_api_key_actor",
"scoped_api_key_id": "apikey_01ZyXwVuTsRqPoNmLkJiHg"
},
"actor": {
"type": "user_actor",
"user_id": "user_01AbCdEfGh",
"name": "Jane Smith",
"email_address": "[email protected]"
},
"spend_summary": null,
"spend_limit": {
"type": "spend_limit",
"id": "spl_01RsTuVwXyZaBcDeFgHiJk",
"created_at": "2026-05-11T10:05:02Z",
"updated_at": "2026-05-11T10:05:02Z",
"scope": { "type": "user", "user_id": "user_01AbCdEfGh" },
"amount": "75000",
"currency": "USD",
"period": "monthly"
}
}

Validations

Condition

Status

Message

Request not found in this organization

404

Requester is no longer a member of this organization

404

Request already approved or denied

400

spend limit increase request is already resolved

amount negative, fractional, or not a valid decimal string

400

period is not "monthly"

400

period: not yet supported

Organization is not on an Enterprise plan

400

this endpoint is not supported for this organization type

Usage credit billing not enabled

400

overage billing is not enabled for this organization


8. Deny an increase request

POST /v1/organizations/spend_limit_increase_requests/{spend_limit_increase_request_id}/deny

Denies a pending request. Idempotent on denied: denying an already-denied request returns 200 with the existing resource. Denying an already-approved request is rejected so automation can distinguish a retry from a conflicting decision.

Requires scope: write:spend_limits.

Path parameters

Field

Type

Description

spend_limit_increase_request_id

string

Prefixed slir_.

Request body

Field

Type

Required

Default

Description

suppress_notification

boolean

No

false

If true, Anthropic doesn’t email the member that their request was denied.

Response

A SpendLimitIncreaseRequest in status denied.

Example request

curl -X POST "https://api.anthropic.com/v1/organizations/spend_limit_increase_requests/slir_01AbCdEfGhIjKlMnOpQrSt/deny" \
-H "x-api-key: $ANTHROPIC_ADMIN_KEY" \
-H "content-type: application/json" \
-d '{"suppress_notification": true}'

Validations

Condition

Status

Message

Request not found in this organization

404

Requester is no longer a member of this organization

404

Request already approved

400

spend limit increase request is already approved

Request already denied

— (200, idempotent)

Organization is not on an Enterprise plan

400

this endpoint is not supported for this organization type

Usage credits not enabled

400

overage billing is not enabled for this organization

Did this answer your question?