Skip to main content

Why Claude switched models in your conversation with Fable models

This article explains why a request might be blocked on Claude Fable models, what happens when your conversation switches to a different Claude model, which blocks don’t switch models, and how to manage automatic switching.

Why some requests get blocked

Claude Fable 5.2, Fable 5.1, and Fable 5 are Mythos-class models, which means they perform at a very high level in areas like software engineering, knowledge work, and vision, as well as in cybersecurity and biology.

Releasing models with these capabilities comes with risks. Without strong safeguards, Fable's advanced capabilities in areas like cybersecurity and biology could be misused by users to create large-scale cyberattacks or bioweapons that could result in catastrophic damage.

Recognizing these risks, to allow general users to access the vast majority of Fable's capabilities, we've launched these models with safeguards that redirect or block their responses in some specific areas in line with our Terms of Service and Usage Policy. We’ve also been iterating on safeguards since our first launch of Claude Fable 5.

We're working on making these safeguards more precise to help block only genuinely risky requests, with fewer false positives than there are today. Most user queries blocked by these safeguards on Fable models may instead receive a response from a less capable model (i.e., "fallback"), which can respond to these types of queries. Some requests, including those that try to extract the model's reasoning, are blocked with no fallback.

What requests may fall back

Claude Fable 5.2, Fable 5.1, and Fable 5 run automated safety checks, or classifiers, on every user request. These checks are intended to visibly fallback from Fable models to another Claude model when users submit requests in:

  • Offensive cybersecurity techniques, such as building exploits, malware, or attack tooling. Claude Fable 5.2, Fable 5.1, and Fable 5 can assist with routine cybersecurity tasks, but users should expect high fallback rates. The safeguards are designed to block access to Mythos-level capabilities.

  • A large fraction of queries we consider dual-use in biology, such as virology, toxicology, drug design, and molecular design—so Fable models are not recommended for professional biology research and drug development at this time. (Classifier updated: August 6, 2026 on Claude, Claude apps, and Claude Platform, with Amazon Bedrock, Claude Platform on AWS, Google Cloud Vertex AI, and Microsoft Foundry to follow.)

  • A narrow set of frontier LLM development tasks, such as distributed training infrastructure, ML accelerator design, and kernel development for certain non-standard chips.

  • Research aimed at finding new and improved ways to break widely used cryptography in real-world systems, such as attacks on today's standard algorithms, their post-quantum replacements, or secure communication protocols. The safeguards may sometimes block legitimate work, especially in mathematical domains of computational complexity theory, number theory, or other areas that sometimes intersect with cryptography, as well as the design of new cryptography (Fable 5.2 only).

These blocking safeguards are intentionally broad, and we work to continuously improve the safeguards to reduce their user-experience impact. When requests are blocked, they may fall back to another Claude model: currently Opus 5 for biology, chemistry, life sciences, and frontier LLM development requests, and Opus 4.8 for offensive cybersecurity technique requests. Cryptanalysis requests on Fable 5.2 fall back to Fable 5.1.

Requests that attempt to extract the model’s reasoning, such as attempts to expose its summarized thinking, are blocked outright. They don’t fall back to another model.

The checks also review everything the model reads, not just your latest message—including memory, content from connectors, web search results, and files, so a block can be triggered by content you didn't type.

What happens after a fallback

Automatic model switching is active by default in Claude apps and must be configured in the API. When your request falls back, Claude re-runs your blocked Fable request on another Claude model in the same conversation. You’ll see a notice explaining that the model switched, and the response will be labeled with the model that answered.

After the switch, the model picker stays on the fallback model for the rest of the conversation. You can switch back to Fable models anytime from the model picker.

Note: If you switch back to Fable models after an automatic model switch, the same Fable safeguards may cause Claude to fall back again if your original request is still part of the conversation. Editing your previous message before retrying often helps.

If the fallback request is also blocked

Opus has its own safety systems. To learn about fallbacks in Claude Opus models, see Why Claude switched models in your conversation with Opus models.

If your request is also blocked on the less capable model, you can edit your message and retry. For cybersecurity specifically, if your use case has a legitimate defensive purpose and is being affected by these safeguards, you can apply for the Cyber Verification Program (CVP) for Opus. Learn more about the Cyber Verification Program.

Manage automatic model switching

Automatic switching is enabled by default the first time you select a Claude Fable model. It stays on by default, with each category’s behavior as described above, and you can turn it off anytime:

  1. Go to Settings > Capabilities (or Config > MODEL & OUTPUT in Claude Code).

  2. Toggle Switch models when a message is flagged off.

With automatic model switching off, a blocked request pauses the conversation instead of switching models. You can then:

  • Edit your message and retry on the same Fable model

  • Send the same message to a less capable model manually
    ​

Usage and billing

Blocked requests are billed differently depending on when the block happens:

  • Blocked before Claude responds: To disrupt coordinated attacks on our safeguards, refusals that arrive before any output are billed when they stop or fall back due to biology, distillation, or frontier LLM development safety classifiers. These are the categories where our false positive rates are lowest as of September 2026. Requests blocked before any output in other categories are not charged.

  • Blocked after Claude starts responding: If a request is blocked midstream, the input tokens and those streamed before the block are charged at the rates of the model that produced them.

  • Fallback requests: If you are opted into automatic model switching, and the conversation switches to the fallback model after a block, the fallback response is charged separately, at the fallback model's rates. We provide a credit to compensate for the cache miss of the fallback request at the time of the request.

Learn more about refusals and fallback.

Give feedback

If your blocked request seems unrelated to one of the classifiers listed above, or if your legitimate work in these areas keeps getting blocked, let us know. Use "Send feedback" to report it. Reports of incorrectly blocked requests help us narrow and improve these safeguards.

Stay tuned for updates

Moving forward, we plan to consider ways to open up allocations for dual-use cyberdefense and biology research. As our safety systems mature, we aim to support legitimate biology and defensive cybersecurity work while keeping strong protections against misuse in place.

We'll share more details about the program, including eligibility and how to apply, as they become available. Watch this Help Center for updates, or sign up for notifications here.

Where automatic model switching applies

Automatic model switching works the same way everywhere you can use Claude Fable 5.2, Fable 5.1, and Fable 5:

  • Claude on the web

  • Claude Mobile

  • Claude Desktop

  • Claude Cowork

  • Claude Code

  • Claude Design

  • Claude for Microsoft 365

  • Claude Tag

Important: If you're using the Claude API, model switching works differently. Automatic switching isn't active by default, and API customers must opt into and configure fallbacks. Until fallbacks are configured, the model will return a 200 response with a stop reason on the API. See the developer documentation for details.

For more information about Fable models, refer to this page: Claude Fable.

Our safeguards are built to match the capabilities of a model. For how safeguards work on Opus models, see Why Claude switched models in your conversation with Opus models. For more information about safeguards on Sonnet models, see Why Claude switched models in your conversation with Sonnet models.

Did this answer your question?