Skip to main content

Restrict verified-domain connectors to your Enterprise

This article explains how to prevent Claude accounts outside your Enterprise organization from connecting certain services, like Gmail and Slack, using an email address on your verified domains. Use the Restrict verified-domain connectors to your enterprise setting to keep company data from reaching personal Claude accounts through connectors.

This setting is available to Owners, Primary Owners, and custom roles with the Identity & Access permission set to Manage on the Enterprise plan. Your Enterprise organization needs at least one verified domain.

How it works

When you turn on Restrict verified-domain connectors to your enterprise, only Claude accounts in your Enterprise organization can connect the supported connectors using an email address on your verified domains. Anyone who tries to make one of these connections from a Claude account outside your Enterprise is blocked. This setting applies to your entire Enterprise. You manage it at the parent organization level, and it applies to all child organizations.

This check relies on the connected service sharing the account's identity during the connection process. For supported connectors, Claude can confirm the email domain of the account being connected and enforce the restriction. When a service doesn't share account identity, Claude can't perform the check and the connection proceeds normally.

This setting applies to the following connectors:

  • Airtable

  • Asana

  • Atlassian

  • Box

  • Canva

  • Figma

  • Gmail

  • Google Calendar

  • Google Docs

  • Google Drive

  • Google Sheets

  • Google Slides

  • HubSpot

  • Linear

  • Microsoft 365

  • Miro

  • Notion

  • Slack

  • Smartsheet

  • Tableau

  • ZoomInfo

You can also view the current list in Organization settings > Organization and access. Contact our support team to request additional connectors.

For example, someone has two Claude accounts: a personal account using their personal email, and a work account using their work email. The work email is on a domain your Enterprise organization has verified.

When the setting is off, they can sign in to Claude with their personal account and connect the Gmail account they use for work. That moves company information outside your organization's controls.

When the setting is on, they can't connect their work Gmail from their personal account. They can still connect it from their work account. That keeps company information inside your organization's controls.


Prerequisites

Before you can turn on this setting, your Enterprise organization must verify your domain.

Turn on the restriction

  1. Scroll to Connector domain restriction.

  2. Toggle on "Restrict verified-domain connectors to your enterprise."

You can turn off this setting at any time. It's separate from domain capture, which can't be reversed once enabled.


What people see when a connection is restricted

If someone tries to make a connection that’s restricted, the connection fails at sign-in with this message:

“This corporate identity belongs to an Enterprise that manages access through their own Claude account. Sign in to your organization's Claude account to use this connection.”

What the setting doesn't do

  • It doesn't restrict connections in the other direction. When the setting is on, people in your Enterprise can still connect services for personal use to their Enterprise Claude account. For example, they can connect their personal Gmail account.

  • It doesn't replace data loss prevention. It's a safeguard against accidentally connecting a work account to the wrong Claude account, not a control against deliberate data movement.

  • It doesn't disconnect existing connections. The restriction applies only to new connection attempts. Connections made before you turned on the setting stay connected.

  • It doesn't notify admins. Only the person attempting the connection sees the message if it fails.


Frequently asked questions

How is this different from domain claiming?

Domain claiming closes existing personal Claude accounts on your domain and lets each person bring what they can into your Enterprise workspace. This setting leaves Claude accounts where they are, and makes it so that only Claude accounts in your Enterprise organization can connect supported connectors using an email address on your verified domains. Learn more about claiming and migrating accounts on your domain.

What should someone do if their connection is blocked?

Sign in to your organization's Claude account and make the connection there. Anyone who doesn't have a Claude account in your organization should contact their admin for access.

Are all connections on a supported connector covered?

Coverage depends on the identity information each service provides. In a small number of cases (for example, some Canva Education (.edu) accounts) the service does not share the identity details needed to apply the restriction, and those connections are allowed as normal. Where the restriction can't be evaluated, the connection is allowed rather than blocked.

Did this answer your question?