We previously ran a promotion that allowed you to use up to 50% of your weekly subscription limit on Claude Fable 5 at no extra cost. That promotion ended on July 19, 2026 at 11:59:59 PM PT, and it applied to Fable 5 only. Claude Fable 5.2 and 5.1 were never part of it.
Fable 5 models all work the same way on your plan. On Max plans, Ultra plans, premium seats on Team plans, and premium seats on legacy seat-based Enterprise plans, all three models are a standard part of your plan. On Pro plans, standard seats on Team plans, and standard seats on legacy seat-based Enterprise plans, all three models run on pay-as-you-go usage credits. This article explains how they work on each plan, how to access them, and what happens when you reach your usage limits.
Claude Fable 5.2, Claude Fable 5.1, and Claude Fable 5 are available on all paid plans (Pro, Max, Ultra, Team, and Enterprise).
Note: For a limited time after the Fable 5.2 launch, subscribers on eligible paid plans get extra Fable usage. Learn more about the Claude Fable 5.2 launch offers.
How Fable models work on each plan
Max and Ultra plans, premium seats on Team plans, and premium seats on seat-based Enterprise plans: Fable models are included as a standard part of your plan. You can use up to 50% of your weekly usage limits on Fable models at no extra cost. They draw from your plan's regular weekly usage limits and use them faster than other Claude models. When you reach your Fable limit, you can keep using Fable models with usage credits, or switch to another model to stay within your plan's usage limits.
Pro plans and standard seats on Team plans: Fable models aren’t included in your plan's usage limits. You can use them with usage credits, which let you pay for usage beyond what your plan includes. Eligible Pro and Team standard seats qualified for a one-time credit when Fable 5 moved to usage credits in July 2026. That credit applied to the Fable 5 change only, and there's no equivalent one-time credit for Fable 5.2 or Fable 5.1. Learn more about the Claude Fable 5 one-time free credits promotion.
Standard seats on seat-based Enterprise plans: Fable models aren’t included in your plan's usage limits. You can use them if your organization has enabled usage credits, which let you pay for usage beyond what your plan includes. Standard seats on seat-based Enterprise plans don't qualify for the one-time promotional credit.
Usage-based Enterprise plans: Access to Fable models is billed at standard API rates. For current per-model pricing, see our API pricing page.
Claude API: Access to Fable models is billed at standard API rates. For current per-model pricing, see our API pricing page.
How to access Claude Fable models
You can access Claude Fable models on:
Claude on the web
Claude Mobile
Claude Desktop
Claude Cowork
Claude Code
Claude Design
Claude for Microsoft 365
Claude Tag
In Claude on the web, Claude Desktop, and Claude Mobile, select “Fable 5.2,” "Fable 5.1," or “Fable 5” from the model picker. In Claude Code, Fable 5.2 requires version 2.1.321 or later, Fable 5.1 requires version 2.1.255 or later, and Fable 5 requires version 2.1.170 or later. To use Fable models in Claude Cowork, you need to be on the latest version of Claude Desktop.
When you reach your Fable usage limit
On Max and Ultra plans, premium seats on Team plans, and premium seats on seat-based Enterprise plans, once you use up to 50% of your weekly usage limits on Fable models, you can continue in one of two ways: keep using Fable models with usage credits, or switch to another Claude model to keep working within your plan's usage limits.
On Pro plans, standard seats on Team plans, and standard seats on seat-based Enterprise plans, Fable models run on pay-as-you-go usage credits from the start, since they aren’t included in your plan's usage limits.
This works the same way across Claude on the web, Claude Mobile, Claude Desktop, Claude Cowork, and Claude Code. Learn more about usage credits.
Frequently asked questions
Why can’t I see Claude Fable models?
Check the following:
You’re on a paid Claude plan. Fable models aren't available on the Free plan.
If you’re using Claude Code, you’re on version 2.1.321 or later for Fable 5.2, 2.1.255 or later for Fable 5.1, or 2.1.170 or later for Fable 5.
If you’re using Cowork, you’re on the latest version of Claude Desktop.
Your organization hasn't enabled the Fable model you're looking for. On Team and Enterprise plans, an owner controls which models are available. On Enterprise plans, Fable 5.2 stays off until an admin enables it. Seven days after launch, it's added to every role that has any Fable model enabled, and any default set to a Fable model moves to Fable 5.2, unless an admin opts out first.
Will this use my regular usage limits?
It depends on your plan. On the Max and Ultra plans, premium seats on the Team plan, and premium seats on the seat-based Enterprise plan, Fable models count toward your plan's usage limits, and you can use up to 50% of your weekly usage limits on Fable models at no extra cost. On the Pro plan, standard seats on the Team plan, and standard seats on the seat-based Enterprise plan, Fable models run on usage credits rather than your plan's usage limits.
Will I get 50% more for my weekly limit for Fable models if I’m on the Max or Ultra plan, Team plan with premium seats, or a seat-based Enterprise plan with premium seats?
No. You can use up to 50% of your weekly limit on Fable models, but your use of other models draws from the same usage limits and you can never use more than your weekly limit. You can track both in your usage settings.
I'm on the Pro or Team plan. Why is Fable 5 no longer included?
The earlier promotion that included Fable 5 in your plan's weekly usage limits ended on July 19, 2026 at 11:59:59 PM PT. On the Pro plan and standard seats on the Team plan, you can keep using Fable 5 with usage credits or by upgrading to the Max or Ultra plan. You may also be eligible for a one-time credit. Learn more about the Claude Fable 5 one-time free credits promotion.
Fable 5.2 and Fable 5.1 work the same way on these plans: outside the limited-time launch offers, neither is included in your plan's usage limits, and neither was part of the earlier promotion.
