# Covered Models

Anthropic may designate certain models as “Covered Models” when they cross capability thresholds that warrant additional safeguards or other treatment. This page lists the models currently designated as Covered Models and describes the data handling, privacy, and access policies that apply to them.

**Note:** These policies apply only to the models listed on this page. All other Claude models continue to operate under your existing agreement and configured retention settings.

## What is a Covered Model?

A Covered Model is a Claude model whose capabilities—for example in software engineering, agentic workflows, scientific reasoning, or cybersecurity — represent a substantial step up from prior generations and create elevated risk if misused. Because some forms of misuse only become detectable across many requests, these models require safeguards that operate over a retained window of usage data rather than on a single request at a time.

Anthropic may designate certain models as "Covered Models" when their capabilities warrant additional safeguards or other treatment. When a model is designated as a Covered Model, it will be added to the list below and the policies on this page take effect for that model on every surface where it is offered.

## Current Covered Models

| **Model**         | **Designation date** | **Status**               | **Availability**                                                                                     |
| ----------------- | -------------------- | ------------------------ | ---------------------------------------------------------------------------------------------------- |
| Claude Mythos 5.2 | November 9, 2026     | Limited availability     | Limited access (approved partners)                                                                   |
| Claude Fable 5.2  | November 9, 2026     | Generally available      | Claude applications, Claude Platform, Amazon Bedrock, Google Cloud Agent Platform, Microsoft Foundry |
| Claude Mythos 5.1 | August 31, 2026      | Limited availability     | Limited access (approved partners)                                                                   |
| Claude Fable 5.1  | August 31, 2026      | Generally available      | Claude applications, Claude Platform, Amazon Bedrock, Google Cloud Agent Platform, Microsoft Foundry |
| Claude Mythos 5   | June 9, 2026         | Limited availability<br> | Limited access (approved partners)                                                                   |
| Claude Fable 5    | June 9, 2026         | Generally available      | Claude applications, Claude Platform, Amazon Bedrock, Google Cloud Agent Platform, Microsoft Foundry |

*We will update this list as new models are designated or as existing designations change.*

## Policies that apply to Covered Models

The following policies apply to every Covered Model listed above, on every platform where it is available (Claude apps, Claude Platform, Amazon Bedrock, Google Cloud Agent Platform, and Microsoft Foundry).

### Data retention

- **30-day minimum retention by default.** Prompts and model completions are retained for at least 30 days and then automatically deleted, unless they are subject to a safety investigation or we are legally required to maintain them. Accordingly, zero data retention is not available in workspaces, Claude Enterprise organizations, or third-party platforms (e.g., Azure Subscriptions) where Covered Models can be accessed. Customers who are eligible for zero data retention can continue to use prior Claude models under their existing settings and agreements. Learn more about data retention practices for Covered Models here: **[Data retention practices for Covered Models](https://support.claude.com/en/articles/15425996)**.

### Use and review of retained data

- **How retained data is used.** Information about how Anthropic uses inputs, outputs, and other information from commercial and consumer plans can be found in our Privacy Center:

  - **[Commercial Customers](https://privacy.claude.com/en/collections/10663361-commercial-customers)**

  - **[Consumers](https://privacy.claude.com/en/collections/10663362-consumers)**

- **Automated review by default.** Retained data is assessed by automated safety systems designed to flag harmful content.

### Security and privacy controls

- **Information security program.** Retained data is protected by Anthropic’s documented information security program, with breach notification in accordance with organizations’ agreements with Anthropic and our Data Processing Addendum.

### Availability and access

- **All surfaces.** These policies follow the model. They apply wherever Covered Models are offered, including third-party cloud platforms.

- **Eligibility.** Some Covered Models (such as Claude Mythos 5) are available only to approved partners under limited access programs. See the table above for current availability.

- **Enablement.** Contact your Anthropic account team to inquire about limited-availability models or grants or our security and privacy controls.

- **BAA customers.** If your organization uses Anthropic’s HIPAA-ready services under a Business Associate Agreement (BAA), see **[Covered Models under Anthropic’s BAA](https://support.claude.com/en/articles/15455031)** for which configurations can access Covered Models as Eligible Services.

## Zero data retention and Enterprise Frontier Safeguards

All commercial customers can use Claude Fable 5.2, Fable 5.1, and Fable 5 today under the standard policies described above. For organizations whose privacy or regulatory obligations make Anthropic-held data retention difficult, we are introducing **[Enterprise Frontier Safeguards](https://www.anthropic.com/news/enterprise-frontier-safeguards)** (EFS), which combines automated safety monitoring with the option to keep retained monitoring data in cloud infrastructure the customer controls. EFS will roll out in phases beginning in Fall 2026.

To make the transition smooth, eligible customers will receive the option to use ZDR with Fable 5.2, Fable 5.1, and Fable 5 for their own internal business applications. This arrangement is available for a limited time, and intended to be a transition to EFS. Anthropic or your cloud provider will contact eligible organizations directly; you can also request consideration using **[this form](https://claude.com/form/enterprise-frontier-safeguards)**.

Certain products built on Claude may extend the option to use ZDR with these models to their own eligible business customers under terms agreed with Anthropic, and we are working to broaden product support over time.

This arrangement affects only the retention and review of stored data. The Usage Policy, real-time safety classifiers, and Anthropic's enforcement systems continue to apply to all traffic, and Anthropic may modify or withdraw the arrangement, including in response to misuse.