Skip to main content

Covered Models under a Business Associate Agreement (BAA)

This article is for organizations that use Anthropic's HIPAA-ready services under a Business Associate Agreement (BAA). It explains which configurations are Eligible Services under the BAA and whether you can access Covered Models. Your organization is responsible for ensuring its use of these services complies with applicable legal obligations. Learn about Business Associate Agreements (BAA) for Commercial Customers and Covered Models.

Important: You can access Covered Models under Anthropic's BAA in these ways:

  • Through the HIPAA-ready API

  • Through Chat on HIPAA-ready Enterprise plans

  • Through Claude Code (local mode) and Cowork (local mode) on HIPAA-ready Enterprise plans, with the HIPAA configuration applied to both products and without zero data retention (ZDR) for Claude Code

Covered Models and data retention

Covered Models, like Claude Fable 5, require 30-day data retention on every platform where they're offered, as part of our safety work, and they can't be accessed from organizations or workspaces with zero data retention (ZDR) enabled. Learn about data retention practices for Mythos-class models.

Access to newly released Covered Models rolls out in stages on subscription and seat-based Enterprise plans, so a model may not appear for your organization right away—no configuration change is needed. Some Covered Models are available only to approved partners under limited access programs.

Coverage at a glance

Each row in the table is a configuration: a product, how you access it, and whether you're using standard retention or zero data retention. The two right-hand columns show whether that configuration is covered under Anthropic's BAA and whether it can access Covered Models.

Note: Coverage under Anthropic's BAA always requires (a) signing the BAA, and (b) accessing Anthropic's products through their HIPAA-ready configurations. For Claude Code, zero data retention also meets requirement (b). Learn about HIPAA-ready API access and HIPAA-ready Enterprise plans.

Product

How you access it

Data retention

Eligible Service under Anthropic's BAA?

Can you access Covered Models?

Chat

Claude Enterprise

Standard retention

✅ Yes

✅ Yes

Claude Code

Claude Enterprise

Zero data retention

Note: ZDR is available for qualified accounts only.

✅ Yes

❌ No

Claude Code in the terminal and in the Code tab of Claude Desktop

Claude Enterprise

Standard retention, with the HIPAA configuration applied to Claude Code (local mode) and Cowork (local mode)

✅ Yes

✅ Yes

Claude Code

Claude Enterprise

Standard retention, without the HIPAA configuration applied to Claude Code (local mode) and Cowork (local mode)

❌ No

✅ Yes

Claude Code

1P API org

Zero data retention

✅ Yes

❌ No

Claude Code

1P API org

Standard retention

❌ No

✅ Yes

Claude Code

3P API (Google Vertex only)*

Standard retention

❌ No

✅ Yes

Cowork in Claude Desktop

Claude Enterprise

Standard retention, with the HIPAA configuration applied to Claude Code (local mode) and Cowork (local mode)

✅ Yes

✅ Yes

Cowork

Claude Enterprise

Standard retention, without the HIPAA configuration applied to Claude Code (local mode) and Cowork (local mode)

❌ No

✅ Yes

Claude API (1P API)

HIPAA-ready API

Standard retention

✅ Yes

✅ Yes

Claude API (1P API)

Regular API

Zero data retention

✅ Yes

❌ No

Claude API (1P API)

Regular API

Standard retention

❌ No

✅ Yes

*Anthropic's BAA doesn't apply to services purchased through a third-party cloud provider. For questions about coverage on these platforms, contact your cloud provider and your Anthropic account team.
​

Requests to a Covered Model from a ZDR-enabled organization or workspace return an error.

How to access Covered Models under the BAA

To access Covered Models in configurations that are covered under the BAA:

  • For API workloads: use a HIPAA-ready API organization. This configuration operates with standard retention, so your applications can access Covered Models, including Claude Fable 5. If your organization doesn't have a HIPAA-ready API organization yet, contact your Anthropic account team to set one up. Note that Claude Code isn't an Eligible Service on a HIPAA-ready API organization. Learn more about HIPAA-ready API access.

  • For Chat: use a HIPAA-ready Claude Enterprise plan. Chat operates with standard retention, so it can access Covered Models with no configuration change. If your organization hasn't activated HIPAA readiness on its Enterprise plan, learn how in HIPAA-ready Enterprise plans.

  • For Claude Code (local mode) and Cowork (local mode): use a HIPAA-ready Enterprise plan with the HIPAA configuration applied to both products. Anthropic keeps requests from both products under standard retention, so members can use Covered Models. Learn how to get the configuration in Use Claude Code (local mode) and Cowork (local mode) on a HIPAA-ready Enterprise plan.

Important: Without the HIPAA configuration applied to Claude Code (local mode) and Cowork (local mode), the BAA covers Claude Code only with ZDR enabled, and Claude Code with ZDR enabled can't use Covered Models unless Anthropic has expressly authorized it for your organization. Without the HIPAA configuration, Cowork isn't an Eligible Service under the BAA. You can use Covered Models in Claude Code or Cowork in those cases, but that use isn't covered under your BAA, so don't submit protected health information (PHI).

How to access Covered Models outside the BAA

To access Covered Models in configurations that aren't covered under the BAA:

  • On a 1P API organization with zero data retention enabled, you have two options:

    • Enable standard retention in a dedicated workspace (Workspace > Manage > Privacy Controls). Your other workspaces keep ZDR. See Data retention practices for Mythos-class models for instructions.

    • Contact your Anthropic account team to remove ZDR from the organization entirely.

  • For Claude Code through Claude Enterprise with zero data retention enabled: Contact your Anthropic account team to change the retention setting or to set up a separate sandbox organization. You can also access Claude Code through a 1P API organization with standard retention. To use Covered Models in Claude Code under the BAA instead, replace ZDR with the HIPAA configuration applied to Claude Code (local mode) and Cowork (local mode). See How to access Covered Models under the BAA in this article.

Note: These configurations are not covered under the BAA. Don't submit protected health information (PHI) through them.

Before you change your configuration

Some organizations may consider setting up a separate, non-ZDR organization to access Covered Models in Claude Code, Cowork, Chat, or API in production. Before you do, keep in mind:

  • On a HIPAA-ready Enterprise plan, the Primary Owner can apply the HIPAA configuration to Claude Code (local mode) and Cowork (local mode) instead of setting up a separate organization. Your Anthropic account team turns it on first. See How to access Covered Models under the BAA in this article.

  • A standard API organization without ZDR or the HIPAA configuration is not an Eligible Service under Anthropic's BAA. Don't submit protected health information (PHI) through it.

  • HIPAA readiness and ZDR cannot coexist on a single 1P API organization. If your organization needs both HIPAA-ready production API usage and ZDR for Claude Code, you'll need separate organization IDs.

  • Cowork in Claude Desktop is an Eligible Service only with the HIPAA configuration applied to Claude Code (local mode) and Cowork (local mode). Without that configuration, don't use Cowork with PHI. The BAA doesn't cover Cowork in the cloud, which isn't available with the configuration applied.

  • If your teams work across multiple organizations with different coverage, you're responsible for ensuring PHI is only submitted through Eligible Services, configured according to the Implementation Guide for HIPAA Entities.

Did this answer your question?