Skip to main content

What are customer-managed encryption keys (CMEK)?

Customer-managed encryption keys are available to eligible organizations on Enterprise plans and the Claude Platform.

A customer-managed encryption key (CMEK) lets your organization provision an encryption key in your own AWS KMS, Google Cloud KMS, or Azure Key Vault and have Anthropic use it to encrypt certain data in Claude, such as your team's chats, projects, and files. You keep full control of the key, and every operation Anthropic performs with your key is recorded in your cloud provider's audit logs. CMEK is optional, and your organization can choose to enable it in place of the default encryption Anthropic provides.

For complete details, including what's encrypted, what's disabled or changed, limitations, and setup guides for each cloud provider, see Customer-managed encryption keys on Claude API Docs.

Did this answer your question?