Skip to main content

Use Claude Cowork on web, desktop, and mobile

Claude Cowork is available on desktop, web, mobile, and in the Claude in Chrome side panel. Your sessions and files live with your Claude account and go where you go, on any device. This article explains how to start a Cowork session and what's available on each surface.

Availability

Claude Cowork is available on paid plans (Pro, Max, Ultra, Team, and Enterprise):

  • Claude Desktop for macOS, Windows, and Linux (beta): All paid plans. Download or update at claude.com/download.

  • Web and Claude Mobile: Pro, Max, Ultra, and Team plans (in beta on Team), and Enterprise plans when an owner enables it.

  • Claude in Chrome side panel: All paid plans. On Enterprise plans, an owner needs to enable Claude in Chrome and Cowork in the cloud. See Claude in Chrome admin controls.

The new Claude experience, which combines chat and Cowork, is available on Pro, Max, and Ultra plans. On Team and Enterprise plans, it's available where Chat and Cowork unified is turned on. If your message box no longer shows "Chat" and "Cowork" options, you have the new experience, and some steps in this article may look different. Learn more in Claude Cowork and chat are one Claude.


Start a Cowork session

On desktop, web, and mobile, chat and Cowork share one home, so you start both from the same place. Find the message box, select "Cowork" in the bottom left corner, then describe your task. To go back to a regular conversation, select "Chat."

If you have the new Claude experience, there's no "Cowork" option to select. Describe your task in any conversation, and Claude takes it from there.

The Chrome side panel works differently. Opening the side panel starts a Cowork session directly, with no selector to switch between chat and Cowork.

  • Web: Go to claude.ai and find the “Home” tab.

  • Mobile: Open the latest version of Claude for iOS or Claude for Android. If you don't see the Cowork option in the message box, update the app.

  • Desktop: Open the latest version of the Claude Desktop app. If you don't see the Cowork option in the message box, update the app. Desktop is the full Cowork experience, where Claude can also use your local files and browser.

  • Chrome: Click the Claude icon in your Chrome toolbar to open the side panel. The side panel starts a Cowork session, so there's no need to select "Cowork" first.

Note: To run a task without using or adding to your memory, turn off "Memory" in the "+" menu before you start the task.


How Cowork in the cloud works

When using Cowork in the cloud, Claude's work runs on Anthropic's servers instead of your computer, and your sessions and files are saved to your Claude account. This changes what Cowork can do:

  • Work continues in the background. Close your laptop and Claude keeps going.

  • Scheduled tasks run with no device online.

  • The same sessions and files are available on desktop, web, and mobile.

  • On Pro, Max, and Ultra plans, new sessions run in the cloud on every surface. Tasks you started on your computer before October 6 stay there so you can finish them.

There’s no setting to choose where a task runs on Pro, Max, and Ultra plans.

For details on how cloud and local sessions are isolated and what each can access, see Claude Cowork architecture overview. For safety guidance, see Use Claude Cowork safely.


What changed for Pro, Max, and Ultra plans on October 6

On October 6, 2026, new Cowork tasks on Pro, Max, and Ultra plans run in the cloud. The Only on your computer option in Settings > General was removed. If you were still set to run Cowork only on your computer, you’re moved to the cloud the next time you open the desktop app, and you’ll see a notice. There’s nothing to set up, and you can’t switch back.

Tasks you already started on your computer stay there, and you can keep working on them until they're done. Each one shows a banner saying it runs only on this computer.

Your folders stay on your computer. Claude reaches only the folders you've connected, through the desktop app, and only while it's open. When a task needs a file in the cloud, Claude fetches a copy of just that file. When you delete a session, the copies Claude fetched are deleted too, per our data retention practices. Whether your conversations are used to improve Claude follows the Help improve our AI models setting in Settings > Privacy.

Scheduled tasks you created on your computer move to the cloud automatically. New scheduled tasks run in the cloud. See Schedule recurring tasks in Claude Cowork.

If you want tasks to run on your computer

For new tasks that run only on your computer, use Claude Code in the desktop app. It runs on your computer and keeps your folders and history there. Get Claude Code desktop. To bring a Cowork task with you:

  1. Open the task and select “Download task data.”

  2. Unzip the download and open the folder in Claude Code.

  3. Run /port-task-data to pick up with your context.

To keep a copy of everything, select “Export your Cowork data” on the card on the desktop home.

If you use Claude at work and at home and want them separate, use a separate account for each. Shared logins aren't supported.


What's available on each surface

Here's what you can use on each surface:

Feature

Desktop

Web

Mobile

Start, steer, and review tasks

✅

✅

✅

Resume a session started on another surface

✅

✅

✅

Connectors

✅

✅

✅

Skills and plugins

✅

✅

✅

Preview files Claude creates

✅

✅

✅

Scheduled tasks

✅

✅

✅

Projects

✅

✅

✅

Live artifacts (created before August 19, 2026)

✅

Artifacts (created August 19, 2026 or later)

✅

✅

Local file access

✅

✅*

✅*

Browser use

✅

✅*

✅*

Computer use

✅

✅*

✅*

A few notes on the table:

  • *Local file access, local connectors, browser use, and computer use from web and mobile work through the Claude Desktop app. A cloud session can read and write files in folders you've connected on your computer only while the desktop app is open on that computer. If the app is closed, the session keeps running but can't reach your local files.

  • Projects are available on every surface. From a project you can start a chat or a Cowork session, and Claude uses the project's knowledge as context. Projects tied to a local folder support Cowork sessions on desktop only, and Cowork won't change a project's contents, so add anything you want to keep to the project yourself. For more information, see Organize your tasks with projects in Claude Cowork and Use live artifacts in Claude Cowork.

  • Artifacts created on or after August 19, 2026 are available on the desktop app and web. Live artifacts created before that date are available on the desktop app only. For more information, see Use artifacts in Claude Cowork.

  • Local connectors and plugins that include local MCP servers work through the desktop app only.

  • Scheduled tasks run in the cloud, so they no longer need your computer to be awake. For more information, see Schedule recurring tasks in Claude Cowork.

  • Computer use is available on Pro, Max, and Ultra plans. On Team and Enterprise plans, computer use is in beta and rolling out to organizations gradually. It doesn't work in tasks started with the "Cowork" option. It works in the new Claude experience once an owner turns it on. For more information, see Let Claude use your computer in Cowork.

What requires the desktop app

Some capabilities reach things on your computer, so they need the Claude Desktop app open on your machine, even when your session runs in the cloud:

  • Local file access. Claude reads and writes files in folders you've connected on your computer. A session in the cloud reaches these files only while the desktop app is open, only for folders you've connected, and with the permissions you've already set.

  • Local connectors. This includes plugins using those connectors.

  • Browser use. On desktop, Claude uses a browser built into the Claude Desktop app by default, or your own Chrome browser through Claude in Chrome if that's your preferred browser. When the desktop app is online, the built-in browser is also available in Cowork on web or mobile. A session started on desktop can be steered from web or mobile while the desktop app stays open. In the Chrome side panel, Claude can read the tab you're on without the desktop app. Claude driving a browser as part of a task still needs the desktop app open. Learn more in Use the built-in browser in Claude Cowork.

  • Computer use. Claude clicks, types, and navigates your screen directly.

Move between surfaces

When using Cowork in the cloud, sessions follow your account, so you can switch surfaces mid-task:

  1. Start a task on any surface.

  2. Open the same session from another surface to check progress, answer Claude's questions, or redirect the work.

  3. Pick up the finished output wherever you are.

For example, start a task in the Chrome side panel while you're looking at a dashboard, then pick it up on desktop to work with the downloaded files.

When Claude finishes a task or needs your input, you'll get a notification on your phone. To get started, see Get started with Claude Cowork.

Did this answer your question?