This article explains how Enterprise-managed auth works and how admins can authorize connectors for their organization, either through their identity provider or directly with Claude-issued auth With Enterprise-managed auth, you authorize a connector once for your entire organization, and your team inherits access automatically on first login.
Enterprise-managed auth is available for Team and Enterprise plans on Claude. IdP-managed auth is generally available, and Claude-issued auth is in beta.
What is Enterprise-managed auth?
Enterprise-managed auth is an authorization and authentication model for connectors in Claude. Instead of having every person authenticate each connector individually, admins provision connector access centrally.
Each connector uses one of two identity sources:
IdP-managed: Your identity provider relies on single sign-on (SSO) being enabled on Claude and the connector. With that in place, the IdP signs the user into the connector.
Claude-issued (beta): Claude can indicate to the connector which user signed into Claude, and use that information to to the connector, under an issuer URL that’s unique to your organization. You don’t need an identity provider or SSO.
Once you enable a connector for your organization, your team gets it automatically the first time they log in. With IdP-managed auth, identity is inherited from their existing identity provider groups and roles. With Claude-issued auth, users are matched at the connector by email address.
What you control
You decide which connectors are enabled, which groups or roles get them, and at what access level:
Auth connectors once for your organization, and access is given to your team automatically.
Use role-based permissions to choose exactly which roles get each connector, so different teams get the access that fits their work. See Choose which roles get managed auth below.
Choose which permissions Claude can request when members connect through your identity provider, and narrow that further for individual roles.
Revoke access. With IdP-managed auth, deprovisioning someone in your identity provider removes their connector access at the same time. With Claude-issued auth, removing someone from your Claude organization stops Claude from signing them in. Remove them from the connected service as well.
Require that a connector only ever connects through managed authorization so personal accounts stay out of work tools.
Note: Each connector, and your identity provider if you use one, is operated by a third party under its own terms. With IdP-managed auth, Claude relays the authorization your identity provider issues, and access decisions, scoping, and the data each connector can reach are governed by your identity provider’s policies and the connected service’s permissions, not by Anthropic. With Claude-issued auth, Claude signs the sign-in for current members of your organization.
At your instruction, Anthropic sends each member's email address and a unique identifier to the connector. Claude checks organization membership only, not SSO, MFA, or the connector's own sign-in rules. Access decisions, scoping, and the data each connector can reach are governed by your Claude settings and the connected service's permissions.
Token lifetimes and lifecycle are managed by the connected authorization server and, with IdP-managed auth, your identity provider. Existing sessions end when the connector’s access token expires or is revoked.
Choose which roles get managed auth
When you set up Enterprise-managed auth for a connector, you choose which roles inherit the connector when you set up role-based permissions. You can use role-based permissions to pilot a connector with a specific team before turning it on for your whole organization.
Go to Organization settings > Connectors and select a connector.
On the Configuration tab, click "Set up" next to Managed authorization.
On the Connect step, choose an Identity source:
IdP-managed: Confirm your identity provider connection. Follow the setup guide to configure Enterprise-managed auth for this connector in your identity provider, and to enable managed auth in the connector's own admin settings. Click "Run test" to confirm the connection works.
Claude-issued: Follow the steps in Set up Claude-issued auth below.
On the Roles step, select who should get this connector automatically.
User, Admin, Owner, Primary owner: your organization's built-in roles, as a group.
Any custom role, selected individually.
To pilot a connector with one team, select only that team's custom role and leave the built-in roles unchecked. Members on the User, Admin, Owner, or Primary Owner role won't get the connector until you come back and add that option.
On the Scopes step, choose which permissions Claude can request when members connect. These apply to every role you selected. To narrow permissions for a specific role, use that role's Connectors tab instead (see below).
Click "Save & turn on."
Once set up, the connector's Configuration tab shows its current state: Applied roles lists which roles connect through managed authorization, and Scopes shows what's granted. To expand a pilot, click "Edit" next to Applied roles and add "User, Admin, Owner, Primary owner" or more custom roles.
Note: Browser sign-in and Managed authorization can be on for a connector at the same time. When they are, Claude tries Managed authorization first and prompts the user to sign in individually if that fails, so members aren't locked out while an identity provider issue gets resolved.
Connector settings inside a custom role
You can also start from a role in Organization settings > Roles instead of a connector. On a custom role's Connectors tab, How members connect controls how that role's members authenticate, across every connector at once, or per connector:
Individually: members sign in with their own accounts.
Managed authorization: members connect through the identity source set for each connector.
Set per connector: choose individually for each connector.
Use Claude-issued auth
With Claude-issued auth, Claude sends a signed assertion to the connector, under an issuer URL that’s unique to your organization. The connected service uses this URL to confirm that Claude signed the sign-in for a current member of your organization, so the service has to list it as a trusted issuer.
You don’t need an identity provider or SSO, although we still recommend enforcing SSO for your Claude organization. Claude checks organization membership only, not SSO, MFA, or the connector's own sign-in rules.
Note: Claude-issued auth is in beta.
Before you start
A supported connector: Only connectors whose provider supports Claude-issued auth can use it. See Connectors below.
An admin of the connected service: You need someone who can add a trusted issuer to your workspace. This might be you.
Matching email addresses: Users are matched by email, so each user’s Claude email must match the email on their account in the connected service.
The provider’s own requirements: Some providers have their own requirements, such as SSO on their side. Check the provider’s setup guide.
Each connector uses one identity source at a time. You can switch later on the same setup screen.
Set up Claude-issued auth
Set up Claude-issued auth once for each connector.
Go to Organization settings > Connectors and select a connector.
On the Configuration tab, click "Set up" next to Managed authorization.
On the Connect step, select "Claude-issued" under Identity source.
Copy the issuer URL.
In the connected service’s admin console, add the URL as a trusted issuer for your workspace. Follow the provider’s setup guide, linked from the Connect step. If you’re not an admin of that service, share the URL and the guide with someone who is.
If the connected service gives you a workspace or tenant ID, paste it into the tenant field in Claude.
Back in Claude, click "Test connection" to run the connection test, then click “Enable and continue.”
Choose who gets the connector. All roles get it by default.
If the test fails, check that the issuer URL is trusted in the correct workspace, that the tenant ID is correct, and that the workspace has an account with your email address.
To turn off Claude-issued auth, open the connector’s Managed authorization settings and choose "Disable." Users then connect to the service themselves.
What users see
The connector is already connected the first time a user needs it, with no sign-in page or consent screen. A user whose email doesn’t match an account in the connected service isn’t connected automatically and sees the usual Connect prompt.
Before you announce the connector to your organization, ask two or three users to confirm that it’s connected and run a real request.
When someone leaves your organization
Claude only signs for current members of your organization. When you remove someone, Claude stops signing them in to connected services, but access already granted at a service lasts until it expires. Remove them from each connected service before that email address is reused, or a new person with that address could be signed in to the old account.
If you use directory sync (SCIM), check that the person no longer appears in your member list. Claude removes a member when your directory deletes them, but not when your directory only suspends them or marks them inactive.
What works with Enterprise-managed auth
Enterprise-managed auth works with the connectors your teams use day to day. With IdP-managed auth, your identity provider controls who gets access. With Claude-issued auth, Claude signs in current members of your organization.
Identity providers
IdP-managed auth requires SSO with a supported identity provider. Okta is supported, with more identity providers coming soon. See Okta’s documentation for more details.
Claude-issued auth doesn’t use an identity provider, so no identity provider setup is needed.
Connectors
Currently, you can provision these connectors through Enterprise-managed auth:
Amplitude (see Amplitude’s documentation)
Asana (see Asana’s documentation)
Atlassian (see Atlassian’s documentation)
Canva (see Canva’s documentation)
Crossbeam
Datadog (see Datadog’s documentation)
Figma (see Figma’s documentation)
Granola (see Granola’s documentation)
Linear (see Linear’s documentation)
Lovable (see Lovable’s documentation)
Monday.com (see Monday’s documentation)
Notion (see Notion’s documentation)
Slack (see Slack’s documentation)
Supabase (see Supabase’s documentation)
Unblocked
Claude-issued auth works only with connectors whose provider supports it. The beta includes: Amplitude, Apollo.io, Atlassian, Datadog, Dropbox, Figma, Granola, HubSpot, Linear, Mixpanel, Notion, PagerDuty, Semrush, and Supabase.
Any MCP provider can add support for Enterprise-managed auth. See Enterprise-Managed Authorization for more details.
Personal connectors
Your team can still add personal connectors on top of what you provision. Enterprise-managed auth handles the connectors you enable for your organization, while individuals can connect additional services for their own use.
