Skip to main content

Child safety guidance for developers

Our commitments to child safety

Anthropic takes a Safety by Design approach to child safety. We are signatories to Thorn and All Tech Is Human’s Safety by Design principles for generative AI and report on our progress in the Transparency Hub. In practice, this means that we apply safety training designed to make our models refuse requests that sexualize or endanger minors, operate detection and monitoring systems across our services, and report apparent CSAM and other forms of child exploitation to the National Center for Missing & Exploited Children (NCMEC). Our first-party consumer services are restricted to users 18 years and older, and Claude does not produce photorealistic image or video output.

These protections apply across our platform. Because you control your product's design, user base, and content flows, you are best positioned to address risks specific to your deployment.

Your obligations under Anthropic's Usage Policy

All developers building on Anthropic's API are required to comply with our Usage Policy, which prohibits using our products or services to compromise children's safety. This includes, among other things, creating, distributing, or promoting CSAM, including AI-generated CSAM; facilitating grooming, trafficking, sextortion, or other exploitation of a minor; and sexualizing minors in any context, including fiction or roleplay.

These obligations apply regardless of your platform's size or use case. While you may already prohibit this activity, your end users or customers may upload CSAM, elicit sexualized content involving minors, or use outputs to facilitate grooming or sextortion. You are responsible for implementing appropriate safeguards against these risks on your deployment. We monitor API usage for violations of the Usage Policy and take enforcement action consistent with our policies and legal obligations.

Additionally, if your product allows minors to interact directly with our models, please refer to our Guidelines for Organizations Serving Minors, which sets out the additional safeguards Anthropic requires for that audience. This guidance covers a range of possible measures, including but not limited to age verification systems, content moderation and filtering, monitoring and reporting mechanisms, and regulatory compliance and disclosure requirements.

Whether you've received a notification from Anthropic about prohibited content or are proactively building out your safeguards, the resources below can help you get oriented in standing up detection, reporting, and response infrastructure appropriate to your platform.

Building a child safety program

There is no single correct architecture for a child safety program. The viable approach depends on your platform; its size; the surfaces where users can engage, submit, or generate content; and your jurisdiction. Many platforms have already built prevention and response capabilities suited to their own contexts, and the field has developed shared guidance, tooling, and reporting infrastructure that newer programs can draw on. The organizations below offer resources that many platforms use as a starting point. Anthropic does not require you to use any specific vendor or program.

Design principles. Thorn and All Tech Is Human have published Safety by Design for Generative AI, a set of principles and practical mitigations for preventing child sexual abuse across the develop, deploy, and maintain phases of an AI product. Anthropic is a signatory to these principles, and we encourage developers building on our models to consider them when designing their own safeguards.

Detection & blocking services. If your deployment allows users to upload or generate images or videos, or interact with other users, you can implement detection on your own infrastructure. Organizations may choose to build custom classifiers tailored to their threat model, though for many, a vendor or partner solution may be the more practical path. There are several providers that offer hash-matching, image, video, or text classifier solutions. For example, one widely deployed option is Thorn's Safer, which provides hash-matching against known CSAM and classifiers for novel material and grooming signals. The Internet Watch Foundation (IWF) offers its member companies a suite of services for detecting, blocking, and responding to CSAM on their platforms, including hash lists and a URL blocklist. The Tech Coalition's Pathways program (described below) can help companies evaluate and access detection options suited to their platform.

Program development and operational guidance. The Tech Coalition is an industry alliance focused on preventing online child sexual exploitation and abuse. Its free Pathways program is designed for startups and small to mid-sized platforms and provides templates for building a child safety program, guidance on CSAM detection and NCMEC reporting, insight into global regulatory requirements, and support on emerging risks such as financial sextortion and AI-generated harms. Anthropic is a Tech Coalition member. You can contact the Tech Coalition team for an initial consultation.

Reporting. US-based platforms with actual knowledge of apparent CSAM are legally required to report to NCMEC's CyberTipline. Platforms can register with NCMEC to gain access to the CyberTipline reporting system, and NCMEC publishes additional legal resources on reporting obligations. Platforms operating in other jurisdictions should consult local reporting requirements; INHOPE maintains a directory of national hotlines. As you build your program, consider incorporating logging for the purposes of transparency reporting.

This page is provided for informational purposes only and does not constitute legal advice or endorsement by Anthropic. Consult your own legal counsel regarding your specific obligations.

Did this answer your question?