# What is Claude Tag?

**[Claude in Slack](https://claude.com/product/tag)** switched over to the new Claude Tag experience on August 3, 2026. To integrate Claude and Slack, use Claude Tag instead. Learn how to **[set up Claude Tag](https://claude.com/docs/claude-tag/admins/setup-overview)** or **[migrate from the earlier Claude in Slack](https://claude.com/docs/claude-tag/admins/migrate-from-earlier)**.

Claude Tag is a new way to work with Claude: tag @Claude into a conversation and it takes on real work, using your organization's tools and the shared context around it. Claude works under its own identity, builds context by remembering relevant information from the channels it’s in, and can follow up on its own.

Claude Tag is available on Team and Enterprise plans in beta. Claude Tag works in Slack today.

It’s how we’ve brought Claude’s capabilities directly to Slack, bringing AI assistance into your team’s workspace. This integration allows you to work with Claude without leaving Slack through three convenient surfaces:

- **Channel tagging:** Tag @Claude in any channel to hand it a task, and follow along as it works in the thread.

- **Direct message with Claude**: Start a private conversation with @Claude.

- **AI assistant panel**: Click the Claude icon in Slack's AI assistant header to open a panel on the right side of your Slack window, allowing you to access Claude from anywhere in the Slack app.

When you tag @Claude in a channel, Claude works through the task while the whole exchange stays visible to everyone in the channel. Everyone in a channel works with the same Claude, so anyone can steer it or pick up where it left off. Claude can also check in on its own, like posting when a job finishes or tagging you when a thread stalls. To learn more, see the **[Claude Tag overview](https://claude.com/docs/claude-tag/overview)**.

In direct messages and the assistant panel, Claude has the capabilities you've enabled in your own Claude account, like web search and your connected tools. Channel tagging works differently: Claude acts under your organization's identity, using the tools and access an admin set up for that channel, and the work is billed to your organization rather than to you.

---

## Set up Claude Tag

After the Claude app is installed, a Primary Owner or Owner sets up Claude Tag: provision Claude's identity, connect your organization's tools and repositories, and choose which channels Claude Tag can work in. People on your team don't need to set up anything individually once a channel is ready. For the full walkthrough, see the **[Claude Tag setup guide](https://claude.com/docs/claude-tag/admins/setup-overview)**.

**Important:** Only a Primary Owner or Owner can set up Claude Tag's access and channels. The Admin role can't.

---

## Control who can use Claude Tag

In **Organization settings > Claude Tag**, Member Access has three modes: open to anyone in the Slack workspace, open to any member of your Claude organization, or only members whose role allows it. The third option is role-based access and is available on the Claude Enterprise plan. To restrict by role, set Member Access to "Only members whose role allows it" and grant the "Claude Tag in Slack" capability to a custom role. This setting applies to both channel mentions and direct messages. To set member access, see **[Restrict where Claude Tag operates](https://claude.com/docs/claude-tag/admins/restrict-access)**.

[https://www.youtube.com/embed/JhipXUs1Y98?rel=0](https://www.youtube.com/embed/JhipXUs1Y98?rel=0)

## Manage spend limits for Claude Tag

Claude Tag is consumption-based, so spend is based on usage rather than the number of people. As a Primary Owner or Owner, you control it from the usage settings in your admin console.

- **Organization-wide limit:** a hard cap on total Claude Tag spend across every channel. Spend can't exceed it.

- **Per-channel limits:** set a limit on any individual channel, on top of the organization-wide cap. New channels inherit a default limit.

- **Threshold alerts:** admins are notified at 75% and 95% of any limit.

- **Usage analytics:** a per-channel spend breakdown lives on the same page.

**Note:** Work that would go over a limit is declined, never silently cut short. A blocked user can request more from their admin without leaving Slack, and the alert says whether the limit or the available balance caused the block.

Tagging Claude in a channel is billed to your organization. Direct messages are billed to your own Claude account instead.

To set limits, see **[Set spend limits for Claude Tag](https://claude.com/docs/claude-tag/admins/restrict-access#set-spend-limits)**.

## Set access and permissions for Claude Tag

You decide what Claude Tag can reach by setting credentials and repository access at three levels. Each level inherits the permissions and memory of the one above it.

- **Organization-wide:** credentials and repositories that apply everywhere Claude Tag is installed.

- **Workspace:** access that applies to every public channel inside a Slack workspace. Inherits organization-wide permissions and memory.

- **Private channel:** extra credentials or repositories on top of what the workspace already grants. Use a private channel to keep sensitive connections to a smaller group. For example, a channel set up for legal work keeps its tools and memory separate from an engineering channel.

To configure access, see **[Claude Tag identity and access](https://claude.com/docs/claude-tag/concepts/agent-identity)**.

### Channels with guests

Channels that include Slack guests have a separate **Allow Claude to respond to guests** setting that controls whether Claude responds there, and what access Claude has when it does. Choose **Restrict** (the default, which blocks Claude from those channels entirely), **Channel only** (Claude replies, but while a guest is present it runs with channel-only access), or **Allow** (Claude replies with the full access configured for it, as in any other channel). For the full guide, see[**Restrict guest channels**](https://claude.com/docs/claude-tag/admins/restrict-access#restrict-guest-channels).

## Review memory and activity for Claude Tag

Claude Tag keeps context per channel and per workspace. Owners can view, edit, and delete that memory.

An Activity page in **Organization settings > Claude Tag > Activity** lists every scheduled and one-time task across your organization in addition to all network calls made using Agent Identity. Only Owners can open this page. Each action is also traceable in the tool where it happened: posts come from the Claude app in Slack, and commits and pull requests show the Claude GitHub App as the author with a link back to the Slack thread that started them. In any channel, you can ask "@Claude what triggers do you have set up here?" to see and turn off standing work.

---

## Privacy and data

### Data storage

Your Slack conversations with Claude remain separate from your Claude history, keeping work organized across platforms.

### Data visibility

- Conversations initiated in Slack are not visible in **[your Claude chat history](https://claude.ai/recents)**.

- Conversations initiated in the Claude web app are not accessible in Slack.

- Each platform maintains separate conversation histories.

### Data deletion

- Conversations are automatically deleted from Claude within 30 days if you disconnect the integration or uninstall the app.

- Your conversations in Slack follow your organization's Slack retention policies.

### Claude Tag memory

Claude Tag remembers context to do its work, so channel and workspace memory is retained rather than discarded after each task. Memory and activity respect channel boundaries, and admins can review or delete what Claude remembers. Channel work is attributed to your organization's Claude identity, while work done in a direct message runs on your own account.

---

## Frequently asked questions

### How is Claude Tag different from the Claude in Slack I already use?

Claude Tag is the next generation of that experience, in the same place. The familiar ways of working still apply, and Claude can now do more: it remembers context across days, schedules its own follow-ups, checks in proactively, and acts under its own identity. An organization’s Primary Owner or Owner opts your organization in to move over.

### Who can set up Claude Tag, and who pays for it?

Only an organization's Primary Owner or Owner can set up Claude Tag's access and channels. Tagging Claude in a channel is billed to your organization. Direct messages are billed to the person’s own Claude account instead.