Skip to main content

Set break reminders and quiet hours

Break reminders and quiet hours are optional controls you can enable in your Claude settings. A break reminder gives you a gentle nudge after you’ve spent a set amount of time with Claude in a day. Quiet hours add light friction during windows you’ve set aside for something else. Neither is a hard lock, so you can always continue past them.

Break reminders and quiet hours are in beta on Free, Pro, Max, and Ultra plans. You set them in Claude on the web or Claude Desktop, and they apply across the web, Claude Desktop, and Claude Mobile.

Set a break reminder

  1. Go to Settings > Wellbeing (or Settings > Time and focus in the older Settings layout).

  2. Under Break reminders, use the dropdowns to choose how much daily time with Claude should pass before you get a nudge.

When you reach the amount you set, Claude shows a reminder. You can stop, snooze it, or dismiss it and keep going.

Set quiet hours

  1. Go to Settings > Wellbeing (or Settings > Time and focus in the older Settings layout).

  2. Under Quiet hours, click the days of the week you want quiet hours to apply.

  3. Choose the start and end times for those days.

If you open Claude during your quiet hours, you’ll see a reminder that you set this time aside. Choose “Continue” to proceed or come back later.

Change or remove a setting

Return to Settings > Wellbeing (or Settings > Time and focus in the older Settings layout) to edit your break reminder or quiet hours. To remove a break reminder, clear the dropdowns. To remove quiet hours from a day, click that day to deselect it.

How these relate to your monthly recap

In the older Settings layout, these controls also appear as a "Set quiet hours and breaks" link on your monthly recap (Settings > Reflect), but they work independently. You can set them without ever opening your recap, and turning the recap off doesn't clear them. Learn more about the monthly recap.

Note: Break reminders and quiet hours are boundaries you choose for yourself. They’re separate from your plan’s usage limits. For information on plan usage, see How do usage and length limits work?

Did this answer your question?