Skip to main content

Manage model access for your organization

This guide explains how to control which Claude models members of your organization can use, and how to cap the effort level members can select on each model. Model access and effort limits can be set for your whole organization or for specific custom roles.

Model access settings are available for Enterprise plan organizations. Primary Owners, Owners, and members whose custom role grants the Identity & Access permission can manage them in Organization settings > Models.

To set the model new conversations start on, see Set a default model for your organization.


How model access works

Model access and effort limits are determined at two levels:

  • Organization level: each model is enabled or disabled for everyone in your organization. Disabling a model here removes it for every member, including Owners and Admins. You can also set a maximum effort level for each enabled model, which applies to every member.

  • Custom role level: for members on custom roles, each role grants access to a subset of the models enabled at the organization level. A role can also cap the maximum effort level members can select on each model, at or below the organization's cap for that model.

The organization setting is the ceiling. A role can't grant access to a model that's disabled for the organization, and a role can't allow an effort level higher than the organization's cap. When the feature first becomes available, every model is enabled and set to its highest effort level at both levels, so nothing changes for your members until you adjust these settings.

Note: Haiku models are always available to every member and can’t be disabled. This guarantees members always have at least one model to fall back to.

Who each level affects

  • Disabling a model or capping its effort level at the organization level affects every member, including Primary Owners, Owners, Admins, and Users.

  • Role-level model access and effort limits affect only members whose role is set to "Custom." Members with the User, Admin, or Owner roles can use every model enabled at the organization level, up to the organization's effort cap for that model.


Enable or disable a model for your organization

  1. Under Model access, find the model you want to change.

  2. To enable a model, switch the toggle next to it on, then click the role dropdown to select the roles that can access it.

  3. To disable a model, click the role dropdown and deselect the roles before switching the toggle off.

  4. Click "Save."

If any custom role uses the model you’re disabling as its default, you’ll be prompted to change that role’s default before the change can be saved.


Limit the maximum effort level for your organization

Effort limits determine how much computation members can apply per response on each model. Higher effort levels produce more thorough responses but consume more usage. An organization-level effort cap applies to every member and is the highest level any custom role can allow.

  1. Under Model access, find the model you want to change.

  2. Click the effort level dropdown to select the maximum level.

  3. Click "Save."

If any custom role has an effort cap higher than the new organization cap for that model, the role's cap is lowered to match. Members see only effort levels at or below the organization cap in their model menu. Available effort levels differ depending on the model, and some models don't support effort level settings at all. For an explanation of each level, see Change the model, effort, and thinking settings.


Set model access for a custom role

  1. Click the role you want to edit, or click “Add role” to create one.

  2. Select the "Models" tab.

  3. Under Model access, switch each model on or off. Models disabled at the organization level appear but can’t be enabled until you turn them on for the organization.

  4. Click “Save.”

Only models the role grants access to can be selected as that role’s default model.


Limit the maximum effort level for a custom role

Effort limits determine how much computation members on a role can apply per response on each model. Higher effort levels produce more thorough responses but consume more usage. A role's effort cap can't be higher than the organization's cap for that model.

  1. Click the role you want to edit.

  2. Select the "Models" tab.

  3. Next to a model, click the gear icon and choose a level.

  4. Click "Save" to save your changes.

Members on the role see only effort levels at or below the cap in their model menu. Note that available effort levels differ depending on the model, and some models don’t support effort level settings at all. For an explanation of each level, see Change the model, effort, and thinking settings.


How access combines across multiple roles

If a member belongs to multiple groups with different custom roles, model settings combine like other role permissions:

  • Model access is additive. The member can use every model granted by any of their roles, as long as it’s enabled at the organization level.

  • Effort limits take the highest cap. For each model, the member gets the highest maximum effort level any of their roles allows, never exceeding the organization's cap for that model.

For how default models are chosen across multiple roles, see Set a default model for your organization.

For details on creating roles and assigning them to groups, see Manage custom roles on Enterprise plans.


What users see

In every covered product, the model picker shows only the models the member has access to. Effort levels above the organization's cap, or above a role's cap, don't appear in the effort menu.

Model availability also depends on the product. Each product supports a different set of models, so an enabled model appears only in the products that support it.

If you disable a model a member is using in an open conversation or session, that conversation falls back to the member's default model the next time they open it. If the member sends a message while you're making the change, they'll see an error that the model isn't available and be prompted to switch. If you lower a model's effort cap while a member has a higher level selected, their next message on that model uses the new maximum.


Where model access settings apply

Model access settings are enforced across these products:

Product

Model access settings apply

Chat (web, desktop, mobile)

✅

Claude Cowork

✅

Claude Code (terminal, cloud sessions, desktop)

✅ CLI version 2.1.199 or later

Claude for Microsoft 365

✅

Claude Tag

✅

Claude Design

✅

Claude in Chrome

Not yet supported

Claude Security

Not yet supported

Note: Members on Claude Code CLI versions earlier than 2.1.199 still see disabled models and effort levels in the picker, but requests using them are rejected.

Model access and Claude Code managed settings

If your organization also configures Claude Code through managed-settings.json, the availableModels setting and model access work together. In Claude Code CLI and IDE, members see only models that appear in availableModels and are enabled by their model access settings—a model removed by either one is unavailable.

Managed settings for models apply only to local Claude Code sessions in your terminal or IDE, not to cloud sessions or to Claude Code in Claude Desktop. For consistent behavior across all Claude Code surfaces, we recommend using model access settings alone. For more on managed settings, see Claude Code settings.

Did this answer your question?