# Using Claude for Legal Work: Privilege, Confidentiality, and How to Think About Configuration

Lawyers and legal teams increasingly want to use Claude for research, drafting, contract review, and litigation prep. One of the most common questions we hear is some version of: *can I do that without putting privilege or client confidentiality at risk?* We think the answer is yes, with the right configuration and the right practices—and we want to be transparent about both how Claude is built and where the law currently stands.

This is Anthropic's perspective on our own products and the public record; it isn't legal advice, and the right answer for your practice depends on your jurisdiction, your clients, and your matters.

## The legal profession has been here before—mostly.

When email and cloud storage arrived, bar regulators initially worried that routing client confidences through a third party's servers was a confidentiality problem. The consensus that emerged—ABA Formal Op. 99-413 on email, the state cloud opinions of 2010-12, ABA 477R, and the 2012 amendments to Model Rules 1.1 and 1.6—was that lawyers may use these technologies with reasonable care in selecting and supervising the vendor. Generative AI is following the same arc: ABA Formal Op. 512 (2024) and the state and local bar opinions since (Florida, D.C., New York City, Pennsylvania, Texas, Oregon, Alaska, among others) apply the existing duties—competence, confidentiality, supervision, and verification—rather than prohibiting use.

## Where the courts are.

The first widely-discussed decision, *United States v. Heppner* (S.D.N.Y. Feb. 2026), held that a criminal defendant's *own* use of a consumer AI account—without his lawyers' involvement—wasn't privileged work product. The court's reasoning turned on the consumer privacy terms and the absence of attorney direction; it said nothing about lawyers using enterprise tools, and its citations to *United States v. Adlman* and *United States v. Kovel* left open that an enterprise-level AI used at an attorney's direction may be privileged.

While *Heppner* declined to find attorney-client privilege or work product in the absence of attorney involvement, subsequent decisions have gone the other way in the context of both pro se litigants’ and attorneys’ use of AI. *Warner v. Gilbarco* (E.D. Mich.), *Morgan v. V2X* (D. Colo.), *Tate Group Automotive v. Legacy Automotive Capital* (Tex. Bus. Ct.), and *Assini v. Hayward* (N.Y. Sup. Ct.) each held that AI-assisted litigation preparation is protected work product and that disclosing inputs to an AI tool does not, by itself, waive that protection. *Morgan* in particular approved protective-order language permitting parties to upload confidential information into an AI tool where the provider is contractually barred from training on, retaining, or disclosing confidential data beyond what's necessary to render the service. Likewise *Warner* emphasized that work product protection can be waived by disclosure to an adversary, but typically is not waived by disclosure to a third party subject to a duty of confidentiality. We think that's the right line—and it's the line our commercial terms are built around.

Work-product protection is generally tied to litigation, and its scope varies by jurisdiction. For work that isn't litigation-related, the focus would be on attorney-client privilege, where it applies, plus our contractual no-training and confidentiality commitments—neither of which depends on litigation.

This is an area of law that's moving quickly. None of these are appellate decisions, courts in other jurisdictions may see it differently, and we'd encourage anyone making deployment decisions to discuss them with their own counsel.

## How Claude is built, and the choices you have.

There are two questions worth separating: *what does Anthropic see*, and *what protections survive even when a vendor sees something*.

On the first—our **[Trust Center](https://trust.anthropic.com/)** and our **[data retention practices article](https://support.claude.com/en/articles/15425996)** cover the details, but in short:

- **We do not train on your content by default.** Under our commercial terms, **[by default](https://privacy.claude.com/en/articles/7996868-is-my-data-used-for-model-training)**, customer content from Team and Enterprise plans, the Claude Platform, and the API is not used to train our models.

- **Retention is configurable.** **[Enterprise plan](https://support.claude.com/en/articles/10440198-configure-custom-data-retention-controls-for-enterprise-plans)** Primary Owners and Owners can set an organization-wide retention period. **[API](https://privacy.claude.com/en/articles/7996866-how-long-do-you-store-my-organization-s-data)** customers can use our standard 30-day retention or, on eligible endpoints and models, **[Zero Data Retention](https://privacy.claude.com/en/articles/8956058-i-have-a-zero-data-retention-agreement-with-anthropic-what-products-does-it-apply-to)**. For our most **[capable models](https://support.claude.com/en/articles/15425996-data-retention-practices-for-mythos-class-models)**, where safety monitoring requires it, we retain prompts and outputs for 30 days in a governed store that is automatically deleted, with the serving path itself stateless.

- **Human review is a very narrow exception.** Retained data is processed by automated safety systems for potential harm only. Only content flagged by the automated safety system can be reached by a human reviewer. When content is flagged for potential serious harm, review is performed by a small, designated set of safeguards personnel under contractual confidentiality, with need-to-know scoping and two-person approval for regulated data categories.

- **You can verify this.** Every human read is logged to a tamper-proof entry that customers with **[Access Transparency](https://platform.claude.com/docs/en/manage-claude/access-transparency)** can retrieve.

- **Customer-managed encryption** is available for **[qualifying customers](https://platform.claude.com/docs/en/manage-claude/cmek)**, putting the encryption keys for the retention store in your own key management system (KMS)—though this controls key custody, not the narrow safety review above.

- **In-tenancy options.** Claude is also available via AWS Bedrock and Google Cloud Vertex AI for organizations whose policy is that data stay within their own cloud environment. This changes where your data resides and whom you contract with; it does not by itself switch off the safety monitoring described above.

On the second—what survives even when a vendor sees something—two doctrines do the work: attorney-client privilege protects confidential lawyer-client communications on legal advice, and the work-product doctrine protects material prepared by a lawyer in anticipation of litigation. Neither is waived by disclosure to a non-adversary vendor bound to confidentiality—the same footing on which lawyers use e-discovery platforms, document-review vendors, court reporters, and translators today, and the one the post-Heppner courts have applied to AI. Keeping a lawyer visibly directing the work—so that AI output is the attorney's draft, not a substitute for advice—strengthens it. It's the same line that keeps AI use clear of unauthorized-practice concerns now surfacing where people use these tools in place of a lawyer rather than under one.

## What we'd suggest you consider.

- Whether you're on commercial terms (with a DPA and the no-training commitment), which is the baseline expectation for legal technology.

- Whether the sensitivity of the matter calls for ZDR or an in-tenancy deployment.

- How you'll keep a lawyer in the loop, verify output against primary sources, and document your AI use—the same supervision and competence duties that apply to any tool, and the same posture that keeps the work on the right side of those unauthorized-practice questions.

- Your own client-consent and engagement-letter practices, which several bar opinions (including ABA 512) address.

## Our view.

We believe Claude's commercial offerings can be configured by lawyers in a way that maintains privilege and confidentiality, and that the legal profession's experience with email and cloud—initial caution, then a reasonable-care standard, then mainstream adoption—is the likely arc here too. We also think it matters that it goes that way: technology competence is now part of the duty of competence. Rules that scare lawyers away from capable tools don't protect clients and they make representation slower and more expensive in a system where most people already can't afford a lawyer. We'll keep publishing how our systems work, keep our commercial terms aligned with what professional responsibility guidance requires, and keep engaging in the public conversation as the law develops.

---

*This document describes Anthropic's products and Anthropic's perspective on publicly available legal authorities as of June 2026. It is not legal advice. Whether any particular configuration meets your confidentiality, privilege, or regulatory obligations is a question for your own counsel.*