Skip to main content

Claude for Teachers: your data and our terms

Overview

Claude for Teachers is free for verified US K-12 educators through July 30, 2028, whether you sign up as an individual teacher or your school or district sets up an organization for everyone. This offering includes free access to Claude Pro features, teaching skills built for lesson planning and differentiation, a connection to curriculum mapped to academic standards in all 50 states, and terms written for K-12.

Who is this for?

Claude for Teachers is for educators working in US K-12 schools and districts: classroom teachers, instructional coaches, specialists, interventionists, librarians, counselors, and other certificated staff.

It's available two ways:

  • Individual educators verify with a school email for free access, and accept the K-12 terms themselves.

  • Schools and districts have an authorized administrator set up a free Claude Enterprise organization. Teachers join through district single sign-on, and the school or district accepts the K-12 terms once for everyone, including the DPA and, for public schools and districts, the Public Sector Addendum.

What you get

Claude for Teachers includes Pro-level features, with Claude Code and Claude Cowork. It also includes:

  • The Learning Commons connector, which gives Claude academic standards in all 50 states, the prerequisite skills beneath them, and curriculum context

  • Teaching skills for lesson planning and differentiation, grounded in learning science

  • Education connectors from partners including MagicSchool, TeachFX, and Canva for Education

  • FERPA-aligned protections

Important: Claude for Teachers is not for students. It's an educator-only offering. If you're a student over 18 or using Claude outside your work as an educator, Claude is governed by our Consumer Terms of Service instead.

If your district has set up a Claude for Teachers organization, the K-12 terms your district accepted govern your use of Claude within that organization.

K-12 privacy and terms

We don't train on your conversations

Anthropic will not use your inputs or outputs to train our models. You keep all rights to your Inputs. You own your Outputs.

Protect your data

When you create a Claude for Teachers account, you are the “Controller” of the data submitted. You control how the data is used, and may access or delete that data at any time. Anthropic acts as a “Processor” of the data on your behalf. We only process the data as instructed by you in order to provide the Claude service. This means:

  • Student data stays under your (or your district's) control, and Anthropic uses it only to provide the service.

  • Anthropic doesn't sell or share student data, and doesn't use it for advertising, marketing, or to build a profile of a student.

  • Anthropic doesn't collect student data directly from students. Student accounts aren't part of Claude for Teachers.

  • Requests from students or parents about their information are forwarded to you or your district to handle, and Anthropic helps you respond.

Note: Claude for Teachers provides a FERPA-configured setting to process student data. Whether and how identifiable student information may be used in Claude for Teachers is determined by your school or district's policies, not by Anthropic. If you're on an individual teacher account and have not received school or district authorization to make that decision, don't include identifiable student information in Claude for Teachers.

Security

AES-256 encryption at rest. TLS 1.2 or better in transit. Multi-factor authentication on every system holding your data, with access limited to staff who need it. Annual third-party audits and penetration testing. Certifications, including SOC 2, at our Trust Center. Anthropic gives advance notice before adding a new subprocessor, with 15 days to object, and districts can audit Anthropic's controls once a year.

Delete your data

You control your conversations and can delete your chats anytime from your dashboard. More information on data deletion can be found here: Can you delete data that I sent via Team and Enterprise plans?

Your district's admins can also delete any member's data through the Compliance API when district policy requires it. If your district leaves Claude, Anthropic returns your district's data on request and deletes its copies within 30 days, except where the law requires retention.

About your Claude for Teachers account

Individual teacher accounts

When you verify, your account moves onto a Claude for Teachers plan—a free Claude for Teams plan for verified educators. It comes with educator-specific terms and a data processing agreement, your chats and files aren't used to train our models, and student-data protections are built in. Your usage limits are higher than a standard free account—enough for everyday classroom work like lesson planning, quizzes, and parent communication.

Some Team plan features are turned off for Claude for Teachers. You won't see billing and seat purchasing, member invitations and management, roles and permissions, SSO and domain capture, spend controls, usage credits, or premium seats. For questions, reach out to our Support team.

School and district organizations

When your school or district sets up Claude for Teachers, teachers are members of a Claude Enterprise organization that the district owns and manages.

What's different from an individual Claude for K-12 Teachers account:

  • One set of terms. Your district accepts the K-12 terms and DPA once for everyone.

  • District sign-in. You sign in with your district login (single sign-on) rather than creating your own account. Once your district verifies its email domain, new personal Claude accounts can't be created with a district email address.

  • Admin controls. Your district's admins decide which features, models, and connectors you can use, and can manage members and roles.

  • Admin access to content. Your district's primary owner can turn on the Compliance API and use it to read or delete any member's chats, files, and projects.

  • Same usage allowance. You get the same rolling five-hour and weekly limits as an individual Claude for Teachers account.

Note: Public schools, districts, and charter schools also accept the US K-12 Public Sector Addendum, which adapts the terms for public entities—for example, your state's law governs, and arbitration and indemnification will not apply when prohibited by state law. It doesn't change how student data is handled, and it doesn’t apply to individual teacher accounts.

Get started

Teachers, schools, and districts can all get started for free at Claude for Teachers. Claude for Teachers is free through July 30, 2028.

Did this answer your question?