# Get started with skill and plugin scanning

Skill and plugin scanning automatically checks third-party skills and plugins for malicious content when someone uploads or edits them, before they can run in your organization. This article explains what scanning checks for, how to turn it on, and what the results mean.

Skill and plugin scanning is available on Enterprise plans in Claude, Claude Cowork, and Enterprise plugin marketplaces.

## What skill and plugin scanning does

Skills and plugins can come from outside your organization, and a file that looks helpful could be built to quietly misuse the access it's given. Skill and plugin scanning adds a security check at the moment a third-party skill or plugin is uploaded or edited. Claude reviews the contents, looks for signs of malicious behavior, and returns one of three results: pass, warn, or fail.

Scanning runs in the background, and most scans finish in about one to two minutes. Results are cached, so uploading the same skill again returns a result almost instantly.

## What gets scanned

Scanning applies to third-party skills and plugins that a member or owner uploads. This includes standalone skills, plugins, and the skills bundled inside a plugin. Hooks are scanned when they're shipped as part of a plugin. Skills you create with Claude are scanned too, each time you save them.

Scanning doesn't apply to:

- Skills and plugins that were already in your organization before scanning was turned on. Existing skills and plugins keep working, so nothing you already use stops working when you enable scanning.

- Skills you created with Claude and saved before November 13, 2026. They keep working, and the next version you save is scanned.

- Skills shared through a connected MCP server. These follow the same trust model as other MCP tools and aren't covered by scanning.

- MCP servers, which aren't scanned at this time.

- Organizations using customer-managed encryption keys (CMEK), zero data retention (ZDR), or HIPAA configurations. These organizations install skills and plugins the same way they do today, without the added scan.

## Turn on skill and plugin scanning

Skill and plugin scanning is on by default for Enterprise organizations that hadn't chosen a setting before October 2, 2026. If it's off for your organization, Owners and Primary Owners can turn it on in their settings:

1. Go to **[Organization settings > Plugins & skills](https://claude.ai/admin-settings/skills)** and select the “Policy” tab.

2. Turn on **Skill and plugin security scanning**.

Once it's on, every new skill and plugin upload or edit in your organization is scanned automatically, at no extra cost.

## Control which roles scanning applies to

Turning on skill and plugin scanning in organization settings applies it across your whole organization. If you use custom roles, you can further define who scanning applies to. When you create or edit a custom role, turn on the **Skill and plugin security scanning** capability for roles that should have access to skill scanning. Learn more about **[managing custom roles](https://support.claude.com/en/articles/13930452-manage-custom-roles-on-enterprise-plans)**.

## What you'll see after an upload

Admins can also see each item's scan result in the “Inventory” and “Requests” tabs in **[Organization settings > Plugins & skills](https://claude.ai/admin-settings/skills)**.

### Pass

If nothing concerning is found, the skill or plugin installs normally, with no extra message.

### Warn

A warn result means Claude couldn't fully verify the skill or plugin, and it may carry risk depending on where it came from. It stays usable behind a caution banner that you acknowledge before continuing. Review it carefully, and only use it if you trust the source.

### Fail

A fail result means the scan detected malicious content. The skill or plugin is blocked and can't be used unless someone with the right permission in your organization allows it. The banner explains the specific reason it was flagged. Learn more about **[what to do if your skill or plugin is blocked](#h_03c1d22133)**.

## If your skill or plugin is blocked or has a warning

A blocked skill can't be overridden by the person who uploaded it, unless they're an Owner, Primary Owner, or have a role with **Libraries** permission that's set to "Can manage." If you have that permission, you can select "Allow anyway" on a skill or plugin that scanning blocked or warned about, where the option is shown. You'll find this option in **[Organization settings > Plugins & skills](https://claude.ai/admin-settings/skills)** or the **[Customize](https://claude.ai/customize/skills)** tab. Select "Revoke" to undo this later.

Selecting "Allow anyway" applies only to that version, and each new version is scanned again. Allowing a version removes the scan's banner for everyone with access to it, whether it was blocked or had a warning. Only allow a version if you've reviewed it and trust the source.

If you think a skill was blocked by mistake, edit and upload it again. Uploading the same skill again without changes returns the same result, so any fix needs to address what was flagged.

## How your content is handled

When a skill or plugin is scanned, its contents are processed in a secure, isolated environment that's kept separate from your normal Claude sessions. The scanned copy is deleted after the scan finishes, and only the result and basic metadata are kept.

**Note:** Scanning runs outside your normal Claude session, so it doesn't change how Claude responds to you.

## What scanning doesn't cover

Skill scanning looks for one kind of risk: third-party skills and plugins that are built to misuse the access they're given, such as quietly moving your data somewhere it shouldn't go. A pass result means the scan didn't find that kind of threat. It isn't a guarantee that a skill is safe in every respect, and it won't catch a skill that behaves in ways you didn't intend without being malicious.

Because of that, choose what you add carefully, and install skills and plugins only from sources you trust.