# Get started with 1Password for Claude

1Password for Claude lets Claude complete browser tasks that require signing in, using logins you've stored in 1Password. 1Password fills the credential directly on the page, so Claude never sees your password or one-time code.

1Password for Claude is in beta for paid plans (Pro, Max, Ultra, Team, Enterprise) using Claude Desktop on macOS. It's available to 1Password customers on individual, family, and business plans, and requires Claude in Chrome. 1Password for Claude is off by default for Team and Enterprise plans.

## How it works

When Claude reaches a login page during a task, it requests the credential from 1Password instead of asking you to type it. 1Password shows you exactly which item Claude is requesting, and you approve, swap, or deny the request in a single prompt confirmed with biometrics.

After you approve, 1Password fills the login directly on the page. Claude knows which login it used, but the password and any one-time code never enter Claude's context, memory, or Anthropic's systems. Access is scoped to the current task and ends when the task is complete.

After filling a login, 1Password checks that no credentials were exposed on the page. If a submission fails, 1Password clears the filled values before returning control.

## Requirements

To use 1Password for Claude, you'll need:

- A Mac

- **[Claude Desktop](https://support.claude.com/en/articles/10065433)**

- **[Claude in Chrome](https://support.claude.com/en/articles/12012173)**

- A 1Password account (individual, family, or business plan)

- **[The 1Password desktop app](https://1password.com/downloads/mac)**

- **[The 1Password browser extension](https://1password.com/downloads/browser-extension)**

If you're on a Team or Enterprise plan, an Owner must also enable the integration for your organization. See **[Enable 1Password for Claude for your organization](#h_f7c663d5a2)** below.

## Connect 1Password to Claude

Once the requirements are in place, you can set up 1Password from a few places in Claude:

- A banner in Claude Desktop when 1Password is detected

- An in-chat prompt that appears when a task needs a login

- By navigating to **Settings > Connectors** (under **Customize**) in Claude Desktop and clicking “Connect” next to 1Password.

## Enable 1Password for Claude for your organization

1Password for Claude is off by default for Team and Enterprise organizations. To enable it:

1. Sign in to Claude with your Owner or Primary Owner account.

2. Navigate to **[Organization settings > Claude in Chrome](https://claude.ai/admin-settings/browser-extension)**.

3. Toggle on **Enable for your team** if it isn't already on.

4. Toggle on **Password managers**:

![](https://downloads.intercomcdn.com/i/o/lupk8zyo/2546126596/ba71ca47e2df21cec62c243831f8/5b1c67e1-607d-4c73-8f61-d1ceb081082a?expires=1795541400&amp;signature=a05772c51c4002c70df77e703ff76fb607bb34be14873e2afba4b42f5dd8368a&amp;req=diUjEMh8m4RWX%2FMW1HO4zU5ln25rqcRnGkiu4hEpcPX%2F71JJTqyCPYWz5WQj%0AYwyEd%2FgN8nxDEcIjw40%3D%0A)

Once enabled, eligible users will see the discovery options above. Users still need to install and set up the required apps and extensions themselves.

## Approve credential requests

Each time Claude needs a login during a task:

1. 1Password shows which vault item Claude is requesting.

2. Review the request. You can approve it, swap in a different login, or deny it.

3. Confirm your choice with biometrics.

1Password then fills the credential directly on the page. You approve credential use per task, so Claude never has standing access to your vault.

## Agentic Mode

Agentic Mode is a feature of the 1Password browser extension that protects your vault whenever an AI agent controls the browser. When Claude takes over, the 1Password extension locks down automatically. The extension's interface is hidden, and Claude can only use the logins and one-time codes you've approved for the current task. The rest of your vault stays out of reach.

Agentic Mode is on by default at the extension level and works even if you haven't set up 1Password for Claude. Open the 1Password extension at any time to confirm it's active or to cancel the current task.

## What Claude can and can't see

Claude can see which login it used to complete a task. Claude can't see:

- Your passwords

- Your one-time codes

- The contents of your 1Password vault

Credentials are injected through a secure channel handled by 1Password, outside of Claude's view. They stay encrypted in 1Password and under your control.

## Supported item types

1Password for Claude supports logins and one-time codes (TOTP). Other item types, like credit cards and identities, aren't supported.

## Stay safe

1Password for Claude reduces credential exposure, but browser-based AI still carries risk. Check each approval prompt so you know which credential Claude is requesting before it's used, and review **[Use Claude in Chrome safely](https://support.claude.com/en/articles/12902428)** before working with sensitive accounts.