Skip to main content

Inference hooks overview

Inference hooks lets your compliance team inspect and enforce policy on every prompt, tool call response, and uploaded file text before it reaches Claude.

Inference hooks are generally available to Enterprise plans and cover Claude, Claude Code, Cowork, and all other Claude Enterprise products. They can be turned on and managed by Owners and Primary Owners. Hooks also run in Claude Duet. Test your policy there before you rely on it to block requests.

When you turn on inference hooks, Claude sends every prompt to a server you host before it starts generating a response. With the "Validate tool calls" setting on, it also sends tool calls to that server before they run. Your server checks the prompt against your policy, then answers allow or deny. Claude waits for that answer before it continues. If your server can't be reached, returns an error, or doesn't answer in time, your "Failure handling" setting decides what happens. By default, the request goes ahead without a check. To block it instead, set "Mode" to "Block the request" under "Failure handling."

Because this check happens inside Claude’s infrastructure rather than on someone's device, it doesn't rely on anything installed on employees' devices. One setup covers your whole organization: Claude, Claude Code, Cowork, and more, including tool calls made through skills, plugins, and connected tools.

Common uses include data loss prevention, real-time transcript archival, and enforcing your own organization’s policies.

Check files when they're uploaded

On Enterprise plans, your server can also check files that users upload to Claude before the files are stored. File checks are off by default.

For setup steps and limits, see the File checks docs.

Technical documentation

For the full technical documentation, including configuring and monitoring the hook, implementing an endpoint, verifying request signatures, and the API reference, see Inference hooks.

Did this answer your question?