Skip to main content

How Claude marks AI-generated content

Anthropic has signed the EU AI Act's Article 50(2) Code of Practice on Transparency of AI-Generated Content, as a provider of both generative AI models and generative AI systems. This article describes how we’re putting those commitments into practice, how marking works, and its limitations. We’ll update this article and publish more detailed technical guidance as it becomes available.

Anthropic’s commitments under the EU AI Act’s Code of Practice on Transparency of AI-Generated Content

What our marking commitments mean for Claude:

  • New models will mark AI-generated content from day one. Claude models launched in the EU on or after August 2, 2026 will support machine-readable marking at launch. Generated text will carry embedded watermarks, and generated files will include Content Credentials (C2PA) where supported.

  • Marking works everywhere you use Claude. Marks will apply to output from supported Claude models across Claude Platform (API), Claude, Claude Code, Claude Cowork, and Claude Tag, and wherever Claude is offered, worldwide. Some platforms or features may not support certain marking types.

  • Existing models are in progress. The law includes a transition period for AI systems launched before August 2, 2026, and we’re working to add marking support for earlier Claude models. See Which Claude models support watermarking below.

  • Watermark detection is in private preview. Watermark detection is currently available to eligible organizations consistent with our commitments under the EU Code of Practice (such as regulators, law enforcement, media, fact-checkers, independent researchers, educational organizations, and EU civil society groups). It’s also available to select enterprises that need to check marks on their own Claude outputs to meet their obligations under the Act. We plan to expand access to the detection API over time. You can register interest in access here: Claude Watermark Detector Access Request Form.

More details about our marking plans are below.


Machine-readable marks in Claude-generated content

As AI-generated content becomes commonplace, greater transparency and signals about where content comes from can give people useful context about the information they consume. To support transparency and comply with our legal obligations, Anthropic is working to include machine-readable marks in content that Claude generates.

What’s covered

  • Models. Claude models launched on or after August 2, 2026 support marking at launch, and we’re working to add marking support to other Claude models released before that date. See Which Claude models support watermarking below for the current list.

  • Products. Claude markings cover output from supported models everywhere you use Claude, including Claude Platform (API), Claude, Claude Code, Claude Cowork, and Claude Tag. Embedded watermarks will apply to all generated text by supported models. Content Credentials (C2PA) will apply where Claude supports processing files.

  • Cloud partners. When supported Claude models are accessed through AWS, Google Cloud, or Microsoft Foundry they will carry watermarks. Content Credentials (C2PA) are added when Claude creates a file, so it applies only where a platform offers Claude's file generation features: in the Claude apps and the Claude Platform (API), including Claude Platform on AWS and Claude in Microsoft Foundry.

  • Regions. Marking will apply to output from supported models wherever Claude is offered, worldwide.

Which Claude models support watermarking

Model

Text watermarks in Claude output (first-party surfaces)

Text watermarks in cloud partner output (AWS, Google Cloud, Microsoft Foundry)

Content Credentials (C2PA) in files

Claude Fable 5.2

✅

✅

✅

Claude Fable 5.1

✅

✅

✅

Claude Fable 5

✅

✅

✅

Claude Mythos 5.2

✅

✅

✅

Claude Mythos 5.1

✅

✅

✅

Claude Mythos 5

✅

✅

✅

Claude Opus 5.5

✅

✅

✅

Claude Opus 5

✅

✅

✅

Claude Opus 4.8

✅

✅

✅

Claude Opus 4.7

✅

✅

✅

Claude Opus 4.6

✅†

✅†

✅

Claude Opus 4.5

✅†

✅†

✅

Claude Opus 3

✅†

✅

(first-party surfaces only)

Claude Sonnet 5.5

✅

✅

✅

Claude Sonnet 5

✅

✅

✅

Claude Sonnet 4.6

✅†

✅†

✅

Claude Sonnet 4.5

✅†

✅†

✅

Claude Haiku 5.5

✅

✅

✅

Claude Haiku 4.5

✅†

✅†

✅

† For Opus 4.6, Opus 4.5, Opus 3, Sonnet 4.6, Sonnet 4.5, and Haiku 4.5, outputs may not reliably carry the text watermark when temperature, top_p, or top_k is set to a non-default value.

Consistent with our commitments under the Code, Anthropic is adding watermarks to outputs from models released before August 2, 2026.

How Claude marks content

Claude uses two complementary techniques to mark content generated and processed by Claude: (1) watermarks embedded in text, and (2) Content Credentials (C2PA) attached to files.

1. Embedded watermarks in text

When a supported Claude model generates text, it weaves an imperceptible watermark directly into the text itself. You won’t see it, and it doesn’t change the meaning, quality, or readability of Claude’s response.

Because the watermark is part of the text, it will travel with the text when it’s copied and pasted elsewhere, and may persist through some editing. Watermarking will be applied at the model level, which means it will be present no matter which Claude product or surface the text comes from.

2. Content Credentials (C2PA)

When Claude generates a supported file type such as a PNG or JPEG, it will attach signed provenance metadata. This metadata is called a Content Credential and follows the Coalition for Content Provenance and Authenticity (C2PA) open standard, which is used across the industry to record information about content provenance. If a signed metadata label is present, it signals that a file was processed by Claude.

Detect Claude’s marks

Detection checks whether a piece of text or a file carries a supported Claude mark. If a supported mark is found, it indicates that the content may have been generated or processed by Claude.

To check whether a file contains a Claude-issued Content Credential, use the free Claude Content Checker. To learn more about how Claude marks files and how to verify Claude-issued Content Credentials, see Content Credentials on generated files.

Watermark detection is currently in private preview, available to eligible organizations as required under EU law (such as regulators, law enforcement, media, fact-checkers, independent researchers, educational organizations, and EU civil society groups). It is also available to select enterprises that are similarly obligated to verify watermarking for their own compliance with the Act. We plan to expand access to the detection API over time. You can register interest in access here: Claude Watermark Detector Access Request Form.

Limitations

Machine-readable marks provide important signals about content, but it’s worth understanding their limitations across all content types.

  • A detected mark provides a signal that content was processed by Claude, but is not fully conclusive. Detecting a Claude mark tells you that the content may have been processed by Claude. It does not, on its own, confirm the full provenance of the content. For example:

    • Claude may not be the original author. People often use Claude to proofread, translate, summarize, or convert files. The output can carry a Claude mark even if the underlying ideas, text, or data originated from another source;

    • The content may have changed after Claude processed it. Marked content may be modified, excerpted, or combined with other material after Claude processed it.

  • Lack of a detected mark doesn’t mean the content wasn’t AI-generated or processed. Content generated by Claude may not carry a detectable mark if, for example:

    • It was generated by a model before marking was supported for that model;

    • The text has been heavily edited, paraphrased, translated, or mixed into other writing;

    • The passage is very short, leaving too little text for a reliable signal;

    • A file’s metadata was stripped through format conversion, re-saving, screenshots, or other means;

    • It was produced through a platform, feature, or file type where a particular marking type wasn’t supported.

    • It was generated by certain models (see the table Which Claude models support watermarking above) with a non-default temperature, top_p, or top_k.

If you build with Claude

If you deploy Claude in your own product, you should independently assess what Article 50 requires of your products and services. Consistent with our commitments under the EU Code, our goal is to support you in meeting your own transparency obligations, and we'll share technical guidance on our marking and detection approach as it becomes available.

Did this answer your question?