# Get started with Claude Science

Claude Science (beta) adds tools for scientific research to Claude, like writing and running analysis code, searching scientific databases, and connecting to remote compute. Results are saved with a record of how each was made. Access is moving from the standalone desktop app into Claude, so you can use it at **[claude.ai/science](https://claude.ai/science)**.

It's rolling out on Pro, Max, Ultra, Team, and Enterprise plans. On Team and Enterprise, an Owner or Primary Owner needs to turn it on in **[Organization settings > Claude Science](https://claude.ai/admin-settings/claude-science)**.

If you used the standalone Claude Science app before, see the **[migration FAQs](https://claude.com/docs/claude-science/migration-faq)** to bring your work over. For everything else, see the **[Claude Science documentation](https://claude.com/docs/claude-science-in-claude/overview)**.