# Understanding your Pro, Max, or Ultra plan invoices

This article explains the invoices you'll receive for a Pro, Max, or Ultra plan, where to find them, and how to read the charges on them.

This article covers Pro, Max, and Ultra plans purchased on the web. If you subscribed through Claude for iOS or Claude for Android, Anthropic doesn't issue your invoices. The Apple App Store or Google Play bills you directly, and your receipts are available in your app store account.

## Types of invoices you may receive

**Subscription invoices.** You'll receive an invoice each time your plan renews: every month on a monthly plan, or once a year on an annual plan. Your subscription renews automatically until you cancel it.

**Plan change invoices.** If you upgrade your plan in the middle of a billing cycle, you'll reset your billing cycle and receive an immediate invoice for the change rather than waiting for your next renewal. For example, upgrading from Pro to Max charges you one full month of Max, less the unused value in your current billing cycle on your old plan.

Learn more about **[signing up for the Max or Ultra plan](https://support.claude.com/en/articles/11049752)**.

**Usage credit receipts.** If you've enabled usage credits, each usage credit purchase is charged separately from your subscription and has its own receipt. This includes purchases made automatically by auto-reload and any usage bundles you buy.

Learn more about **[managing usage credits for paid Claude plans](https://support.claude.com/en/articles/12429409)**.

## Find your invoices

After each charge, we automatically email the invoice to your billing email address. To find a past invoice in your inbox, search for the subject line "Your receipt from Anthropic."

You can also open any invoice from your account:

1. Go to **[Settings > Billing](https://claude.ai/settings/billing)**.

2. Find the **Invoices** section.

3. Click "View" next to the invoice you want to open.

## Read your invoice

**Prorated charges.** When you upgrade in the middle of a billing cycle, you are charged for one full billing cycle of the new plan, less a prorated amount for value remaining in your old plan. Your next renewal invoice charges the full price.

**Credits.** For some mid-cycle plan changes, the cost of one cycle of the new plan is less than the remaining value of the current cycle of the old plan. In this case, any excess value from your old plan will be stored as a credit on your account, and will be used automatically to pay towards future invoices.

**Tax.** Tax is calculated from your billing address, which is taken from your payment method’s address. Learn more about **[your billing address and tax calculation](https://support.claude.com/en/articles/12997130)**.

**Applied balance.** An "Applied balance" line means a credit already on your account was used to pay part or all of the invoice. It's not a new charge and not a discount on that invoice.

**Amount due.** The invoice total minus any applied balance. This is what your payment method was charged.

![](https://downloads.intercomcdn.com/i/o/lupk8zyo/2629072970/c514f489b65072ccad08e803864f/e8c7a7de-905f-4a40-815f-c9c66edcdbf6?expires=1796734800&amp;signature=d108732912edd61c62db8de88555822949b8704a87688fb8f099654d0e3bca90&amp;req=diYlH8l5n4hYWfMW1HO4zdWraRc47VAWPZYKVlMiWEXbcjisZAhMqx3e6uad%0AVs1f3piqjDgXRak70h8%3D%0A)

## Billing details on your invoice

The name and address on an invoice come from your payment method at the time the invoice was issued. To show a different name, such as a company name, check "Use a different name on invoices" when you add or update your payment method in **[Settings > Billing](https://claude.ai/settings/billing)**.

You can also add a tax or VAT ID. Learn more about **[adding a tax or VAT ID to your paid Claude account](https://support.claude.com/en/articles/9889408)**.

For help updating your payment method or other billing details, see **[Paid plan billing FAQs](https://support.claude.com/en/articles/8325618)**.

Changes to your billing details apply to future invoices only. Once an invoice has been issued, we can't edit or reissue it.

## Frequently asked questions

### Why doesn't my invoice match my plan price?

The most common reasons are a plan change in the middle of a billing cycle, which is charged at a prorated amount, or a credit or applied balance that reduced the amount due. Both are shown as their own lines on the invoice.

### Why did I get two receipts in the same month?

If you use usage credits, those purchases are billed separately from your subscription. One receipt is for your plan and the other is for the usage credits you added, whether you added them yourself or auto-reload did.

### Can you correct the details on an invoice I already received?

No. Issued invoices can't be changed. Update your billing details in **[Settings > Billing](https://claude.ai/settings/billing)** and the changes will appear on your next invoice.

### Can I be invoiced in a different currency?

Some subscribers pay their subscriptions using a different currency than the currency (or currencies) new subscribers would be offered in their region. To change your subscription currency, you must first mark your plan to cancel at the end of the current term, and wait for the end of term. Then when you re-purchase a new Pro, Max, or Ultra plan, you will use the same currency (or currency options) as new subscribers would in your region.

### Where can I see my monthly API credits?

In the Claude Console. All credits appear under **[Settings > Billing](https://platform.claude.com/settings/billing)** in your linked Console organization, with their amount and expiry date. Usage is never charged to your Claude plan. Learn more about **[monthly API credits for Max, Ultra, and Team plans](https://support.claude.com/en/articles/17154008)**.