This article explains the invoices your organization receives for a Team plan, where to find them, and how to read the charges on them.
This article covers Team plans purchased directly on the web.
Types of invoices your organization may receive
Subscription invoices. Your organization is invoiced at the start of each billing cycle, every month or once a year depending on your billing interval, for the seats on your plan at that time.
Seat change invoices. When an owner adds members or upgrades seats in the middle of a billing cycle, your organization is invoiced right away for the prorated cost of those seats for the rest of the cycle. Upgrading a seat from Standard to Premium works the same way and charges the prorated price difference. Removing members doesn't generate an invoice or a credit; the seat stays available to assign to someone else.
Learn more about how your Team plan bill is calculated.
Usage credit receipts. If your organization has enabled usage credits, each usage credit purchase is charged separately from your subscription and has its own receipt. This includes purchases made automatically by auto-reload and any usage bundles an owner buys.
Learn more about managing usage credits for Team and seat-based Enterprise plans.
Credit notes. If we refund part of an invoice after it's been issued, for example the tax on an invoice after your organization is marked tax-exempt, you'll receive a credit note that references the original invoice.
Find your invoices
After each charge, we automatically email the invoice to your organization's billing email address(es). To find a past invoice in that inbox, search for the subject line "Your receipt from Anthropic."
An organization owner can also open and download any invoice from your organization's account:
Find the Invoices section.
Click “View” next to the invoice you want to open. A new Stripe tab opens.
Click “Download invoice.”
To change the billing email address or add more recipients, contact our Support team. Learn more in Team plan billing FAQs.
Read your invoice
Seat charges. A renewal invoice charges the full seat price for each seat on your plan at the start of the cycle. On a monthly plan, that's the monthly seat price times the number of seats. On an annual plan, it's the monthly seat price times 12, times the number of seats.
Prorated charges. A seat change invoice charges only for the part of the billing cycle that's left when the seats were added or upgraded, so the amount is less than the full seat price. For a worked example, see How is my Team plan bill calculated?
Applied balance. An "Applied balance" line means a credit already on your organization's account was used to pay part or all of the invoice. It's not a new charge and not a discount on that invoice. Credits come from a credit note or an overpayment on an earlier invoice, and they're applied to your next invoices automatically.
Tax. Tax is calculated from your organization's billing address. Learn more about your billing address and tax calculation. If your organization is tax-exempt, see Team plan billing FAQs for how to have tax removed.
Amount due. The invoice total minus any applied balance. This is what your organization's payment method was charged.
Note: The Projected total shown in Organization settings > Billing doesn't include tax, so it will be lower than the total on your invoice.
Billing details on your invoice
The name and address on an invoice come from your organization's payment method at the time the invoice was issued. To show a different name on invoices, an owner can check "Use a different name on invoices" when adding or updating the payment method in Organization settings > Billing.
Changes to your billing details apply to future invoices only. Once an invoice has been issued, we can't edit or reissue it.
Frequently asked questions
Why did we receive an invoice in the middle of our billing cycle?
An owner added members or upgraded seats. Those changes are invoiced immediately at a prorated amount rather than being added to your next renewal invoice.
We removed members. Why didn't our invoice go down?
Removing a member frees up the seat but doesn't reduce your bill or generate a credit. You're charged for the seats on your plan at the start of each billing cycle, so to lower your next invoice, an owner needs to reduce your plan's total seat allocation before it renews.
Learn more about purchasing and managing seats on Team plans.
Why did we get two receipts in the same month?
If your organization uses usage credits, those purchases are billed separately from your subscription. One receipt is for your seats and the other is for the usage credits that were added, whether an owner added them or auto-reload did.
Can you correct the details on an invoice we already received?
No. Issued invoices can't be changed. An owner can update your billing details in Organization settings > Billing, and the changes will appear on your next invoice.
Where can I see our team’s monthly API credits?
In the Claude Console. All credits appear under Settings > Billing in your linked Console organization, with their amount and expiry date. Usage is never charged to your Claude plan. Learn more about monthly API credits for Max, Ultra, and Team plans.
