Skip to main content

Understanding your Claude API invoices

This article explains the invoices and receipts you'll receive for Claude API and Console usage, where to find them, and how to read the line items on them.

Types of invoices you may receive

Usage invoices. If your organization is on a paid usage contract, we aggregate your usage across API calls, playground chats, and other services on your account, and you'll receive an invoice from Stripe at the end of every calendar month.

Credit purchase receipts. If your organization uses prepaid billing, you'll receive a receipt for each usage credit purchase, including purchases made automatically by auto-reload.

For details on how billing works, see How do I pay for my Claude API usage?

Find your invoices

After each charge, we automatically email the invoice to your registered billing email address. To find a past invoice in your inbox, search for the subject line "Your receipt from Anthropic."

Invoices are also available in the Console to users with the Admin or Billing role:

  1. Log in to the Console with an Admin or Billing role.

  2. Find the Invoice history section.

  3. Click "Download" to save the invoice directly, or click "View" to open it in a new Stripe tab and download it from there.

Expired credit grants also appear in Invoice history, even though they aren't charges. For help accessing older receipts and invoices that aren't available in the Console, contact our Support team.

Read your invoice

Applied balance. An "Applied balance" line means an existing balance on your account was automatically applied to the invoice, reducing the amount due. A negative applied balance is credit being used, not a new charge or a discount. It comes from one of two places:

  • A previous invoice totaled less than the minimum amount our billing system can charge ($0.50), so it rolled into this invoice.

  • Your account carried a credit—for example, from a credit note or an overpayment—and it was applied automatically.

Amount due. The invoice total minus any applied balance. This is what your payment method is charged, or what you pay if your organization pays by bank transfer.

Billing details on your invoice

The name, address, and tax information on an invoice come from your billing details at the time the invoice was issued. If you update your billing details, the changes apply to future invoices—issued invoices can't be modified. To update your details, go to Console Settings > Billing.

Frequently asked questions

Why is my invoice still past due after I paid?

If you pay by bank transfer, the payment must match the invoice amount exactly. A payment that's short by even a few cents won't be applied, and the invoice stays past due until the remaining amount arrives. Once the full amount is received, the invoice is marked paid automatically—this can take around five business days to process.

Why didn't I receive an invoice for a small amount of usage?

Invoices below $0.50 aren't charged on their own. The amount rolls forward and appears as an applied balance on your next invoice.

Can you correct the details on an invoice I already received?

No. Issued invoices can't be changed. Update your billing details in Console Settings > Billing and the changes will appear on future invoices.

Did this answer your question?