# Claude Team plan for scientists

## What is the Claude Team plan for scientists?

The **[Claude Team plan for scientists](https://claude.com/programs/team-plan-for-scientists)** gives academic and non-profit research groups and labs discounted access to a Claude Team subscription plan. Standard seats are free, and Premium seats are $15 per user per month. This discounted pricing is for verified research groups, available for 12 months and offered to a limited number of groups. Final pricing is confirmed after verification at sign up; **[terms apply](https://anthropic.com/legal/team-plan-for-scientists-terms)**.

A principal investigator (PI) can sign up directly, verify their eligibility, and then invite their whole group.

## What’s included?

Every seat includes everything in Claude Team:

- Claude Science, Claude Code, and Claude Cowork

- Central billing and administration

- Single sign-on (SSO)

This plan includes Claude Science. An Owner or Primary Owner needs to turn it on in **[Organization settings > Claude Science](https://claude.ai/admin-settings/claude-science)**.

Premium seats add five times more usage and higher limits for long-running analyses.

Claude Max, Ultra, and Team plans include monthly credits for the Claude API. On the Team plan for scientists, you’ll receive $20 USD per Standard seat and $100 USD per Premium seat. Credits for all seats are pooled into one monthly balance, capped at $500. Learn more about **[monthly API credits for Max, Ultra, and Team plans](https://support.claude.com/en/articles/17154008)**.

## What does it cost?

- **Standard seats: $0 per user per month**

- **Premium seats: $15 per user per month**, or $180 per user per year with annual billing

This discounted pricing is available for 12 months from when you sign up. After 12 months, seats renew at the then-current price for this plan. We’ll notify workspace admins before that happens. **[Terms apply](https://anthropic.com/legal/team-plan-for-scientists-terms)**.

## Who is eligible?

Principal investigators (PIs) or equivalent at accredited universities and nonprofit research institutes working in the natural sciences, mathematics, computer science, engineering, and related fields are eligible to apply. Once verified, PIs can add additional group members including postdocs, graduate students, and researchers. Eligibility as PI is verified when you sign up.

If you’re at a for-profit company, contract research organization, or industry R&D team, this plan isn’t the right fit—see our standard Team and Enterprise plans. Visit **[our pricing page](https://claude.com/pricing)** to compare.

## How do I sign up?

1. Go to **[the program page](https://claude.com/programs/team-plan-for-scientists)** and start an application as the PI or lab lead.

2. Verify your eligibility. You’ll confirm your institutional affiliation. Most applications are reviewed within seven business days.

3. Once approved, you’ll get an email and can set up your workspace and invite your group right away.

## How many seats can I have?

From 1 to 25 seats per group.

## Frequently asked questions

### I’m already on the discounted Team plan. What changes?

This applies only to workspaces that were already on the discounted Team plan before August 27, 2026. If you’re applying the discount to a standard Team plan for the first time, see **[Can I apply the discounted Team plan pricing to my existing Team plan?](#h_80d427d957)** below. Your plan moves to the new pricing automatically for billing charges after August 27, 2026—no action needed. Any seats you add to your plan after August 27, 2026 will be billed at the new pricing. Your workspace admin will get an email with the details.

### My university already has a Claude Enterprise agreement. Should I use this?

Check with your institution first. If your campus has a Claude agreement, contact your account administrator. This plan is for small research groups whose institutions don’t have an enterprise agreement in place. If you’re an institution interested in Claude Enterprise, please **[contact us](https://claude.com/contact-sales)** and a member of our team will get in touch.

### What if my group stops using it?

If a group has no activity for 90 days, we may return it to standard Team pricing so that discounted seats go to active researchers. We’ll email the workspace admin before that happens.

### What if my project needs more than a seat provides?

AI for Science is Anthropic’s grant program for ambitious research projects that need more capacity than a seat provides. It’s application-based and reviewed on merit. Learn more about the program and how to apply here: **[Introducing Anthropic's AI for Science Program](https://www.anthropic.com/news/ai-for-science-program)**.

### Does Claude train on my data?

By default, Anthropic doesn’t train its models on user data from Team and Enterprise plans. If you explicitly opt in or submit feedback, those conversations may be used to improve our models or products.

### Can I apply the discounted Team plan pricing to my existing Team plan?

First, you must complete the **[application flow](https://claude.ai/labs-verification/attestation)** to verify your eligibility for the discounted plan. Once you are verified, you can apply the discounted pricing to an existing plan that you manage in **Settings > Account** under **Program verifications**.

If your existing Team plan is billed annually and you apply the discounted pricing partway through your annual term, your plan switches to monthly billing at the discounted rate. The unused portion of your prepaid annual term becomes a credit on your workspace’s billing account, and it’s applied automatically to your future monthly invoices until it’s used up. This is an account credit, not a refund to your original payment method.

**Note:** If all your seats are Standard seats ($0 per user per month), your monthly invoices will be $0. The credit stays on your account until a charge is generated, for example when you add Premium seats.