Skip to main content

Set up browser use in Claude Cowork for Team and Enterprise plans

Claude can use the web in Claude Cowork in two ways: a browser built into the Claude Desktop app, or your users' own Chrome browser through the Claude in Chrome extension. This article explains the difference, how to enable each one for your organization, and what your users see when both are on.

Browser controls for Cowork are available on Team and Enterprise plans. The built-in browser is rolling out gradually this week and works in the Claude Desktop app on macOS, Windows, and Linux (beta). The Built-in browser setting may not appear in Organization settings until the rollout reaches your organization. When the desktop app is online, the built-in browser is also available in Cowork on web or mobile.

Two ways for Claude to use the web

  • Built-in browser. Claude works in its own browser, which opens in the Claude side panel inside the Cowork desktop app. There's nothing to install. It's separate from users' own browsers, so Claude doesn't see their logins unless they choose to import them. It requires the desktop app to be open and online.

  • Claude in Chrome. Claude works in the user's own Chrome browser through the Claude in Chrome extension, on the page they're already on, with the accounts they're already signed in to. Your users' browsers need the extension deployed or installed. Cowork sessions on web and mobile can also use Claude in Chrome when it's the user's preferred browser.

Both run the same safety layers: per-site permission prompts before Claude acts on a new site, a blocklist for high-risk sites, and safety checks on every action. Learn more in Use the built-in browser in Claude Cowork and Use Claude in Chrome safely.

You can enable one, both, or neither.

Enable or disable the built-in browser

  • Team plans: On by default as it rolls out.

  • Enterprise plans: Off by default at launch. Starting September 10, 2026, it turns on by default unless you've turned it off.

To turn the built-in browser on or off for your organization:

  1. Sign in to Claude as an Owner or Primary Owner.

  2. Find Built-in browser and turn it on or off.

When the built-in browser is off, users can't open it and Claude can't use it. This setting doesn't affect Claude in Chrome or the browser in Claude Code.

Note: On Enterprise plans, users aren't notified automatically when you turn the built-in browser on. You may want to communicate availability through your internal channels.

Enable or disable Claude in Chrome

Claude in Chrome is managed separately, in Organization settings > Claude in Chrome. It's on by default on Team plans and off by default on Enterprise plans. Site allowlists and blocklists you configure there apply when Claude works in the extension. For setup, deployment, and pilot guidance, see Claude in Chrome admin controls.

When both are enabled

If your organization has both the built-in browser and Claude in Chrome turned on, each user chooses which one Claude uses with the Preferred browser toggle in Settings > Cowork. Users who already use Claude in Chrome keep it as their preferred browser. Users who don't have the extension get the built-in browser.

Claude uses the preferred browser for web tasks. If the preferred browser isn't available when a task needs one:

  • If the user asked Claude to use a browser generally, Claude tells them their preferred browser is offline and continues with the other one.

  • If the user asked for a specific browser by name, Claude tells them it's unavailable and asks before using the other one.

The preferred browser setting also applies to Cowork sessions on web and mobile. A session started on web or mobile uses the built-in browser when it's the user's preference and the desktop app is open and online. If Claude in Chrome is the preference, the session uses the extension. For web and mobile sessions to use Claude in Chrome, they must be connected to a desktop, but the app doesn't have to be open.

Did this answer your question?