Skip to main content

Claude Cowork and chat are one Claude

We’re introducing a new way to use Claude that removes the distinction between Cowork and chat. In the new experience, Cowork and chat are merged into a single entry point so you don’t need to decide which option suits your task before getting started. Ask Claude for what you need, and it can decide which tool to use. Claude can answer a quick question, and it can also take on more complex work, like research, reports, spreadsheets, and presentations, and hand it back as finished files you can edit.

With the new Claude experience, you ask for all of it in the same conversation, with no mode to choose. What you could previously only do in Claude Cowork is available from any conversation.

The new Claude experience is available on Pro, Max, and Ultra plans on web, desktop, and mobile. On Team and Enterprise plans, it's available where Chat and Cowork unified is turned on.

Why you might not have it yet

We're rolling this new experience out in stages, so even accounts on the same plan will see the changes at different times. You don't need to do anything to enable the new experience. If you're on a Pro, Max, or Ultra plan and your message box still shows "Chat" and "Cowork" options, you don't have it yet. Until then, keep using chat and Claude Cowork as you do today, where you can do most of what's in this article. Your chats, tasks, projects, and settings come with you when your account moves over. On Pro, Max, and Ultra plans, once you have the new experience, you can't switch back to separate "Chat" and "Cowork" options.

What Claude can do

Hand Claude a whole task

Describe the outcome you want, and Claude works through the steps on its own: searching the web, reading your files, running code, and putting the results together. You don't need to break the work into steps or pick a mode first. A quick question still gets a quick answer, and you can have several tasks running at the same time.

Try: "Go through these five interview notes and pull out the top themes, with a quote for each."

Step away while Claude works

More involved tasks keep running in the cloud even if you close your laptop or leave the page. Come back when the task is done, and the result is waiting in the conversation. Tasks that use files or apps on your computer need Claude Desktop open.

Try: "Research the top project management tools for small teams and write up a comparison. I'll check back later."

Get finished files back

Claude can create documents, spreadsheets with working formulas, and presentations you can open in PowerPoint. Download them and use them anywhere, or ask Claude to keep refining them.

Try: "Turn this analysis into a 10-slide deck I can present on Monday."

Create designs, decks, and docs

Claude can build charts, diagrams, and interactive visuals right in the conversation. Learn more in Custom visuals in chat and Cowork. On paid plans, you can also ask for a design, deck, or doc for work you'll put in front of others. Claude Design makes on-brand visuals and mockups, Claude Slides makes presentations, and Claude Docs makes living documents you write with Claude and your team. Edit the result yourself or tell Claude what to change, then share it by link or export it. Learn more in What are artifacts and how do I use them?

Try: "Make a one-page visual summary of this launch plan."

Use the apps you've connected

Apps you've connected to Claude (like Google Drive, Gmail, Microsoft 365, or Slack) work while Claude carries out a task, so it can pull what it needs as it goes. Connect apps in Customize > Connectors.

Try: "Find last quarter's board deck in my Drive and summarize what changed since."

Work on the web and on your computer

  • Files and folders: In Claude Desktop, give Claude access to a folder on your computer so it can read, organize, and create files there.

  • Browsing: Claude can open sites, read pages, click, and fill in forms, using the browser built into Claude Desktop or your own Chrome browser through Claude in Chrome. Learn more in Use the built-in browser in Claude Cowork.

  • Computer use: On Pro, Max, and Ultra plans, Claude can use apps on your computer directly by clicking, typing, and navigating your screen. On Team and Enterprise plans, it's rolling out to organizations gradually in beta, and works once an owner turns it on. Learn more in Let Claude use your computer in Cowork.

Claude reaches your local files, the built-in browser, and computer use only while Claude Desktop is open. By default, Claude asks before permanently deleting files in folders you've connected. That protection doesn't cover computer use or the files a task keeps for itself, in the cloud or on your computer.

Try: "Organize my Downloads folder by file type and date."

Schedule recurring work

Ask Claude to run a task on a schedule, like a summary of your inbox every Monday morning. Scheduled tasks can run in the cloud, so they keep going when your computer is off. Learn more in Schedule recurring tasks in Claude Cowork.

Try: "Every weekday at 8 AM, summarize new messages in my team's Slack channels."

Check in from your phone

A task you start at your desk shows up in Claude Mobile too, so you can see how it's going, answer questions from Claude, and redirect the work from anywhere. You can also start a task from your phone, and Claude keeps working in the cloud.

Make Claude your own

  • Skills: Teach Claude how you like a task done, and it follows those steps whenever the task comes up. Learn more in Use skills in Claude.

  • Plugins: Add plugins that bundle skills and connectors for your role. Learn more in Use plugins in Claude.

Choose how much Claude checks with you

A permission setting in the message box controls how independently Claude works:

  • Auto (rolling out as the default on Pro, Max, Ultra, and Team plans): Claude keeps working without stopping to ask about each step, and automated safety checks run before it takes most actions.

  • Manual (default on Enterprise plans, except in the Cowork side panel in Chrome): Claude asks before it takes actions, and you choose whether to allow each one.

You can change the setting at any time, and you can stop or redirect Claude while it works. The setting applies to the whole conversation. For work with real consequences, like sending messages or changing important files, stay close and review what Claude does. Learn more in Use Claude Cowork safely.

You can also set a connector tool to "Always ask." Claude is built to ask before each use of that tool. Learn more in Have Claude always ask before using a connector tool.

Pick up where you left off

  • One conversation list: Your quick questions and longer tasks live together in Recents.

  • Memory: Claude uses what it remembers from your chats in the tasks it works on for you.

  • Projects: Keep files, instructions, and context together for related work. Projects work in every conversation.

  • Instructions for Claude: Set preferences that apply to every conversation in Settings > Your Claude (or Settings > Account in the older Settings layout).

What happened to Claude Cowork?

In the new experience, everything Claude Cowork does is available from any conversation. Your existing Cowork tasks, projects, connectors, skills, artifacts, and files carry over, and those Cowork tasks open as they did before, so you can continue them. On Enterprise plans, tasks that ran on your computer need Cowork on for your role and your organization. If your admin turns Cowork off for your role or your organization, those tasks open read-only. The model picker and the “Code” tab are where they were.

What's in a new place

  • Cowork tasks: Together with your chats in Recents.

  • Global instructions: The Cowork Global instructions setting is now part of Instructions for Claude in Settings > Your Claude (or Settings > Account in the older Settings layout). Check that your instructions are what you want.

  • Web search: There's no web search toggle. Claude searches the web when it helps.

  • Research: Type /deep-research, or click the “+” button below the chat input, then choose “Research.”

  • Files: Files Claude creates appear alongside the conversation. In Claude Desktop, the folder Cowork saved its work to is still there. Look for Storage folder in Settings. Folders you gave Cowork access to are listed under Trusted folders.

  • Memory from local tasks: Memory from Cowork tasks that ran only on your computer stays with those tasks.

How usage works

Everything you do with Claude counts toward your plan's usage limits. Longer agentic tasks that search the web, run code, or create files generally use more than a quick question. While the new experience rolls out, usage may be measured slightly differently for accounts that have it and accounts that don’t. Check your current usage in Settings > Usage, and learn more in Usage limit best practices.

Get started

Open Claude and describe what you need, the way you'd brief a colleague. You'll get better results when you include:

  • Your desired outcome: what you want to end up with, like "a one-page summary" or "a spreadsheet with a tab for each region."

  • The format: how you want the result delivered, like a Word document, a slide deck, or a message you can paste into Slack.

  • Inputs Claude will need: the files, links, or apps Claude should work from.

Not sure where to start? Ask Claude what it can help with.

Current limitations

  • Add from GitHub isn't supported.

  • Branching a conversation from an earlier point isn't available.

  • Incognito chats still work, but Claude can't create files or run code in them.

  • Search doesn't include older Cowork tasks. It covers your chats and new conversations, and you can still find older tasks by name in Recents. If you have the new look, you can find them in Library.

Did this answer your question?