Skip to main content

Public links for shared chats

When you share a chat with a public link, anyone who has the link can view a snapshot of that chat. This article covers who can see it, what's included, and how public links interact with search engines like Google.

Public links are available on Free, Pro, Max, and Ultra plans. Team and Enterprise members can only share chats inside their organization. For how to share and unshare, see Share and unshare chats.

What a public link does

  • It shares a snapshot of the chat as of the moment you shared it. Messages you send afterward stay private unless you update the snapshot.

  • Anyone with the link can open it. No Claude account is required.

  • It's view only. Viewers can't continue the chat.

  • Files you attached to the chat are not included.

  • If Claude used your linked accounts in Personal Finance, anyone with the link can see any figures from your accounts in your messages and Claude’s responses. They can also see a chart or artifact that Claude made, figures included. Learn more in Use Personal Finance in Claude.

  • You can turn it off at any time from the "Share" menu, or from Settings > Privacy under Shared chats. Once it's off, the link stops working.

Can Google or other search engines index my shared chat?

We ask them not to. Every shared chat page carries a "noindex" instruction, which is the standard way to tell Google and other search engines not to show a page in search results. We also don't publish a directory or sitemap of shared chats, and each link is a long random string that can't be guessed.

There are things we can't control:

  • Where the link gets posted. If you (or someone you sent it to) post the link on a public site like a forum, social feed, or blog, anyone who finds it there can open it.

  • Copies. Anyone who can view the page can copy, screenshot, or repost what's in it. Third-party archive and scraping services may save their own copy, and those copies aren't governed by our noindex instruction.

  • Every search engine. Major search engines honor noindex. We can't guarantee every crawler on the internet does.

The simple rule: treat a public link as public. If you wouldn't post the contents on the open web, don't put them behind a public link.

Frequently asked questions

Does someone need a Claude account to open a public link?

No. Anyone with the link can view the snapshot.

I only sent the link to one person. Is it still public?

Yes. A link sent privately won't land in search results on its own, but whoever has it can forward or post it, and there's no way to limit a public link to specific people.

One of my shared chats showed up in search results. What should I do?

Turn off sharing for that chat (Share menu > set to Private, or Settings > Privacy > Shared chats). The link stops working immediately, so nobody can click through and read it. Search engines drop dead and noindexed pages on their own recrawl schedule, which can take some time. For Google, you can speed this up with their Remove outdated content tool. If a third-party site saved a copy, you'll need to contact that site directly.

If I turn off a public link, are copies deleted too?

No. Turning it off disables the link on claude.ai. It can't remove copies, screenshots, or archives someone else already made.

Can Team or Enterprise members create public links?

No. On Team and Enterprise plans, shared chats are only visible to signed-in members of the same organization.

Did this answer your question?