Skip to main content

Share a chat with specific people

You can share a chat with specific people by inviting them by email. This is the default way to share a chat and keeps it private to the people you choose. Invited people can view a snapshot of the chat but can't reply, copy it into their own account, or continue the conversation.

Sharing with specific people is available on all plans (Free, Pro, Max, Ultra, Team, and Enterprise) on claude.ai. If you want anyone with the link to be able to view a chat instead, see Public links for shared chats.

Invite people to a chat

  1. Open the chat and click "Share" in the upper right corner. If you don't see it, click the arrow next to the chat's title and select "Share session" or "Share chat."

  2. Under People with access, enter one or more email addresses.

  3. Click "Send."

Each person gets an email with your name and the chat title and a link to open the chat. The invite only works for the email address you entered. If someone forwards the email, the link won't open for anyone else.

Note: There's a limit on how many people you can invite in a day. If you hit it, you'll see a message in the share dialog and can try again later.

What invited people can see

Sharing creates a snapshot of the chat at the moment you share it. People you invite see:

  • All messages in the chat up to that point, including artifacts

  • Your name as the person who shared it

They don't see:

  • Messages you send after sharing (unless you update the shared chat, see below)

  • Files you attached to the chat (unless sharing was done within your organization)

  • Raw data from connectors or MCP tool calls, only Claude's final responses

Shared chats are view only. Recipients can't continue the chat, copy it to their account, or download files from it.

If the person doesn't have a Claude account

You can invite any email address. If the person doesn't have a Claude account yet, the invite email takes them to sign up with that email already filled in. A free account is enough to view the chat. Once they finish signing up, they land on the chat you shared.

A few things to know:

  • The invite shows as Pending in your share dialog until they open it. You can remove a pending invite at any time.

  • Pending invites expire after 30 days if they aren't opened.

  • The person needs to sign up with the exact email you invited. If they sign in with Google or Apple using a different email, they'll see "You need access."

Change who has access or stop sharing

To remove someone:

  1. Click "Share" on the chat. If you don't see it, click the arrow next to the chat's title and select "Share session" or "Share chat."

  2. Under People with access, find the person and remove them.

To stop sharing the chat entirely, click "Turn off" in the share dialog. The link stops working for everyone right away.

You can also review everything you've shared from Settings > Privacy under Shared chats. This lists each shared chat with the date and who has access, and lets you turn off sharing per chat.

Update a shared chat

People you invite see the chat as it was when you shared it. If you keep chatting and want them to see the new messages, open the share dialog and click "Update shared chat." This replaces the old snapshot with the current one for everyone who has access.

Sharing on Team and Enterprise plans

On Team and Enterprise plans, sharing stays inside your organization unless an admin turns on external sharing:

  • You can invite members of your organization. You can invite people outside it only if an admin has turned on Share chats externally.

  • Under General access, you can choose "Anyone at [your organization]" so any signed-in member with the link can view the chat, unless an admin has turned this option off.

  • Public links aren't available.

  • A coworker who isn't a member of your organization yet counts as outside it, so you can invite them only if an admin has turned on Share chats externally.

  • On Enterprise plans, admins can export audit logs that include sharing activity.

Admins control chat sharing in Organization settings > Data and privacy, in the Sharing section:

  • Share chats: Turns chat sharing on or off for your organization. The two settings below apply only while this is on. Turning it off also turns off Share chats externally, and people outside your organization don't get access back.

  • Share chats with everyone in your organization: On by default. When it's off, members can share only with specific people and groups. Chats already shared with everyone open only for the people and groups they were shared with, until you turn this back on.

  • Share chats externally: Off by default. When it's on, members can invite anyone outside your organization by email. Each person signs in with the invited email address and sees a view-only snapshot of that chat. If you turn it off, people outside your organization lose access to shared chats, and turning it back on doesn't restore their access. This setting isn't available for HIPAA-ready organizations or organizations that use customer-managed encryption keys. If you don't see this setting, it isn't available for your organization.

Open a chat someone shared with you

Click the link in the invite email and sign in with the email address the invite was sent to. If you see "You need access," check which account you're signed into. The page shows your current account so you can switch if needed.

Frequently asked questions

Can people I invite forward the chat to someone else?

No. The link only opens for the invited email. They'd need to ask you to add the other person.

Can I give someone edit access or let them continue the chat?

No. Shared chats are view only.

Does the person I invite know I checked whether they have an account?

We never tell you whether an email has a Claude account. Every invite looks the same on your end until it's opened.

What happens if I delete the chat?

The shared snapshot is removed and the link stops working.

Can I share from the mobile app?

Not yet. Sharing with specific people is available on claude.ai on the web. You can open a chat shared with you on any device.

Did this answer your question?