Skip to main content

Assign a program to workspaces in Claude Console

Anthropic offers several verification programs, such as the Cyber Verification Program, or access to models that might not be generally available. In order to gain access to these programs, go to our Verification Portal to see what programs are available to you, and apply.

Once you’ve applied and been approved for a program, Anthropic issues a “program” to your organization. In order for it to be used, you must assign it to a group of people within the organization. In the Claude Console, a program applies to workspaces, either automatically (for programs like the Cyber Verification Program) or by assignment.

This article covers how to enable programs for the Console.

Before you start

  • Your organization must already have a grant. Grants appear only after Anthropic issues one to your organization. To apply to a specific program, go to our Verification Portal to see what programs are available.

  • In the Console, you need to be an organization Admin. Other roles cannot view or manage grants.

Give a Console workspace access

In the Console, programs are issued to your organization and apply to workspaces. Some programs, such as the Cyber Verification Program, apply automatically to every workspace that meets their requirements. Others need workspaces assigned. A program only applies to API traffic from workspaces that meet its requirements.

Follow these steps:

  1. Sign in to the Console as an organization Admin. Go to Organization settings > Programs. The program card shows whether it applies automatically or needs workspaces assigned.

  2. Select the program to open its page. The Workspaces table shows each workspace's status. A workspace marked with an issue does not meet a requirement yet.

    Hover over the issue to see which requirement is not met.

  3. To give a workspace access, make it meet the requirements. Open the workspace, select "Manage," then "Programs," and check the Qualifications panel.

  4. Fix the requirement. For the Cyber Verification Program, turn on data retention under Manage, then Privacy controls. Then select "Rerun."

  5. The program shows Active for the workspace.

Troubleshooting

  • The Grants page is missing. Your organization does not have a grant yet, or you are not an organization Admin. Contact your Anthropic account team or your admin.

  • The workspace shows as inactive. Open the workspace, select "Manage," then "Programs," and check the Qualifications panel for an unmet requirement. Fix each unmet requirement and try again.

  • The grant is over its seat limit. Some programs have a seat cap. Assigned workspaces lose access until your organization is back under the limit. Reduce the number of members counted toward the grant, then check again.

  • You are trying to use the default Console workspace. Some programs don't allow the program to be assigned to the default workspace. If the default workspace isn’t working, assign a different workspace or create a new one.

Did this answer your question?