# Turn on data retention for a Workspace in a zero data retention organization

This article shows you how to turn on 30-day data retention for a Workspace in your Claude Console organization when your organization uses zero data retention (ZDR).

This is only available to organizations on the Claude API that use zero data retention. Organizations that already retain data for 30 days don’t have this setting.

## Why a Workspace needs data retention

**[Covered Models](https://support.claude.com/en/articles/15425695-covered-models)**, such as Claude Fable 5.1, require 30-day data retention and aren't available under zero data retention unless Anthropic has expressly authorized it for your organization (for example, under Enterprise Frontier Safeguards). If not, you need to turn on data retention. Data retention is configured at the Workspace level, so you need to turn it on for each Workspace you’d like to use Covered Models in.

Requests to Covered Models from a Workspace with retention off return an error like this one:

"In order to access this model, your organization or Workspace must have data retention enabled."

## Before you begin

Before you start, make sure that:

- You're an Admin, Owner, or Primary Owner of the organization. Users with other roles who are members of the Workspace can see the setting but can't change it.

- You're working in a Workspace other than the default Workspace. Retention for the default Workspace is managed at the organization level, so create a new Workspace if you need one. Learn more about **[creating and managing Workspaces](https://support.claude.com/en/articles/9796807)**.

## Turn on data retention for a Workspace

The setting is on your organization's **Data retention** page, where a dropdown menu at the top of the page lets you pick the organization or a Workspace.

To turn on data retention for a Workspace:

1. Log in to the **[Claude Console](https://platform.claude.com/login)**.

2. Go to the **Data retention** page (platform.claude.com/settings/privacy).

3. Select the Workspace from the dropdown menu at the top of the page.

4. Select "Standard data retention (30-day retention)" and click "Save."

5. Review and accept the terms in the confirmation dialog. By accepting, you acknowledge that Section F of the **Service Specific Terms** applies to this Workspace and supplements your organization's agreement with Anthropic. Data retention turns on for the Workspace only after you accept.

## See which Workspaces have retention on

To see which Workspaces have data retention on, navigate to the **Workspaces** page (<https://platform.claude.com/settings/workspaces>) and click the menu button to the right of the Workspace you want to check. Select "Data retention" to see if the Workspace is using either **Zero data retention** or **30 day retention**.

## What changes after you turn it on

- The change applies to new requests right away. In rare cases it can take up to an hour.

- Inputs, Outputs, and other data from this Workspace are retained for 30 days by default and may be accessed by Anthropic for safety and security purposes.

- The change isn't retroactive. It applies only to requests sent after you turn on retention.

- Your organization's zero data retention no longer applies to this Workspace while retention is on. Other Workspaces aren't affected.

- Requests to Covered Models from this Workspace's API keys now succeed, as long as your organization already has access to the model. You don't need new API keys.

**Important:** This setting covers API requests and responses from the Workspace. It doesn't cover features that need to store data to work, such as the Batch API, the Files API, and Claude Managed Agents sessions. Learn more about **[which features are eligible for zero data retention](https://platform.claude.com/docs/en/manage-claude/api-and-data-retention#feature-eligibility)**.

## Turn off data retention for a Workspace

You can turn retention off again from the **Data retention** page (platform.claude.com/settings/privacy). If the Workspace uses customer-managed encryption keys, you can't turn retention off. If a program on the Workspace requires retention, turning it off removes that program.