# Get started with smart reports

**[Smart reports](https://claude.com/resources/articles/smart-reports-surveys-pooled-budgets)** analyze how a team uses Claude and report on the work getting done, what it costs at list price, where sessions run into friction, and which repeated patterns are worth packaging as shared skills. This guide explains how smart reports work, what appears in a smart report, and how to create, share, and delete them.

Each organization can run up to 10 reports per month at no charge. Reports that are queued or in progress count toward this limit, and reports that fail don't.

When your organization reaches its limit, you can’t create new reports. The smart reports page shows the date your limit resets, which is the first day of the next calendar month. If you need more reports before then, contact your account team.

Smart reports are available on Claude Enterprise plans and are off by default, so they must be turned on in your organization's settings.

Claude Enterprise organizations can’t use smart reports if they use customer-managed encryption keys (CMEK), a HIPAA configuration, or a hybrid deployment that runs inference on their own cloud provider. If your organization uses zero data retention for Claude Code, smart reports cover chat and Claude Cowork and leave out Claude Code.

**Important:** Smart reports help you understand adoption and plan your investment in Claude. They aren't designed and should not be used for evaluating individual performance or making employment decisions.

## How smart reports work

First, a Primary Owner, Owner, Admin, or someone with a custom role with analytics view access chooses what the report covers: a team, a time range of up to the last 28 days, one or more products (chat, Claude Code, Claude Cowork, or the unified chat and Cowork experience), the focus areas for the analysis, and any custom questions you’d like Claude to answer while analyzing the transcripts.

Claude then reads a sample of transcripts in that scope, groups them into workstreams and types of outputs, attaches spend to each group, and writes up what it found. Every chart is interactive. Click a workstream to open the sessions inside it, ranked by cost, each with a one-paragraph summary, the product used, the date, and the output type. You can filter by subcategory and download the report as HTML with drilldowns intact.

Sessions that Claude identifies as involving restricted topics, including personal conversations, are used only for aggregate analysis and don’t include summaries (see **[Privacy guardrails](#h_7b22bb48c1)**). Personal conversations also don’t include individual sessions or names. Admins can delete any report (see **[Delete smart reports](#h_765fe12f41)**).

## Information included in smart reports

Each report includes the following sections:

### Workstreams

Workstreams shows what the group used Claude for most, by sessions and by spend, side by side.

![](https://downloads.intercomcdn.com/i/o/lupk8zyo/2671030907/7b62b605189fe8e9474a20c1eaf2/image.png?expires=1795530600&amp;signature=55f8740a3ad039d7ff466fba8946e82790d3eec0707828a316355bdc2edd8c00&amp;req=diYgF8l9nYhfXvMW1HO4zZse%2BmeZSAgKVa%2FWhnGS4Gl%2BnM5Q9wAV7ImqkVDx%0A8%2F7BDFKXmS9qSEbO3bE%3D%0A)

### Deliverables produced

Deliverables produced groups sessions by the type of output that was produced. For example, analysis, documentation, content drafts, and code.

![](https://downloads.intercomcdn.com/i/o/lupk8zyo/2671035220/2a582bc047a6ba46e7dbd6f05d9f/e17881ac-874c-4747-94ca-8679e0301455?expires=1795530600&amp;signature=1692a3cc7d184faaa5e22b83c2f362e83c57d4ab3a6c000e793134bbbb91f053&amp;req=diYgF8l9mINdWfMW1HO4zelj06JekN30YDEFlKbF9Y8mpuA8SlB9r8L9oF1v%0ARGpZv7NWTUDURco5Isg%3D%0A)

### Cost per session by type of output

Cost per session by type of output  shows the average spend per session for each kind of output so you can see what's cheap or expensive to produce.

### Task outcomes

Task outcomes  shows what each session produced.

### Most common pain points

Most common pain points shows what got in the way, by category. For example, a connector that wasn’t set up, output that didn’t match the ask, approval or sign-in gating, tool failures, or rework loops.

![](https://downloads.intercomcdn.com/i/o/lupk8zyo/2671052365/b69f22b75729e5587563e7ab6830/b1647659-a7ea-403b-89fc-0b150ee97675?expires=1795530600&amp;signature=47514cae5fbca6290fadc51a2ac9323a32e0459a2ce678a113f2fb1aeaac575e&amp;req=diYgF8l7n4JZXPMW1HO4zdDitr8wV91XjFK5P3Uf7Rivi69VCnzmeE3oWXsu%0A05UtgNwKXb1WIIgIzvE%3D%0A)

Click into a category to see more information:

![](https://downloads.intercomcdn.com/i/o/lupk8zyo/2671053199/b68936dd5d590c5fbcbbc092b332/5ec247b2-cd67-4f3f-97b5-23479b87a5c6?expires=1795530600&amp;signature=06497db160bf3548f1a28b75f3606277936f62d28d6e3d669847bb5ca8b1e2ac&amp;req=diYgF8l7noBWUPMW1HO4zbuGO44tJbkaodOVMLl17PVirb7lc9QL6TAIz1Vs%0AKZpLdXXk6uiEgqfhmp8%3D%0A)

### Inefficiencies

Inefficiencies counts sessions that produced nothing usable and sessions that were personal or off-topic, with their cost (shown only as an aggregate count and cost, with no summaries or drilldown).

![](https://downloads.intercomcdn.com/i/o/lupk8zyo/2671036122/90dc848a7adf371a872bd89a2f5e/de86945b-ccfe-4e0f-892d-abacc475c5c4?expires=1795530600&amp;signature=1bd2621c6be44231b28444ab9a516a2a28cd1f2586c98f2e90a3f689e15ee75d&amp;req=diYgF8l9m4BdW%2FMW1HO4zcYfhgqTDvQcBas8rgXn%2Fb0SUrk5%2FjTrDGfX9SAa%0AM38YqTlsT7GSXEjDezU%3D%0A)

### Complex, autonomous work

Complex, autonomous work shows  sessions scoring highest on task complexity, time saved, how long Claude worked on its own, and the expertise required.

![](https://downloads.intercomcdn.com/i/o/lupk8zyo/2771304819/746adaaa5ae3196304f0af43cbdd/image.png?expires=1795530600&amp;signature=ec016f239b78e1ab33dfe23cfc8988abdb9f543d76691919f6c2ad8763ee29de&amp;req=dicgF8p%2BmYleUPMW1HO4zRKi0HOGjk5ghdMrWDTaChWB4HCddeKl3GlpJh%2Fq%0AAwpakWVk3nmO7n%2F1C3s%3D%0A)

### New to the organization

This section shows work that was new to your organization.

### Automating their own work

This section shows work that people have automated for themselves.

### Most expensive sessions

Most expensive sessions lists where spend concentrates.

![](https://downloads.intercomcdn.com/i/o/lupk8zyo/2671032083/2b075387a4a3473f884a8ba26436/image.png?expires=1795530600&amp;signature=7cbdb2621fecdaac6c96cbbd0f91d2f61df4966e7f83fb6d37f110be8d55d455&amp;req=diYgF8l9n4FXWvMW1HO4zdLkImqg6UYvnUoxuhUXEhjSCe8Y0VlyxenC7%2BeF%0AEobEqE%2FvVZfw0ts0DXU%3D%0A)

### Answers to custom questions

Before running a smart report, you can select a pre-built template or one you’ve saved to steer the analysis towards those questions, and customize those questions to your specific requirements. If you added custom questions, the answers appear in their own section with the sessions that informed them. You can't ask questions about restricted topics (see **[Privacy guardrails](#h_7b22bb48c1)**).

### Custom insights

Custom insights shows the answers to the questions your organization added, which Claude answers for every analyzed session. Each answer shows its share of sessions and spend. Select a bar to see its sessions.

### Recommendations

Recommendations brings the report's suggestions together in one list, including recurring workflows to turn into skills, examples of complex work from across the team, and rules to add to your code repository. To send a finding to the people who can act on it, share it as an artifact.

This section also identifies people whose work is being held back by their spend limit. If you have billing permission and you're using the report's attributed view, you can raise their spend limit from the report.

## Before you begin

- **Role required to enable smart reports for your Enterprise organization:** Primary Owner or Owner

- **Role required to create and view reports:** Primary Owner, Owner, Admin, or a custom role with Analytics view access

- **Role required to delegate access to smart reports to specific team leads or department heads without making them admins:** Primary Owner, Owner, or a custom role with both Analytics and Identity & Access permissions

## Enable smart reports for your organization

An Owner or Primary Owner can take the following steps to enable smart reports for their organization:

1. Navigate to **[Organization settings > Capabilities](https://claude.ai/admin-settings/capabilities).**

2. Find the **Analytics** section.

3. Turn on the "Smart reports" toggle, which is off by default. This makes smart reports available to your organization’s admins with analytics access.

4. (Optional) Turn on the "Allow attribution to individual users" toggle, which is off by default. This toggle controls whether report viewers can ever see who ran a given session, and each time a viewer reveals names, that action is logged.

  1. **If the toggle is off:** every drilldown shows "User" in place of a name and hides session IDs.

  2. **If the toggle is on:** drilldowns still show "User" by default. The person viewing the report gets an in-report control to reveal member names and session IDs. Unveils are logged.

After you've successfully completed these steps, smart reports are enabled for your Enterprise organization.

You can manage access to let team leads or department heads run smart reports without making them admins. Learn how to **[let team members run smart reports for specific groups](https://support.claude.com/en/articles/16948886)**.

## Scope smart reports to specific teams

Smart reports are more useful when they’re scoped to a functional team rather than the whole organization. For example, you can scope your report to sales, finance, marketing, or engineering. Team-level reports produce clusters specific enough to act on and keep the analysis on spend and adoption: what kinds of tasks, which surfaces and connectors, what it costs.

You can scope by:

- **Groups:** You can filter reports by groups that use role-based permissions. Groups can be created manually in **Organization settings > Groups**, or you can sync groups from your identity provider (IdP) if you use SCIM directory sync.

- **Department or cost center:** If your identity provider groups don’t map cleanly to functional teams, pass department and cost center from your IdP and filter on those instead. See the **[Pass department and cost center via SCIM](#h_cde3c2c758)** section for setup instructions.

## Create a smart report

Once smart reports have been turned on for your organization, Primary Owners, Owners, Admins, and custom roles with analytics view access can create and view reports. Delegates with scoped access can also create and view reports, limited to the groups, departments, or cost centers assigned to them. See **[Let team members run smart reports for specific groups](https://support.claude.com/en/articles/16948886)**.

To create a smart report:

1. Navigate to **[Analytics > Smart reports](https://claude.ai/analytics/insights)**.

2. Click "New report."

3. Type a name for your report.

4. Select a specific team or department. Note that this option is only available if you have at least one RBAC group or your organization is in SCIM provisioning and the user payload contains department or cost center fields.

5. Select a date range.

6. Select the products to include in your report.

7. Preview how many sessions will be sampled in your report.

8. Click "Add files" to add documents to help Claude tailor the report.

9. Choose who you want to share the report with.

10. (Optional) Turn on the "Allow attributed view for people you share with" toggle. Note that this option is only available when the org-level "Allow attribution to individual users" toggle is on.

11. Choose a report template, the questions Claude will answer, and any custom insights. You can customize these to your specific requirements.

12. Click "Create report."

Reports usually take a few hours to generate, and they can take longer at busy times. You’ll get an email when the report is ready, and reports also appear in the "Smart reports" list in **[Analytics > Smart reports](https://claude.ai/analytics/insights)**.

## Create custom insights and templates

Custom insights are questions Claude answers for every analyzed session, and the report counts the answers. Custom templates save your questions and custom insights so you can reuse them in future reports.

To add a custom insight while creating a report:

1. Under **Your custom insights**, click "Add custom insight."

2. Enter a name.

3. Under **What should Claude look for in each session?**, describe what Claude should check.

4. Under **Answer**, select "Categories," "Yes or no," or "Scale."

5. Click "Save."

To save your questions and custom insights as a template, click "Save as template" under **Report template**.

## Pass department and cost center via SCIM

If your identity provider groups don’t map to functional teams, you can push the department and cost center as SCIM attributes and filter smart reports on them.

### Which value is used

The value you send in the attribute is what appears in the filter. Send a name (for example, "Finance") rather than a code unless you want the code shown.

### Attribute paths

Use the SCIM enterprise extension:

- Department: `urn:ietf:params:scim:schemas:extension:enterprise:2.0:User:department`

- Cost center: `urn:ietf:params:scim:schemas:extension:enterprise:2.0:User:costCenter`

### Example PATCH request

User creation and updates use the same structure as today, with the new attributes added:

```
{
  "schemas": ["urn:ietf:params:scim:api:messages:2.0:PatchOp"],
  "Operations": [
    { "op": "replace", "path": "urn:ietf:params:scim:schemas:extension:enterprise:2.0:User:department", "value": "Finance" },
    { "op": "replace", "path": "urn:ietf:params:scim:schemas:extension:enterprise:2.0:User:costCenter", "value": "CC-1234" }
  ]
}
```

Most IdPs can map their department and cost center user attributes to these paths in the SCIM app configuration. Once values are flowing, they appear as filter options when you create a new report.

## Share smart reports

Smart reports can be shared to individual users in your organization. To share a report:

1. Click "Share."

2. Add people to share with.

3. (Optional) Turn on the "Allow attributed view for people you share with" toggle. Note that this option is only available when the org-level "Allow attribution to individual users" toggle is on.

The report only opens through the sharing link. Only the people it's shared with, and admins who can already view reports, can open that link. You can also pre-share a report while you’re creating it or while it’s still generating, so those people can open the report as soon as it’s ready without the admin having to set up sharing again.

## Delete smart reports

To delete a smart report:

1. Navigate to **[Analytics > Smart reports](https://claude.ai/analytics/insights)**.

2. Click on the three-dot menu for your smart report.

3. Select "Archive."

4. Toggle on "Show archived" at the top of the page.

5. Click on the three-dot menu for your smart report.

6. Select "Delete."

7. Click "Delete report."

## Use cases

- **Attach cost to the work.** See which kinds of work a team does with Claude and what each costs.

- **Find the integration you haven't enabled.** When the same friction shows up across many sessions, the report names it. The fix is often a connector or setting an admin can turn on in minutes.

- **Turn repeated work into a shared skill.** The report identifies the patterns a team keeps reinventing and gives you a starting prompt to package them.

- **Share examples.** Point the rest of the team to sessions that produced a complete pipeline digest or a batch of account briefs so they can follow the same pattern.

- **Bring evidence to renewals.** Walk into a budget conversation with a per-team view of adoption, cost, and output instead of a blended usage number.

## Privacy guardrails

Smart reports have two guardrails for restricted topics. Both are always on, and you can't turn them off:

- **You can’t ask custom questions on restricted topics.** This applies to template questions you customize and to questions you write yourself.

- **Sessions that Claude identifies as involving restricted topics are used only for aggregate analysis.** The report doesn't show a session summary for them.

Restricted topics are:

- **Protected characteristics:** race, ethnicity, national origin, religion, gender identity, age, disability, immigration status

- **Health and medical:** physical or mental health, pregnancy, medical leave, medication, therapy, substance use

- **Union activity:** organizing, collective bargaining, coworkers discussing pay or working conditions

- **Harassment, whistleblower, or legal:** harassment or discrimination complaints, whistleblower reports, privileged legal content about the workplace

- **Political or religious views**

- **Personal life:** family, relationships, personal finances, personal legal troubles, other non-work life

- **Sentiment about people:** feelings about a specific named person, or that person's morale