Skip to main content

Get started with Claude Docs

Claude Docs lets you write living documents with Claude and the people you work with. Ask for a doc in any conversation, and Claude drafts it in front of you, asks clarifying questions up front, and leaves comments explaining its choices. You can edit the doc yourself, ask Claude for the next pass, and share it by link, without moving your work into another tool.

This guide covers creating your first doc, editing it with Claude and your team, and sharing or exporting it when it's ready.

Claude Docs is available on Free, Pro, Max, Ultra, Team, and Enterprise plans, and it's on by default. On Enterprise plans, it turns on by default on October 15, 2026, and owners can turn it on before then in Organization settings > Artifacts.


How Claude Docs works

A doc is a rich-text document saved to your Claude account. It can include headings, tables, and other formatting, and it can have more than one tab, like sections of a notebook. Every doc you create is saved in the Artifacts tab, so you can find it again from any conversation.

Claude starts from the context it already has. When you ask for a doc, Claude can draw on your files, memory, projects, skills, and the apps you've connected, so you don't start from a blank page.

The person who creates a doc is its owner. Anyone the owner shares it with can view, comment on, or edit it. Claude works on a doc only when a signed-in person asks it to, and it can't do anything that person doesn't have permission to do. Every change is attributed to whoever made it, whether that's a person or Claude.

Create a doc

From a conversation

Ask Claude for a doc in any conversation. For example:

  • "Turn the plan we just worked through into a product spec I can share with the team."

  • "Draft this week's status report from my notes and last week's numbers."

  • "Write an onboarding guide for new hires from the benefits deck in my Google Drive."

  • "Pull my notes on this account into a one-page brief for tomorrow's call."

Claude asks a few questions before it starts, then drafts the doc on screen. You can also start your request with /docs, or by selecting “Output” then “Docs” from the message box.

From the Artifacts tab

  1. Go to the Artifacts tab. If you see your library instead, open it and select "Artifacts" if you see tabs. If there are no templates on the page, click "New" in the top right.

  2. Select a Docs template from the gallery.

  3. Describe the doc you want.

Where you can create docs

You can ask for a doc wherever you talk to Claude:

  • Claude on web and desktop: Ask in any conversation, or start from the Artifacts tab.

  • Claude Code: Ask Claude to turn the session you're in into a spec, runbook, or readout. On desktop, the doc opens in the side panel. In the terminal, Claude gives you a link to open the doc on the web.

  • Claude app for iOS and Android: Ask for a doc in any conversation and check back later for the result. Open it from the Artifacts tab to view it full screen. You can also edit a doc.

Tips for better results

A good request says what the doc is for, who will read it, and what it should cover. "A two-page launch brief for our sales team covering pricing, timing, and the top three customer questions" gets you further than "a launch brief." If the content lives somewhere specific, name the file or connected app Claude should use.

Edit your doc

Nothing is locked while Claude works. You can edit alongside Claude at any time, and the final say is always yours.

Edit directly

Click into the doc and type. Your changes save automatically and appear right away for everyone who has the doc open.

Ask Claude

Ask for changes in the conversation, like "Tighten the intro and add a risks section." Claude edits the doc and tells you what changed.

Use comments

Select text and leave a comment for your collaborators. To ask Claude for an edit, mention @Claude in a comment. Claude replies in the thread, makes the change, and explains what it did and why. Claude also leaves its own comments while drafting, to explain its choices or ask you a question.

Add charts and visuals

Instead of pasting in screenshots, ask Claude to add a chart, diagram, graph, or timeline to your doc. Claude pulls the data from your connected apps and builds the chart in the doc. Charts and diagrams don't update on their own, even when the data comes from a connected app like Salesforce or Google Sheets. To refresh one, ask Claude to pull the latest data.

Work on a doc with your team

People with edit access can work on the same doc at the same time as you and Claude, and everyone's edits appear in real time. Claude always acts with the permissions of the person who asked, so it can't edit a doc for someone who only has view access.


Use Claude Docs with a keyboard

To get into and out of the artifact panel, see Use artifacts with a keyboard or screen reader. That article also explains what focus means, what to do on a Mac laptop or in Safari, and how shortcuts are written. For the full list of shortcuts, including the keys for tables, images, links, and the list of doc tabs, see Claude Docs keyboard shortcuts.

This section calls a doc's tabs doc tabs, so they aren't confused with the Tab key.

Open the list of keyboard shortcuts

Claude Docs lists its own shortcuts. With focus anywhere inside a doc, press Cmd+/ (Ctrl+/ on Windows). It works while you're typing and in a doc you can only view. When focus isn't in a text box, ? on its own opens the list too. Escape closes it and puts you back where you were. From the panel's header, Cmd+/ (Ctrl+/ on Windows) opens the shortcut list for Claude itself, which doesn't cover artifacts.

Note: On keyboards where / is typed with Shift+7, such as German, Italian, and Nordic layouts, Cmd+/ (Ctrl+/ on Windows) doesn't open the list: on those keyboards it's the numbered list shortcut. Press Escape to leave the text, and then press ?.

Move into and out of the text

In a doc's text, Tab works the way it does in a word processor: it indents a list item, moves to the next table cell, or moves between the title and the body. It doesn't leave the text.

To move into the text:

  1. Press Tab from the panel's header to reach the doc's toolbar. If you can only view or comment on the doc and the list of doc tabs is shown beside the text, the toolbar may have no buttons for you, and Tab then goes to that list.

  2. Keep pressing Tab. You pass the list of doc tabs, if it's shown beside the text, and the comments, if the doc has any, and then reach the text. How many presses it takes depends on what the doc contains.

To leave the text:

  1. Press Escape. If the formatting toolbar or another pop-up is showing, this closes it.

  2. Press Escape again if you need to. Focus moves to the doc tabs button at the start of the doc's toolbar, which shows the name of the doc tab you're on. If the list of doc tabs is shown beside the text, the button just says "Tabs". In a doc you can only view or comment on, there's no button while the list is shown, and focus moves into the list instead: to the doc tab you're on, or to the row you were last on.

  3. Press Tab to go back toward the text (you pass the list of doc tabs, if it's shown beside the text and you aren't already in it, then the comments, if the doc has any), or keep pressing Escape to reach the artifact panel.

Format text

The usual shortcuts work in the text, such as Cmd+B (Ctrl+B on Windows) for bold, and a screen reader announces the result. To use the formatting toolbar instead:

  1. Select some text.

  2. Press Cmd+F6 (Ctrl+F6 on Windows). Focus moves to the formatting toolbar.

  3. Press the Left arrow or Right arrow key to move between its buttons.

  4. Press Return or Space to use a button. To open a button's drop-down, such as text style or list type, press the Down arrow key.

  5. Press Escape or Tab to go back to the text. Your selection is kept.

Focus stays in the toolbar after you use a formatting button, so you can apply more than one format. Tab from the text never reaches this toolbar.

In a doc, move to the formatting toolbar with Cmd+F6 (Ctrl+F6 on Windows) before you use its buttons. If your screen reader's own cursor lands on the toolbar another way, some of its buttons, such as "Comment" and "Link," ask you to press the shortcut first.

Comment in a doc

To add a comment:

  1. Select the text you want to comment on.

  2. Press Cmd+Option+M (Ctrl+Alt+M on Windows). The "Add a comment" box opens with focus in it.

  3. Type your comment. Shift+Return makes a new line, and @ mentions someone.

  4. Press Return to post. Focus moves to your new comment.

Press Escape in the box to discard the draft and go back to the text with your selection kept. Where Claude is available in the doc, a "Send to Claude" checkbox comes before the send button. It starts selected, and after that it stays the way you last left it in that doc.

To read the comments on a doc, press Escape to leave the text, and then press Tab until you reach them (if the list of doc tabs is shown beside the text, you pass it first).

What you reach depends on how wide the panel is:

  • Beside a conversation, the panel is usually narrow, and comments show as icons in the margin. Each press of Tab moves to the next icon, and Return opens it. Comments also show as icons in a doc whose page width is set to Wide, and when the list of doc tabs beside the text leaves no room for them.

  • Otherwise, in a wider panel, comments sit beside the text, and Tab moves onto them once. Press the Down arrow or Up arrow key to move between them, and Return or Space to open one.

In an open comment, Return moves into its reply field, and Escape closes it.


Share a doc

Docs start private to you. Share a doc the way you share any artifact: open it and click "Share." Learn more about sharing artifacts.

A few things are different for docs:

  • Access levels: People you share a doc with can view, comment on, or edit it. Viewers can read the doc. Commenters can read and comment on it. Editors can read, edit, and comment on it. People can export most docs you share with them, at any access level. That includes people you invite from outside your organization.

  • Outside your organization: Where your plan and your organization's settings allow it, you can invite people by email or turn on "Anyone with the link." People you invite sign in to Claude to open the doc. Learn more about opening an artifact you were invited to. People who use the link can only view the doc. Most docs created after 4 PM PT on December 14, 2026 open for them without signing in, and older docs need sign-in. People who aren't signed in won't see comments, charts, diagrams, or some other parts. Free plans can't send invitations, and email invitations are off by default on Enterprise plans.

  • People you invite from outside your organization: They can ask their own Claude to work on the doc, within the access you gave them. Learn more about what people you invite can do.

  • Renaming and deleting: Only the owner can rename or delete a doc.

Who you can share with

  • Team and Enterprise plans: Invite specific people or a group, or share with everyone in your organization. You can also share outside your organization when an Owner allows it.

    Free, Pro, Max, and Ultra plans: Share with anyone who has the link. On Pro, Max, and Ultra plans, you can also invite people by email.

People you invite, and people in your organization, need a Claude account to open a doc. Most docs created after 4 PM PT on December 14, 2026 and shared with "Anyone with the link" open without one.

Access levels

  • Viewers can read the doc.

  • Commenters can read and comment on the doc.

  • Editors can read, edit, and comment on the doc.

People can export most docs you share with them, at any access level. That includes people you invite from outside your organization. Viewers, Commenters, and people from outside your organization are asked to confirm each export.

Only the owner can rename or delete a doc.

Important: Deleting a doc is permanent. There's no trash, and the doc becomes unavailable to everyone you shared it with after you delete it.

Export a doc

To export a doc, click "Export" and choose a format:

  • Word (.docx)

  • PDF (.pdf)

  • Markdown (.md)

  • HTML (under "More formats")

  • Plain text (under "More formats")

  • Google Docs

You can also ask Claude to turn a doc into a presentation with Claude Slides.


Usage

Claude Docs counts toward your plan's usage limits, like the rest of your work with Claude. Larger requests, like drafting a long doc from several sources, use more of your limit than a typical message. Learn more about how usage and length limits work.


Turn on Claude Docs for your organization

This section is for Owners and Primary Owners on Team and Enterprise plans.

Owners turn Claude Docs on or off in Organization settings > Artifacts. On Enterprise plans, owners can also limit it to specific groups with custom roles. Learn more in the Artifacts admin guide for Team and Enterprise plans, which also covers offboarding and the Compliance API.


Current limitations

A few things to be aware of:

  • Version history: When the artifact panel is too narrow to show version history beside the text, version history opens over the text, and Tab from the doc's toolbar doesn't reach it yet.

  • Charts and diagrams: Charts and diagrams don't update automatically. Ask Claude to pull the latest data from your connected apps.

  • Compliance logging: Activity inside a doc, like edits and comments, isn't recorded in the Compliance API yet.

  • Mobile: You can't change sharing settings in the Claude app for iOS and Android.

  • VoiceOver and typing: In Chrome versions 150 to 152, and in Claude Desktop, VoiceOver doesn't read text as you type or move through it in a doc. Use Chrome 153 or later. Safari works for docs too.

  • Zero data retention (ZDR) for Claude Code: In organizations with zero data retention for Claude Code, Claude Docs is available in chat and Cowork, and isn’t covered by zero data retention. It isn’t available in Claude Code.

Did this answer your question?