# Let team members run smart reports for specific groups

Smart reports show how your organization uses Claude. By default, only Primary Owners, Owners, Admins, and custom roles with analytics view access can create and view smart reports. With delegated access, you can let team leads or department heads run smart reports without making them admins. They can only report on the groups, departments, or cost centers you choose, and they see only the reports they ran or that others share with them.

Smart reports are available on Claude Enterprise plans and aren’t available for organizations using customer-managed encryption keys (CMEK), a HIPAA configuration, or a hybrid deployment. Smart reports are also unavailable for Claude Code for Claude Enterprise organizations that use zero data retention.

**Important:** Smart reports help you understand adoption and plan your investment in Claude. They aren't designed and should not be used for evaluating individual performance or making employment decisions.

## Who can manage access for smart reports

To manage access to smart reports, you must be an Owner or Primary Owner, or in a custom role with both the **Analytics** permission and the **Identity & Access** permission. If you don’t have one of these roles, you won’t see the **Manage access** button.

## Before you begin

- Your organization must be on a Claude Enterprise plan with "Smart reports" turned on in **Organization settings > Capabilities > Analytics**.

- The people you add must be on the **Custom roles** access level, which is set per member in **Organization settings > Members**.

## Step 1: Open Manage access

Go to **[Analytics > Smart reports](https://claude.ai/analytics/insights)** and click "Manage access." The **Who can run reports** screen opens.

The line at the top tells you which roles can run reports. Admins and owners can always run reports.

## Step 2: Add a person

Under **Add people**, type a name or email and pick the person.

Some users appear greyed out with the label **Not on Custom roles**. Change their access level in **[Organization settings > Members](https://claude.ai/admin-settings/members)**, then close and reopen **Manage access** and add them.

## Step 3: Choose what they can report on

The person appears under **People with access**, with the columns **Person** and **Can run reports on**. Nothing is saved for them until you choose a scope.

1. If your organization has more than one kind of scope, select **Group**, **Department**, or **Cost center** in the first dropdown menu.

  1. Groups come from **[Organization settings > Groups](https://claude.ai/admin-settings/groups)**.

  2. Departments and cost centers are offered only if your identity provider provisions members through SCIM with those attributes.

2. Select the group, department, or cost center values in the second dropdown menu.

Each change is saved as soon as you make it and will say "Saved."
​

If you click "Close" while someone still has no scope, or their last change couldn't be saved, the screen asks "Close without saving?" and explains that their access isn't saved.

Keep in mind:

- You can select up to 50 groups, departments, or cost centers of each kind per person.

- A delegate can only run a report on what you assign here. They never get a whole-organization option.

**Note:** People you give access to aren’t notified. They can view smart reports by clicking on their name in the lower left corner in Claude, then going to **[Analytics > Smart reports](https://claude.ai/analytics/insights)**.

## What happens automatically

The first time you save a delegate, smart reports creates two things in your organization:

- A group named **Smart Reports delegates**

- A custom role named **Smart Reports delegates**, assigned to that group, with the **Smart Reports delegated admin** permission

Every person you add is placed in this group, which is how they get permission to run reports. We recommend that you don’t edit these roles manually.

The following badges can appear on a person's row:

- **Not on Custom roles**: the person's access level changed after you added them. Change it back in **[Organization settings > Members](https://claude.ai/admin-settings/members)**.

- **Needs the permission**: this person doesn’t have access to any roles that grant permission to run smart reports (for example, they were removed from the smart reports delegates group). Click **Add to the Smart Reports delegates role** on their row to add them back. If the automatic role itself lost the permission, restore it in **[Organization settings > Roles](https://claude.ai/admin-settings/roles)** first.

## What a delegate sees and can do

- In **Analytics**, delegates see only **Smart Reports**. Their list is titled **Your reports** and contains only the reports they ran.

- When they click "New report," the **People in scope** menu offers only the groups, departments, or cost centers you assigned. All of them are selected to start, and the delegate can narrow the selection.

- Delegates can share their reports with other members of your organization and download them, the same way admins can.

- The attributed view, which shows user emails and session IDs, only appears when your organization's **Allow attribution to individual users** setting is on.

- The same privacy guardrails apply to reports delegates run. Learn more about **[privacy guardrails in smart reports](https://support.claude.com/en/articles/16893491-get-started-with-smart-reports#h_7b22bb48c1)**.

- Reports run by delegates count toward your organization's monthly smart reports limit and share the same limit on reports running at once.

Delegates cannot:

- Run a report on the whole organization, or on anything outside their assigned scope

- See reports other people ran, unless someone shares the report with them

- Rename, archive, or delete reports

- Open **Manage access** or change who can run reports

## Change or remove access

- **To change what someone can report on**, open **Manage access** and change their selections. The new selection replaces their previous scope. Reports they already ran stay available to them.

- **To remove someone**, click the "✕" (**Remove**) button on their row. Their access is removed right away, and you'll see a confirmation that they can no longer run reports. If the smart reports delegates group is used only by the automatic role, they are also taken out of it. Otherwise, remove them from the group in **Organization settings > Groups**. Once they no longer hold the permission, they can't open smart reports, including the reports they ran. Reports they already downloaded aren't affected.

- **When a user is removed from your organization**, they can no longer run reports. Their saved scope is usually removed at the same time. If your identity provider removes users through SCIM, remove them in **Manage access** first so their old scope isn't kept if they're added back later.

- **When a group is deleted, or a department or cost center value no longer exists**, it disappears from the person's row and from their selections. If a delegate tries to run a report with a selection that no longer exists, the report is refused and they can pick again. You can also open their row and choose new values.

## Frequently asked questions

### Can I grant the permission through my own roles instead of the automatic one?

Yes. In **Organization settings > Roles**, the **Smart Reports delegated admin** permission appears under **Product controls**. Adding it to a role isn't enough on its own: each person still needs a scope. Open **Manage access** on the smart reports page, add each person, and choose what they can report on.

### Why is someone greyed out when I try to add them?

They aren't on the **Custom roles** access level, which custom roles (including the automatic one) require. Change it in **Organization settings > Members**, or in your identity provider if it sets access levels.

### Can a delegate see individual users' names or emails?

Only if your organization's **Allow attribution to individual users** setting is on. It is off by default.