Skip to main content

Use Claude in Google Docs, Sheets, and Slides

Claude for Google Workspace adds a Claude sidebar to Google Docs, Google Sheets, and Google Slides. Claude reads the file you have open and edits it directly, so you can draft, analyze, restructure, and restyle without copying content back and forth.

Claude for Google Workspace is available in beta for Pro, Max, Ultra, Team, and Enterprise plans. You also need a Google account that is allowed to install Google Workspace Marketplace apps.

With Claude for Google Workspace, you can:

  • Ask questions about the document, spreadsheet, or deck you have open and get answers that cite where they came from.

  • Have Claude make the edits for you, in place, with every change visible in version history.

  • Build spreadsheet models, write and fix formulas, and clean up data in Sheets.

  • Draft, rewrite, and restructure long documents in Docs.

  • Create new slides or tighten and restyle existing ones in Slides.

  • Use the connectors your organization has already set up in Claude, from inside the sidebar.

This is different from the Google Workspace connectors in Claude, which let Claude search and reference your Drive, Gmail, and Calendar while you chat at claude.ai. The extension works the other way around: Claude comes to the file you’re already in.

Quick start

If your organization already allows Marketplace apps, this takes about two minutes.

  1. Install Claude from the Google Workspace Marketplace listing and click "Install.” If an admin has already installed it for you, skip this step.

  2. Open a Google Docs, Sheets, or Slides file and go to Extensions > Claude > “Open Claude":

  3. The first time, Google asks you to allow the permissions Claude needs. Review them and click "Allow":

  4. Sign in with your Claude account in the sidebar, and optionally enable your connectors.

  5. Then ask Claude something about the file. Try "Summarize this document in five bullets" or "What does column F calculate?"

If the install button is greyed out or you see "This application is not allowed by your administrator,” your Google Workspace admin needs to allow or install Claude first. See Install for your organization below.

Install Claude for Google Workspace

There are two ways to install: for yourself, or for your whole organization. Which one you can use depends on your Google Workspace admin's Marketplace settings, not on your Claude plan.

Install for yourself

  1. Open the Claude listing in the Google Workspace Marketplace.

  2. Click "Install,” choose the Google account you use for Docs, Sheets, and Slides, and click "Continue.”

  3. Review the permissions and click "Allow.”

  4. Reload any Docs, Sheets, or Slides files you already have open. Claude now appears under the Extensions menu in all three.

One install covers Docs, Sheets, and Slides. You do not install three separate extensions.

Install for your organization

Google Workspace super administrators can install Claude for everyone, or for specific groups or organizational units, so users don't have to install it themselves.

  1. Open the Claude listing while signed in as a super admin.

  2. Click "Admin install,” then "Continue.”

  3. Choose "Everyone at your organization,” or "Certain groups or organizational units," and pick who should get Claude.

  4. Review the data access and terms, tick the agreement box, and click "Finish.”

  5. Ask users to reload any open files. Claude appears under Extensions without any action on their part.

To remove Claude later, go to the Google Admin console, Apps, Google Workspace Marketplace apps, Apps list, select “Claude,” and click "Uninstall app.” Removal takes effect for all users the next time they reload a file.

If your organization blocks Marketplace apps

Many organizations block Marketplace installs by default. An admin has two options in the Google Admin console under Apps, Google Workspace Marketplace apps, Settings:

  • Allowlist Claude so users can install it themselves: set Marketplace access to "Allow users to install and run only allowlisted apps,” then add Claude to the allowlist under Apps list, Allowlist app.

  • Admin install it using the steps above. Admin install works even while user installs are blocked.

Users who try to install a blocked app see “This application is not allowed by your administrator.” That message comes from Google, not Claude, and only a Workspace admin can clear it.

What you can ask Claude to do

Claude works best when you tell it the outcome you want and let it figure out the steps. You can select text, cells, or a slide first to point Claude at a specific part of the file.

In Google Docs

  • "Rewrite the executive summary so it leads with the recommendation and fits in one paragraph."

  • "This brief is 14 pages. Cut it to 6 without losing any of the numbered requirements."

  • "Turn the notes under 'Next steps' into a table with owner, action, and due date."

  • "Check this contract for defined terms that are used but never defined."

  • "Make every heading sentence case and fix the numbering in section 4."

In Google Sheets

  • "Walk me through how the total in H42 is calculated and flag anything hardcoded."

  • "Build a three-statement model on a new tab from the assumptions in 'Inputs'."

  • "Column D has dates in three different formats. Normalize them to YYYY-MM-DD."

  • "Find why the VLOOKUP in the Summary tab returns #N/A for some rows and fix it."

  • "Add a sensitivity table for price and volume, plus a chart of revenue by quarter."

In Google Slides

  • "Draft a five-slide project update from the bullet points in the speaker notes on slide 1."

  • "Slide 7 is a wall of text. Split it into two slides and keep the deck's styling."

  • "Make the titles across the deck parallel and under eight words each."

  • "Add a bar chart of the regional numbers on slide 4, matching the deck's colors."

  • "Restyle this deck to use the fonts and colors from the title slide."

Claude can also answer questions without editing anything: "What changed between the Q2 and Q3 tabs?" or "Which slides mention pricing?"

How Claude works in your file

Claude reads the file you have open

When you send a message, Claude reads the relevant parts of the open file, plus whatever you have selected. Apart from content from any connectors you turn on, it cannot see your email, your calendar, or other files in your Drive. The exception is spreadsheets: if you or your admin grants the Sheets permission for native Google charts, Claude can read, change and delete any spreadsheet you can open, from all three apps. If you need Claude to use content from somewhere else, paste it into the chat or attach a file.

Edits happen in place, as you

Claude makes changes directly in the document, spreadsheet, or deck. Google records them under your name, so they appear in File, Version history like any edit you make yourself. To undo something Claude did, use Undo for the last change or restore an earlier version from version history.

You choose how much Claude asks first

The mode selector at the bottom of the sidebar has two settings:

Mode

What happens

Ask before edits (default)

Claude shows you what it is about to do, in plain language, and waits for you to click “Allow.”

Accept all edits

Claude makes ordinary content edits without stopping. It still pauses for approval on anything that touches links, external images, web addresses, or someone's access to the file.

In Google Docs, you also prompt Claude to propose text changes as cards you accept or reject one at a time, similar to suggestions.

Some actions always need your approval, and some are never allowed

Regardless of mode, Claude stops and asks before it inserts an image from a web address, adds a link, or removes anyone's access. These show a "Security review" label and there is no "always allow" option for them.

Claude cannot share the file, give anyone access, or change who owns it. It is also designed not to load arbitrary web pages into your file, or to create menus or scheduled automations. Claude is designed to refuse these requests.

What else is in the sidebar

  • Model picker. Choose the Claude model for the conversation.

  • Connectors. Connectors your organization has enabled in Claude appear in the + menu. Add new ones at claude.ai, not in the sidebar.

  • Files and images. Attach reference files (up to 20 per message, 30 MB per document, 10 MB per image) for Claude to read alongside the open file.

  • Web search. Toggle “Search the web” when you want Claude to look things up. Off by default.

  • Chat history. Conversations are saved per file in your browser and come back when you reopen Claude in that file. They do not sync across devices or browsers, and a copy of the file starts fresh.


Current limitations

Claude for Google Workspace is in beta. These are the limits people ask about most. Several are deliberate, because the permissions that would lift them would also widen what the extension can access.

All three apps

  • Works only in Google Docs, Sheets, and Slides files. Google doesn’t support extensions in Word, Excel, or PowerPoint files, even when you open them in Docs, Sheets, or Slides. To use Claude on one, convert it first (File > Save as Google Docs, Save as Google Sheets, or Save as Google Slides) and open Claude in the new file.

  • Claude is designed to work only on the file it’s opened in. If you or your admin grants the Sheets permission for native Google charts, that permission lets Claude create spreadsheets, and read, change and delete any spreadsheet you can open, from all three apps. Claude can’t open, create, or copy other kinds of files in Drive, and can’t export the file as a PDF or download.

  • Keep the sidebar open while Claude is working. Closing it stops the current task.

  • Use Chrome, Edge, or Safari. Firefox is not supported in this beta; the sidebar loads but actions do not complete.

  • Voice dictation is not available in the sidebar.

  • A single long operation can run for up to six minutes before Google stops it. For very large jobs, ask Claude to work in stages.

  • "Work across apps" (handing a task between Excel, Word, and PowerPoint) is a Microsoft 365 feature and is not available in Google Workspace.

Google Docs

  • Claude cannot read, reply to, or resolve comments. Paste a comment into the chat if you want Claude to act on it.

  • Claude cannot accept or reject existing suggestions, and its own edits land as direct edits, not suggestions. Use "Ask before edits" if you want to review each change first.

  • Claude cannot create, rename, or reorder document tabs. It can read and edit the content of every tab.

Google Sheets

  • Connected Sheets tabs (live BigQuery data) cannot be read or edited. Use Data, Data connectors, Extract to pull the rows into a regular tab first.

  • Claude is designed not to create triggers, custom menus, or scheduled refreshes.

Google Slides

  • Charts Claude creates are inserted as images, not linked Sheets charts, so they do not update when numbers change. Ask Claude to regenerate the chart instead.

  • Claude cannot refresh an existing linked chart. Click “Update” on the chart yourself after changing the source sheet.

  • Claude cannot insert images from a web address without your approval each time.


Security, privacy, and admin controls

Claude is designed to see only the file you have open, plus any connectors you turn on. If you or your admin grants the Sheets permission for native Google charts, Claude can read, change and delete any spreadsheet you can open, from all three apps. Your content is handled under your existing Claude terms and is not used for training, and Google Workspace admins control who has the extension.

Permissions Claude asks Google for

Claude needs two Google permissions to show a sidebar and edit the file it is opened in. Google may also ask for permissions for two features, even if you don’t have them:

  • Native Google charts in Slides: read, change and delete any spreadsheet you can open, and create new ones.

  • Auto-open in Docs and Sheets: create triggers, which run code without you starting it.

Treat a permission granted in one app as granted in all three. Google may ask you to review these permissions before Claude opens. If you cancel that screen, Claude doesn’t open. If your admin installed Claude for you and has already granted these permissions, you shouldn’t see it.

Claude does not request access to Gmail, Calendar, your contacts, other kinds of files in Drive, or the ability to make network requests from your file. The table below lists the two permissions Claude needs.

To see what each permission covers, and how admins can grant them, read Data storage for Claude in Google Docs, Google Sheets, and Google Slides.

Permission Google shows you

Why Claude needs it

Display and run third-party web content in prompts and sidebars inside Google applications

Shows the Claude sidebar inside Docs, Sheets, and Slides

View and manage documents, spreadsheets, or presentations that this application has been installed in

Lets Claude read and edit the one file you opened it in. Google enforces this unless you or your admin grants the Sheets permission for native Google charts, which lets Claude read, change and delete any spreadsheet you can open, from all three apps.

How your data is handled

  • Content from the open file, your messages, and any files you attach are sent to Claude to generate a response. For Team and Enterprise plans, this is governed by your organization's Commercial Terms and Data Processing Addendum. For Pro, Max, and Ultra, it is governed by the Consumer Terms and Privacy Policy.

  • Anthropic does not use this content to train its models. Use of data received from Google Workspace APIs adheres to the Google API Services User Data Policy, including the Limited Use requirements.

  • Inputs and outputs are deleted from Anthropic's systems within 30 days, except as described in How long do you store my organization's data? The extension does not inherit custom data retention settings your organization may have set.

  • Chat history is stored locally in your browser, per file and is not synced across devices. Clear it from Settings in the sidebar.

  • On Enterprise plans, sessions from the Google extension are available through the Compliance API, including prompts, responses, tool calls, and the edits Claude made.

Enterprise security controls

How the standard Claude Enterprise controls apply to the Google Workspace extension today:

  • Compliance API: Supported on Enterprise plans. Sessions are captured and returned through the same endpoints and Compliance Access Keys as Claude for Microsoft 365, with prompts, responses, tool calls, and edits.

  • Customer-managed encryption keys (CMEK): Supported for Enterprise. Conversation data that Anthropic stores is encrypted under the customer’s key with no extra configuration.

  • OpenTelemetry audit export: Supported. If a Claude admin has configured a custom OpenTelemetry collector for Office agents in Organization settings, sessions from Docs, Sheets, and Slides send the full audit trail to it, including prompts and tool inputs and outputs.

  • Third-party inference (Amazon Bedrock, Google Cloud Vertex AI, Azure AI Foundry, or an LLM gateway): Not supported in this beta. The extension requires a Claude account sign-in. Claude for Microsoft 365 supports these platforms; the Google Workspace extension does not yet.

  • Zero Data Retention (ZDR): Not available. Standard retention applies as described above. Because third-party inference is not supported, there is no zero-retention deployment path for the extension today.

  • HIPAA-ready organizations: Not covered. Do not use the extension with protected health information.

Admin controls

  • Google Workspace admins decide who can install or use Claude through Marketplace allowlisting and admin install, scoped to the whole domain, groups, or organizational units. Uninstalling from the Admin console removes it for everyone.

  • Claude admins control which connectors, skills, and models are available to members. The sidebar inherits those settings from your Claude organization.

  • Users sign in with their Claude account, including SSO if your organization uses it. API keys and cloud-provider sign-in are not supported in the Google extension.

Prompt injection

Files can contain instructions written by someone else, sometimes hidden in white text or tiny fonts. Claude treats document content as data rather than commands, labels hidden text it finds, and is designed not to follow a document's instruction to share the file, fetch a link, or contact anyone. You should still review Claude's proposed actions before approving them, especially in files you received from outside your organization.


Troubleshooting

Claude doesn't appear in the Extensions menu

Extensions only appear in files opened after the install, so if Claude isn’t appearing in the menu, reload the file. If it’s still missing, check that you are signed in to Google with the account Claude was installed for, then ask your Google Workspace admin to confirm Claude is installed or allowlisted for you.

Tip: press Alt+/ (Option+/ on Mac) and type "Claude" to find the menu item quickly. If the file is a Word, Excel, or PowerPoint file, Claude won’t appear. Convert it first with File > Save as Google Docs, Sheets, or Slides.”

"This application is not allowed by your administrator"

Your Google Workspace organization blocks Marketplace apps that are not allowlisted. This is a Google setting. Ask your Workspace admin to allowlist Claude or admin-install it. See If your organization blocks Marketplace apps.

"Claude for Google Workspace needs a Claude account"

You previously signed in to a Claude add-in with an API key, Amazon Bedrock, Google Vertex AI, or a gateway. The Google extension supports Claude account sign-in only.

The sidebar opens but nothing happens when I send a message

This can be caused by using Firefox or a browser with strict tracking protection that blocks the sidebar from talking to the document. Switch to Chrome, Edge, or Safari. If you are already on one of those, reload the file and reopen Claude.

Claude can’t read or change your file, or every action fails

This usually happens when your browser is signed in to more than one Google account. Open the file in a browser window that’s signed in to only one Google account, such as a separate Chrome profile. Then reopen Claude from the Extensions menu.

"This document's Claude add-in script is out of date"

Google is still serving an older version of the extension to this file. Reload the file and reopen Claude. If it persists for more than a few minutes, try again later.

"Exceeded maximum execution time" or a task stops partway

Google limits a single extension operation to six minutes. Ask Claude to continue, or break the request into smaller steps, for example one tab or ten slides at a time.

Claude says it can't read a tab in Sheets

The tab is a Connected Sheet backed by BigQuery. Use Data, Data connectors, Extract to copy the rows into a regular tab, then ask again.

My conversation disappeared

Chat history is saved in your browser per file. It will not be there in a different browser, in a private window, after clearing site data, or in a copy of the file made with File, Make a copy.


Frequently asked questions

Do I need to install Claude separately for Docs, Sheets, and Slides?

No. One install from the Marketplace adds Claude to all three.

Can Claude see my other files in Google Drive

Only spreadsheets, and only if you or your admin grants the Sheets permission for native Google charts, which lets Claude read, change and delete any spreadsheet you can open, from all three apps. Otherwise, Google restricts the extension to the single file it is opened in. The exception is the Google Drive MCP: if you have it connected, Claude can use it to see other files. It is off by default.

Can other people in the file see my conversation with Claude?

No. The conversation lives in your browser. Collaborators see Claude's edits in the file and in version history, attributed to you, but not your chat.

Does Claude keep working if I close the sidebar or the tab?

No. Keep the sidebar open until Claude finishes. You can switch to other browser tabs while it works.

How do I undo something Claude did?

Use Undo for the most recent change, or File, Version history, See version history to restore an earlier version. Every Claude edit is a normal edit in the file's history.

Which Claude models can I use?

The same models available to your plan in Claude. Pick one from the model selector at the bottom of the sidebar.

Is this the same as Claude in Chrome or the Google Drive connector?

No. Claude in Chrome works across web pages in your browser; the Google Workspace connectors let Claude search your Drive, Gmail, and Calendar from claude.ai. This extension puts Claude inside a specific Docs, Sheets, or Slides file and lets it edit that file.

I use Microsoft 365 as well. Is there an equivalent?

Did this answer your question?