This guide is for Owners and Primary Owners of Team and Enterprise plans, and explains how to turn on artifacts for your organization, choose which templates users can start from, control who has access, and manage whether or not artifacts can be shared outside your organization.
Turn on artifacts for your organization
To change organization settings, you need to be an Owner or Primary Owner, or in a custom role (Enterprise plans) with the appropriate admin permissions.
Turn on “Cloud code execution and file creation” in Organization settings > Capabilities first.
Navigate to Organization settings > Artifacts.
Turn on Artifacts.
This lets users create and publish artifacts to a shareable Anthropic-hosted page, and share artifacts within your organization.
Important: Turning Artifacts off stops everyone from opening, editing, downloading, or sharing your organization's artifacts in Claude, including the users who made them. Links they already shared stop working until you turn Artifacts back on, including public links and links for people invited by email. Turning Artifacts off doesn't delete anything, but nobody can open an artifact to restart it. Legacy artifacts and live artifacts keep working, and so do links already shared to them or to chat or Cowork files. Links shared by republishing one of these as an artifact stop working too.
Choose which templates users can start from
Templates are the starting points users pick when they create an artifact.
Template | What users can do with it |
Slides | Start decks they can present, restyle with a design system, and export to PowerPoint |
Design | Lay out screens, flows, and graphics as artboards they can edit by hand |
Design systems | Capture colors, fonts, and components once so Claude applies them to new decks and designs |
Docs | Start docs their team reads, comments on, and edits in place while Claude keeps them current |
Data | Build dashboards, data stories, narrated short videos, and letters from a data warehouse or connected apps, with each chart showing its query and when it was last refreshed |
Motion (beta) | Make animated explainers, charts, and walkthroughs from their content, and export them as MP4 video. Team and Enterprise plans only |
Sheets (beta) | Build spreadsheets with Claude, with formulas across tabs, and edit the same cells together |
Whiteboards (beta) | Think through ideas with Claude on a shared board |
To enable a template:
Navigate to Organization settings > Artifacts.
Under Templates, turn on the templates you want to make available.
Note: Turning a template off doesn't impact artifacts users already made using that template.
Defaults:
Docs, Slides, and Design: On by default on Team plans. On Enterprise plans, they turn on by default on October 15, 2026. Turn any of them off before then if you don't want them on.
Motion: On by default on Team plans, and off by default on Enterprise plans.
Data: On by default on Team plans. On Enterprise plans, it turns on by default on November 20, 2026. You can turn it on sooner.
Sheets and Whiteboards (beta): On by default on Team plans, and off on Enterprise plans until an owner turns them on.
Manage Claude Data beta features
Certified queries and live sharing have their own settings under Data in Templates. These settings are hidden when Data is off. Both are on by default on Team plans and off by default on Enterprise plans.
Setting | What it controls |
Certified queries | Whether users can certify queries so Claude reuses them across your organization |
Live sharing | Whether a dashboard can show results from the connection of the editor who shared it to people in your organization who don’t have that connector |
When you turn on Certified queries, pick the marketplace and plugin that store your certified queries. If you clear that choice, existing certifications go away. They come back if you select the same plugin again.
If you turn off live sharing, people who open a dashboard are asked to connect the data source themselves.
Learn more in Get started with Claude Data.
Standalone Claude Design at claude.ai/design
Standalone Claude Design at claude.ai/design closes on December 14, 2026. Until then, it has its own setting in Organization settings > Claude Design, separate from the Design template. Users' existing projects stay at claude.ai/design until it closes, and up to 60 of them also appear in the Artifacts tab.
A project or design system that moves to Claude becomes an artifact. To let users move their projects and move their design systems, keep Artifacts and Design systems on for your organization. On Enterprise plans with custom roles, each user's role needs them too. Learn more in Move from standalone Claude Design to Claude.
Manage sharing outside your organization
Two separate settings control what users can share outside your organization. Turning on one doesn't turn on the other. For what users see and which artifacts can't leave your organization, see Share artifacts.
External sharing
External sharing lets users share artifacts with anyone who has the link.
Navigate to Organization settings > Artifacts.
Turn on External sharing.
Important: Turning External sharing off also stops existing public links from working until you turn it back on, except for artifacts you allow individually.
Allow external sharing for a single artifact
While External sharing is off, you can still let a specific artifact be shared with anyone who has the link.
Navigate to Organization settings > Artifacts.
Under Published artifacts, find the artifact. It must already be shared with your organization or invited people to appear here.
Open the artifact's menu and select "Allow external sharing."
Confirm by selecting "Allow external sharing."
The artifact's owner can then share it with anyone who has the link. External sharing stays off for every other artifact in your organization.
Email invitations outside your organization
Email invitations outside your organization lets users invite specific people outside your organization to an artifact by email. It's a separate setting from External sharing, so turning on one doesn't turn on the other.
Navigate to Organization settings > Artifacts.
Turn on Email invitations outside your organization.
Important: Turning Email invitations outside your organization off blocks access for people users already invited, until you turn it back on. Accepted invitations aren't deleted, and pending ones still expire 30 days after they were sent.
People invited to a doc made with Claude Docs can also ask their own Claude to work on it, within the access they were given. What their Claude reads becomes part of a chat in their account, and Claude may save short facts from it to their memory. There’s no separate setting for this: turning Email invitations outside your organization off blocks both the people and their Claude from opening the doc.
See and remove outside access
Navigate to Organization settings > Artifacts.
Under Published artifacts, find an artifact marked Shared outside.
Open the artifact's menu and select "Manage outside access."
Select the remove button next to the person, then confirm with "Remove access" or "Remove invitation."
Owners can remove people here but can't change their access level.
What stays inside your organization
Some artifacts can't leave your organization even with these settings on:
Artifacts that connect to other websites
Artifacts with an uploaded file that's still being checked or didn't pass the check
Other artifacts, including docs and artifacts that use connected apps or ask Claude questions, can leave your organization when these settings allow it:
By link: When External sharing is on, or you've allowed it for that artifact, anyone with the link can open it. Most artifacts shared this way open without a Claude account or sign-in. Docs and sheets open only for people signed in to Claude, who can only view them. Legacy artifacts shared from a chat also need a Claude account, and some other artifacts show part or all of their content only after the visitor signs in. Connected apps and Claude features don't work for people who open the link from outside your organization or without signing in.
By email invitation: When Email invitations outside your organization is on, people you invite sign in to Claude with the invited address. This setting is on by default on Team plans and off by default on Enterprise plans. Some organizations can't invite people outside the organization, including those with HIPAA-ready configurations, CMEK, education or K-12 terms, zero data retention with redaction, or a hybrid deployment.
To keep artifacts inside your organization, leave External sharing and Email invitations outside your organization off. An artifact you've allowed individually can still be shared by link.
Learn more about sharing artifacts.
Let users see who else has an artifact open
Artifact presence lets users see who else in your organization has an artifact open, along with live activity in it. Turn it on or off in Organization settings > Artifacts.
It's on by default on Team and Enterprise plans, and it only applies while Artifacts is on for your organization.
Note: Turning Artifact presence off applies to new page loads right away, and to tabs that are already open within an hour.
Let artifacts use connected apps
Enable artifact connectors lets users work with artifacts that read from and write to their connected apps. Each user connects their own apps, even in a shared artifact. The exception is a dashboard shared with live sharing, which shows results from the connection of the editor who shared it. You can turn this on or off for your whole organization, but you can't limit which apps artifacts can reach.
Navigate to Organization settings > Capabilities.
Under Visuals, turn on Enable artifact connectors.
Control installing artifacts as apps (beta)
You can control apps in two places: organization settings and device policy (MDM). Where they differ, the stricter one applies. When you turn a setting off, apps that are open will close and the programs they started will stop, except in the cases under Limits below. Installed apps and the permissions people gave stay, and work again if you turn the setting back on.
Organization settings (Team and Enterprise plans)
Go to Organization settings > Artifacts. If these settings aren't there yet, the beta hasn't reached your organization.
Setting | What it allows | Team default | Enterprise default |
Install as app | Users can install artifacts as apps. Requires Artifacts. | On | Off |
App permissions | Apps can ask for notifications, keyboard shortcuts, a menu bar or system tray item, and floating over other windows. Requires Install as app. | On | Off |
Full access to the computer | Apps can ask to run programs and to read, change, or delete files without asking each time. Requires Install as app. | Off | Off |
A change takes up to about an hour.
These settings apply only while your organization is selected in Claude. To cover personal accounts on company computers too, use device policy.
Organizations with customer-managed encryption keys (CMEK) or organization-wide zero data retention (ZDR) start with all three settings off. Zero data retention, organization-wide or for Claude Code, doesn't cover these apps.
Organizations with HIPAA-ready configurations or a hybrid deployment can't turn them on.
K-12 organizations can't turn on Full access to the computer, and some start with all three settings off.
Device policy (MDM)
Set a key to false (macOS) or DWORD 0 (Windows). The keys apply to every account on the computer, and can only turn features off.
Key | Turns off |
| Installed apps |
| App permissions and full access |
| Full access |
macOS: Use the domain
com.anthropic.claudefordesktopin a computer-level profile. If a computer-level and a user-level profile both set a key, the computer-level value applies.Windows: Use
HKLM\SOFTWARE\Policies\Claude. OnceHKLMholds a Claude value, Claude ignores values underHKCU, so keep all your Claude keys inHKLM.The keys need Claude Desktop 6.6395.1 or later on macOS, and 6.6395.0 or later on Windows. Update before you add them: on Windows, an older version that doesn't know them can turn off computer use.
Turning a key off takes up to about five minutes. Turning it back on needs a restart of Claude Desktop.
Setting any key marks the computer as managed. Among other changes, this hides the Release channel setting, and turns off some features, such as WSL sessions, unless you allow them.
Learn more about Enterprise configuration for Claude Desktop.
Limits
A computer that's offline can keep its last organization setting.
A program that an app started can keep running if it separated itself from the app, or when the user selects another organization.
On Enterprise plans, there's no separate capability for apps. Users in custom roles without the Artifacts capability can't use them.
Opening an app and access checks are logged as artifact views in the Compliance API. Installs, permission answers, what an app does on the computer, and changes to these three settings aren't logged.
An app owned by another of a user's organizations can't get app permissions or full access until the user selects that organization and installs the app again. App permissions allowed earlier can stay until the app's next version.
If you limit sign-in to listed organizations (
forceLoginOrgUUID), an app that was installed before still opens.
Limit access to specific groups on Enterprise plans
On Enterprise plans, custom roles let you turn a feature on for specific groups instead of your whole organization. The organization setting is the main switch, and custom roles are the per-user switches underneath it. If a feature is off at the organization level, no custom role can grant access to it.
The capabilities that cover artifacts are:
Capability | What it grants |
Artifacts | Creating artifacts from chat on the web and in Claude Desktop, creating and publishing artifacts from Claude Code and Cowork, and sharing chat and Cowork artifacts within the organization |
Design | Starting artifacts from the Design template |
Design systems | Creating and editing design systems |
Docs | Starting artifacts from the Docs template |
Slides | Starting artifacts from the Slides template |
Claude Design [standalone] | Access to standalone Claude Design at claude.ai/design |
Data | Starting artifacts from the Data template |
Motion | Starting artifacts from the Motion template |
Sheets (beta) | Starting spreadsheets with formulas and formatting that they and Claude edit together |
Whiteboards (beta) | Starting boards where their team and Claude sketch and arrange ideas together |
Users without the Artifacts capability can still open artifacts shared with them, comment on them, and change their data, at the sharing level they were given, up to Contributor. Contributor lets someone use an artifact, save what they enter in it, and comment, without editing the artifact itself. A user without the capability who was shared as an Editor gets Contributor access at most. They can't create, edit, publish, or share artifacts. They may find "New artifact" grayed out on the web and in Claude Desktop, with the tooltip "Contact your admin to request access to this feature."
Learn more about managing custom roles on Enterprise plans and setting up role-based permissions on Enterprise plans.
Manage your organization's design systems
Design systems shared with everyone in your organization are listed in Organization settings > Artifacts, under Design systems, with their owner and when they were last updated. Users see these when they start a new artifact, and the default is preselected.
Restrict who can manage design systems
In Artifacts, any user with access to design systems can create one, share it with specific people, and delete their own, and the owner of a design system can delete it. Only an Owner or Primary Owner can share a design system with everyone in your organization, set the organization default, or delete a design system that’s shared with everyone.
To share someone else’s design system with everyone, an Owner or Primary Owner first needs its creator to invite them in the Share dialog at the highest access level. A design system must be shared with everyone before it can be set as the organization default.
On Enterprise plans, custom roles control who can create design systems. Turn Design systems on or off under Artifacts in a role’s Capabilities tab.
Design systems moved from standalone Claude Design can arrive already shared with everyone. Published design systems that weren’t private there are shared with everyone in your organization, and if your organization’s default design system moves, it becomes the default in Artifacts too, unless you’ve already set one.
In standalone Claude Design
The Claude Design Admin permission applies only to the standalone Claude Design app. It doesn’t let anyone share, set as default, or delete a design system created in artifacts. In standalone Claude Design, Enterprise plans can reserve the following for users in custom roles with the permission set to “Can manage”
Publish a design system: make it available across your organization so anyone can attach it to a project.
Set the organization default: choose the design system new projects use automatically.
Delete a design system: permanently remove it from your organization.
Everyone else can still create, edit, and use any published design system. If a user without the permission tries to publish, set the default, or delete, they'll see a note directing them to contact their administrator.
To grant the permission:
Navigate to Organization settings > Roles and create or edit a custom role.
In the “Admin permissions” tab, find Claude Design Admin under Product admin and set it to “Can manage.”
Assign the role to a group. Users in that group inherit the permission.
Set each user's role to “Custom.”
Learn more about setting up your design system.
Usage and billing
Artifacts, including designs, decks, and docs, count toward each user's existing usage limits, shared with the rest of Claude, including Claude Code. There's no separate allowance to provision.
Team and seat-based Enterprise plans: Usage draws from each user's seat usage limits, including session and weekly limits. Admins can purchase usage credits for users who need more.
Usage-based Enterprise plans: Usage bills from your organization's consumption at standard API rates. Organization, group, and per-user spend limits apply.
Monitor usage
Compliance API: Artifacts made in conversations and the Artifacts tab are recorded at the artifact level. For docs, events for the doc itself are recorded, but activity inside a doc, like edits and comments, isn't recorded yet.
Claude Data: You can see every shared Claude Data artifact with its owner and visibility. In Organization settings > Artifacts, under Published artifacts, filter Type to Data. The Compliance API records when Claude Data artifacts are created, viewed, edited, or deleted, but doesn't include their content.
Analytics: These analytics cover claude.ai/design only, and don't include designs made in conversations or the Artifacts tab.
Audit logs: Standalone Claude Design doesn't support audit logs.
Learn more about viewing usage analytics for Team and Enterprise plans.
Data handling and privacy
When users create designs and docs, they may upload design assets, brand guidelines, screenshots, and other materials.
Uploaded assets are stored persistently, and fall under the same data retention and deletion policies as other Anthropic products for organizations.
A custom retention period set on an Enterprise plan can cover artifacts, including projects and design systems moved from standalone Claude Design. An artifact can be permanently deleted if nobody opens it for that period. For a moved project or design system, the period starts on the day of the move and restarts when someone opens or edits the artifact. Learn more in Configure custom data retention controls for Enterprise plans.
Claude Design doesn't currently support data residency requirements.
When someone leaves your organization
Removing someone from your organization, including through your identity provider, removes their access to artifacts at the same time.
When an artifact is shared with a group, access follows current group membership. Someone removed from the group, including through your identity provider, loses access through that group shortly after the change syncs. They keep access if the artifact also reaches them another way, such as being shared with them directly or through another group.
Organizations with special configurations
HIPAA-ready configurations: An Owner can turn on Claude Docs, Slides, Design, Data, and Motion in Organization settings > Artifacts after accepting the terms. These aren't covered under your Business Associate Agreement (BAA), so keep protected health information (PHI) out of them.
CMEK: Artifacts are available.
Zero data retention (ZDR) for Claude Code: Artifacts are available in chat and Cowork, and aren’t covered by ZDR. They aren’t available in Claude Code.
Education and K-12 organizations: Email invitations aren't available.
Third-party platform availability
Artifacts are available in Claude on web and desktop, in Claude Code, and at claude.ai/design for standalone Claude Design until it closes. In Claude for iOS and Claude for Android, users can ask for an artifact, view the result, and edit docs, decks, designs, and sheets. Artifacts aren't available through third-party cloud platforms.
Frequently asked questions
Do I need to turn a feature on for the whole organization if only some users need it?
Yes. The organization setting must be on before custom roles can control per-user access. If a feature is off at the organization level, no one can use it regardless of their role.
Can I restrict templates to specific departments?
Yes, on Enterprise plans, with custom roles. Each template has its own capability, and standalone Claude Design has a separate capability from the Design template.
What's the difference between external sharing and email invitations?
External sharing lets users publish an artifact that anyone outside your organization can open with a link. Email invitations outside your organization lets users invite named people outside your organization to a specific artifact. Each has its own setting.
Who can share a design system with everyone, set the default, or delete one?
In Artifacts, an organization Owner or Primary Owner can share a design system with everyone in your organization and set or remove the organization default. Members with the User, Admin, or custom role can't. A design system's owner, normally the person who created it, can delete it, and an organization Owner or Primary Owner can delete one that’s shared with everyone.
The Claude Design Admin permission applies only in the standalone Claude Design app. It doesn't let anyone share, set as default, or delete a design system created in Artifacts.
Can users export what they make?
Yes. For more information, refer to View and export in What are artifacts and how do I use them?
