A pooled group budget gives a group one shared monthly amount that all its members draw from, on top of each user's own monthly spend limit. This article explains how pooled budgets work and how to set, prioritize, and monitor them.
Pooled group budgets are in beta for Enterprise plan organizations. Primary Owners, Owners, and custom roles with the Billing permission set to "Can manage" can set pooled budgets in Organization settings > Usage. To share feedback on the beta, contact your Anthropic account team.
How pooled budgets work
A group spend limit applies to each group member separately, so every member gets the same monthly limit. A pooled budget adds one shared amount for the whole group.
Every request counts against both the user's own monthly spend limit and the group's pooled budget. The user stops when their own limit runs out, or when every pooled budget they can use is used up. When the pooled budget is used up, usage pauses for every member of the group until you raise the budget or it resets for the new month. After you raise it, group members can send messages again right away.
Note: A pooled budget isn't an equal share for each person. If you set the member monthly limit to the pooled budget divided by the number of group members, you're back to one-person limits and lose the benefit of a shared budget. Set the member monthly limit as a guard rail against unusually high use by one person.
Before you start
Check the following before you set a pooled budget:
The group exists in Organization settings > Groups. Learn more about managing groups and group spend limits on Enterprise plans.
The group has a monthly spend limit. A pooled budget sits on top of this limit.
You've picked a group to start with. A single team with a clear owner is a good first choice.
Choose starting amounts
Base your first amounts on last month's actual spend, not an estimate. You need two numbers for the group. Editing limits for a group suggests these automatically. You can also verify them in Analytics:
Last month's spend for the group: In Analytics, filter the members table to the group and add up the spend.
The group's top spender: The first row when you sort that table by spend.
A good starting point is a pooled budget of about three times last month's group spend, and a member monthly limit of about three times the top spender's spend.
For example, if a group spent $1450 last month and its top spender used $310, set the pooled budget to $2900 and the member monthly limit to about $950. With these amounts, requests for more should be rare and the pooled budget should last the month.
Set a pooled budget
Set the pooled budget and the member monthly limit together from the group's row in the spend limits table.
Navigate to Organization settings > Usage.
Scroll to Spend limits and select the "By group/tier" tab.
Find the group, click the menu button to the right, and select "Edit limits."
Under Pooled monthly budget, select "Set amount." A suggested amount based on the group's recent usage is filled in, and you can change it.
Under Member monthly limit, click "Use" to apply the suggested limit, or enter your own.
Click "Save."
If the member monthly limit is too low for the pooled budget, you'll see a warning with an option to raise it.
Change, freeze, or turn off a pooled budget
Change the amount: Select "Edit limits" in the group's row menu and enter a new amount.
Freeze the group: Set the pooled budget to $0. Group members can no longer spend from this pooled budget.
Pause the pooled budget: Select "Paused." The amount is kept but not enforced until you select "Set amount" again. To remove the pool, select "No pooled budget."
Remove the group's spend limit: This also removes the group's pooled budget.
Set the budget priority for users in several groups
If a user belongs to more than one group with a pooled budget, the largest pooled budget pays first by default. When it is used up, the next largest with usage remaining pays. To choose the order yourself:
Navigate to Organization settings > Usage.
In the Pooled budget priority card, select "Custom order."
Use the arrows to put the groups in order, with the most specific team first.
Click "Save order."
With a custom order, the first pooled budget in your list with budget remaining pays.
Note: Budget priority only decides the order in which pooled budgets pay. To choose which group's member monthly limit applies to a user in more than one group, use the Member limit from groups setting under Spending defaults.
Monitor pooled budgets
Check pooled budget usage at any time in the Pooled budget column on the "By group/tier" tab in Organization settings > Usage. The column shows each group's pooled budget and how much of it has been used this month. The bar turns amber at 75% and red at 90%. A dash means the group has no pooled budget.
When a pooled budget reaches 50%, 75%, 95%, and 100% of its monthly amount, everyone with the Billing permission gets an email, and a notice for the group appears on the admin home page. Click "View group" in the notice to go to the group's row, then dismiss the notice once you've acted on it.
To tell whether your amounts are right, also check the number of requests under Review requests. If a pooled budget is 75% used before the 20th of the month, consider raising it by 50%. If users keep requesting more, raise the member monthly limit.
What users see
Nothing changes for users until they reach their own monthly spend limit or until every pooled budget they can use is used up. At that point, a message appears in the message box with a "Request more" button. If the pooled budget is used up, the message says their team's shared budget has run out.
Requests from users appear under Review requests. Users never see the group's name or the pooled budget amount.
Beta limitations
The Billing permission applies across your whole organization, so anyone who can edit one group's pooled budget can edit every group's pooled budget.
Pooled budgets can only be managed in Organization settings. They aren't available through the Admin API.
