Skip to main content

What is a limit reset?

Limit resets are given occasionally to eligible plans. When you use one, it restores your usage based on the type of reset.

How a limit reset works

  • Depending on the limit reset shown:

    • Five-hour reset. Your five-hour session limit goes back to full right away.

    • Weekly reset. Your weekly usage limit goes back to full right away.

    • Fable limit reset. You get back the weekly usage you’ve spent on Fable models. Usage you’ve spent on other models stays where it is. If your account has a five-hour limit, it’s fully refilled, including usage spent on other models. Learn more in Claude Fable 5.2 launch offers.

  • Your weekly limits still reset on their usual day and time.

  • Some Team plans also have shared daily and weekly limits on the whole team's total usage. A limit reset doesn't clear those limits.

  • You don’t have to wait until you reach a limit to use it.

  • Once you use it, you can’t undo it.

  • If your limit reset has an expiry, the expiry date will be shown in Settings > Usage.

A reset doesn't refund extra usage you've already been billed for or change your usage credit balance. Once a cancellation or downgrade takes effect, any reset you haven't used is no longer available on the Free plan or the lower plan. If you return to the same plan or a higher one before the reset expires, we can't guarantee you'll get it back. Check Settings > Usage. If the reset is listed there, you can use it.

Use your limit reset

To use your reset:

  1. Go to Settings > Usage in Claude on the web, Claude Desktop, or Claude Mobile.

  2. Click "Reset for free" in the Limit resets section.

  3. Confirm by clicking "Reset for free."

The same "Reset for free" button appears on the message you see when you reach a limit.

Note: An unused reset expires on the day and time listed on the offer. The "Reset for free" button isn’t currently available in Claude Code in your terminal or IDE, so use Claude in a browser, on Claude Desktop, or on the mobile apps instead. Your usage limits are shared across your Claude account, so the usage a reset restores also applies in Claude Code.

Did this answer your question?