Skip to main content

What are artifacts and how do I use them?

An artifact is anything Claude makes for you that you'd put in front of someone: a design, a deck, a document, a dashboard, or a small interactive tool. It opens beside your conversation, and you can edit it, come back to it, and share it with others. Ask for one in any conversation with Claude, including in Claude Code, or start from a template in the “Artifacts” tab.

Artifacts are available on Free, Pro, Max, Ultra, Team, and Enterprise plans, and in Claude Code on every plan that includes Claude Code. The Docs, Slides, and Design templates are available on all plans and are on by default. On Enterprise plans, they turn on by default on October 15, 2026, and owners can turn them on before then.

The Data template is available on Pro, Max, Ultra, Team, and Enterprise plans. On Enterprise plans, it turns on by default on November 20, 2026, unless an owner has already saved a setting.

The Sheets and Whiteboards templates are in beta on Pro, Max, Ultra, Team, and Enterprise plans. They’re on by default on Team plans and off on Enterprise plans until an owner turns them on. The Motion template is in beta on Team and Enterprise plans. It's on by default on Team plans and off on Enterprise plans until an owner turns it on.

Feature

Free

Pro

Max

Ultra

Team

Enterprise

Create artifacts in a chat

✅

✅

✅

✅

✅

✅

Start from a Docs, Slides, or Design template

✅

✅

✅

✅

✅

✅

Start from a Data template

✅

✅

✅

✅

✅

Start from a Claude Motion template (beta)

✅

✅

Start from a Sheets template (beta)

✅

✅

✅

✅

✅

Start from a Whiteboards template (beta)

✅

✅

✅

✅

✅

Connect your apps to an artifact

✅

✅

✅

✅

✅

Store data in an artifact

✅

✅

✅

✅

✅

Important: Artifacts require Cloud code execution and file creation (called Create and edit files in the updated Settings layout) to be turned on in Settings > Capabilities (Free, Pro, Max, Ultra) or Organization settings > Capabilities (Team, Enterprise).


What is an artifact?

Note: Legacy artifacts are artifacts made in a chat before September 16, 2026. They keep working, and you can still publish and share them, but you can't make new ones.

Claude creates an artifact when the content it's sharing meets these criteria:

  • It's significant and self-contained, typically over 15 lines.

  • It's something you're likely to want to edit, iterate on, or reuse outside the conversation.

  • It stands on its own without needing extra context from the conversation.

  • It's content you're likely to refer back to or use later.

Claude can make an artifact out of almost anything, including documents, code snippets, single-page websites, images, diagrams and flowcharts, dashboards, and small interactive tools.

Where you can use artifacts

  • Claude on the web and Claude Desktop: Create, edit, and share artifacts, and start from a template.

  • Claude Code: Publish session output as an artifact, or make designs and docs. See Artifacts in Claude Code below.

  • Claude for iOS and Claude for Android: Ask for a design, deck, or doc in any chat, view the result in the Artifacts tab, and edit the artifact. To change sharing settings, use Claude on the web or Claude Desktop.

Start from a template

Templates are starting points for work you'll share with others. Ask for one in any chat, select "Output" in the message box and choose a template, or pick one in the Artifacts tab.

  • Docs: Living documents you write with Claude and your team in real time. Learn more in Get started with Claude Docs.

  • Slides: Presentations built from your notes, reports, or the work already in your chat. Edit any slide directly, present without leaving Claude, and export to PowerPoint or PDF. To edit and present with a keyboard or screen reader, see Use Claude Slides with a keyboard below.

  • Design: Visuals, mockups, prototypes, one-pagers, and landing pages, built with your design system. Learn more in Get started with Claude Design.

  • Data: Dashboards, data stories, narrated short videos, and letters built from your data platforms or connected apps, like Salesforce. Claude writes the queries, and each chart shows its query and when it was last refreshed. Learn more in Get started with Claude Data.

  • Sheets (beta): Spreadsheets Claude builds with you, with formulas across tabs, that you and Claude edit in the same cells. Learn more in Get started with Claude Sheets.

  • Whiteboards (beta): A shared board for thinking through ideas with Claude and your team. Learn more in Get started with Claude Whiteboards.

  • Motion (beta): Animated explainers, charts, and walkthroughs built from your content. Ask Claude to change any detail, like a word, a number, or the timing, and the rest stays as it was. Export the result as an MP4 video. Available on Team and Enterprise plans. Learn more in Get started with Claude Motion.

Whichever template you start from, the artifact works the same way: edit it by talking to Claude or directly in the artifact, and it updates live as you work. When it's ready, share it or export it.

Designs and decks can use a design system, so new work picks up your colors, fonts, and components. Learn more about setting up your design system.

Find your artifacts

Everything you make is saved to Artifacts (claude.ai/artifacts), so you can find it again from any conversation. From there you can view all your artifacts in one place, start a new one from a template, and organize what you've made.

Work with artifacts

An artifact opens in its own window beside your conversation. Artifacts made from a template open on a canvas or page you can work in directly.

Edit and iterate

  • Ask Claude to change the artifact.

  • In an artifact made from a template, edit directly: type in a doc, edit a slide, or move elements on a design canvas.

  • In a doc or Markdown document, highlight the text you want changed, click "Edit with Claude," and type your request. Claude makes the edit where you marked it, so you don't have to describe which section you mean.

  • Edit an earlier message to create a different version of the chat, with its own artifacts, so you can explore another direction without losing previous work.

Note: When Claude drafts content across multiple Markdown files, such as a skill or plugin, you can leave edit requests in several files before submitting. Each request is added to your next message, and the file list shows how many are waiting in each file. Send the message and Claude applies the whole batch in one pass.

View and export

  • Artifacts made from a template: Click "Export." Docs export to Word, PDF, Markdown, and Google Docs. Decks export to PowerPoint and PDF, or go straight to Google Slides as editable files. Designs export as a .zip, PDF, PowerPoint, or standalone HTML, or go straight to another tool. Animations export as MP4 video.

  • Legacy artifacts: Use the controls at the top of the artifact panel to view the code, copy the content, or download it.

Build on a published artifact

Available on Free, Pro, Max, and Ultra plans, for legacy artifacts published from a chat.

If someone publishes an artifact you like, you can use it as a starting point for your own version. Your version is separate, so nothing you do affects the original.

Important: Only do this with artifacts from people you trust. You're bringing someone else's code and content into your own chat, so treat it the way you'd treat a file from an unknown sender.

  1. Open the published artifact and click "Copy" to copy its code.

  2. Start a new chat, paste the code, and describe the changes you want. For example: "Here's the code for a quiz game. Change the questions to be about movies and add a timer."

  3. Refine the new artifact the same way you would any artifact you made yourself.

Fix errors

If an artifact generates an error, look for the "Try fixing with Claude" button near the error message. Click it to copy the error details into a new message, then send it to Claude to diagnose the issue and suggest a fix. Claude will attempt to fix the error, but success isn't guaranteed. Some errors need more troubleshooting.


Use Claude Slides with a keyboard

To get into and out of the artifact panel, and to comment from the panel's header, see Use artifacts with a keyboard or screen reader. That article also explains what focus means, what to do on a Mac laptop or in Safari, and how the tables show keys.

The editor is divided into areas: the toolbar at the top, the slide you're editing, a formatting toolbar that floats over whatever is selected, the list of slide thumbnails, and the properties panel.

Move between the editor's areas

Press F6 to move to the next area and Shift+F6 to move to the previous one. Cmd+F6 (Ctrl+F6 on Windows) works in place of F6, with or without Shift. Each area remembers where you last were in it. F6 is paused while a menu, pop-up, or dialog is open, and while you're presenting.

Edit a slide

The slide is a single stop when you press Tab. The objects on it are inside the slide: you go into the slide to reach them, and a group has its own objects inside it in the same way.

  1. Press Tab until you reach the slide.

  2. Press Return to go into the slide.

  3. Press Tab or Shift+Tab to move between the objects on the slide. Tab doesn't leave the slide.

  4. Press Return on a text box to start editing it. The cursor starts at the end of the text. On a group, Return moves inside the group.

  5. Type your changes.

  6. Press Escape or Tab to finish editing. Your change is kept.

  7. Press Escape again to go back out to the slide. From inside a group, Shift+Return goes up one level instead.

In a table, Tab and Return move between cells. Press Escape or Cmd+Return (Ctrl+Enter on Windows) to finish.

With a free-standing object selected, the arrow keys move it (an object that's part of the slide's layout stays where the layout puts it), and F6 takes you to its formatting toolbar. With a screen reader, the slide and each object tell you which key goes in and which comes back.

Move between slides

With nothing selected on the slide, press the Left arrow or Right arrow key, or Page Up or Page Down, to change slides. With a screen reader, you hear the new slide's number and title. If an object is selected, the arrow keys move the object instead, so press Escape first.

You can also press F6 until you reach the list of thumbnails. There, the Left arrow and Right arrow keys move between slides, showing each one in the editor as you go, and Return moves you onto that slide.

Important: Delete or Backspace on a thumbnail deletes that slide right away. Cmd+Z (Ctrl+Z on Windows) brings it back.

Present a deck

  1. Press Tab until you reach "Present" in the toolbar.

  2. Press Return to open its menu.

  3. Press Return on "Present" to start.

While you're presenting, press the Right arrow key or Space for the next slide, the Left arrow key for the previous one, and Escape to end. With a screen reader, you hear each slide's number and title as it appears. When you end the presentation, focus returns to "Present."

Comment on a slide

To comment on a slide or on something on it, see "Comment on a deck or a design" in Use artifacts with a keyboard or screen reader.

Get an overview of a deck

The "Canvas" view, which shows every slide at once, doesn't give a screen reader anything to read. Use the list of thumbnails instead.

Claude Slides keyboard shortcuts

Action

Mac

Windows

Next area

F6 or Cmd+F6

F6 or Ctrl+F6

Previous area

Shift+F6 or Cmd+Shift+F6

Shift+F6 or Ctrl+Shift+F6

Go into the slide, a group, or a text box

Return

Enter

Next object, previous object

Tab, Shift+Tab

Tab, Shift+Tab

First object, last object

Home, End

Home, End

Up one level

Shift+Return

Shift+Enter

Back out to the slide

Escape

Escape

Finish editing text

Escape or Tab

Escape or Tab

Next cell (while editing a table)

Tab or Return

Tab or Enter

Finish editing a table

Escape or Cmd+Return

Escape or Ctrl+Enter

Move the selected object (free-standing objects only)

Arrow keys (Shift for smaller steps)

Arrow keys (Shift for smaller steps)

Bring to front, send to back (free-standing objects only)

], [

], [

Duplicate the object, or the slide when focus is in the list of thumbnails

Cmd+D

Ctrl+D

Delete

Delete or Backspace

Delete or Backspace

Bold, italic, underline (on a text box)

Cmd+B, Cmd+I, Cmd+U

Ctrl+B, Ctrl+I, Ctrl+U

Undo, redo

Cmd+Z, Cmd+Shift+Z

Ctrl+Z, Ctrl+Shift+Z or Ctrl+Y

Add a text box

T

T

Add a rectangle, rounded rectangle, oval, or diamond

R, Shift+R, O, D

R, Shift+R, O, D

Add a line or a connector

L, Shift+L

L, Shift+L

Previous slide, next slide (nothing selected)

Left arrow or Page Up, Right arrow or Page Down

Left arrow or Page Up, Right arrow or Page Down

Zoom in, zoom out, fit to the window

Cmd+Plus, Cmd+Minus, Cmd+0

Ctrl+Plus, Ctrl+Minus, Ctrl+0

If the arrow keys don't move an object, it's part of the slide's layout, which positions it for you. Ask Claude to move it. The single-letter shortcuts work when you're not typing and focus isn't on the formatting toolbar or in the properties panel. The new object appears on the slide, selected, and a new text box opens for typing. Cmd+Z (Ctrl+Z on Windows) removes it. For a new text box, press Escape first to finish typing.

In the formatting toolbar: the Left arrow and Right arrow keys move between buttons, Home and End move to the first and last, Return or Space uses a button, and Tab or Escape goes back to the object.

In the list of thumbnails (the Menu key is the key some Windows keyboards have between the right Alt and Ctrl keys; it opens the menu you'd get with a right-click):

Action

Mac

Windows

Previous slide, next slide (the editor shows it as you go)

Left arrow, Right arrow

Left arrow, Right arrow

First slide, last slide

Home, End

Home, End

Move onto that slide in the editor

Return

Enter

Open the slide's menu

Shift+F10

Shift+F10 or the Menu key

Delete the slide (a deck keeps at least one)

Delete or Backspace

Delete or Backspace

The slide's menu includes "Duplicate slide," "Add slide after," "Move left," "Move right," "Skip slide," and "Delete slide." "Move left" and "Move right" are how you reorder slides from the keyboard.

While presenting:

Action

Key

Next slide

Right arrow, Down arrow, Page Down, or Space

Previous slide

Left arrow, Up arrow, or Page Up

First or last slide

Home or End

Jump to that slide, if the deck has that many

1 to 9

Full screen on or off

F

End the presentation

Escape

Note: In Chrome versions 150 to 152, and in Claude Desktop, VoiceOver doesn't read text as you type or move through it in a text box on a slide. Use Chrome 153 or later.


Artifacts that use Claude

You can build artifacts that call Claude directly, turning them into small apps. People using your artifact can ask questions, generate content, get coaching, play games, and solve problems, with Claude adapting to what they enter.

Describe what you want, Claude writes the code, and the app runs on Anthropic's infrastructure. People using it sign in with their Claude account and interact with their own instance.

No API keys are required, and there's no cost to you. Whether your artifact helps 10 people or 10,000, sharing is free, and usage counts against each person's own plan limits rather than yours. On Team and Enterprise plans, people in your organization can use what you share without adding cost for you.

For legacy artifacts, you can turn this off with the AI-powered artifacts setting (called Artifacts that use Claude in the updated Settings layout) in Settings > Capabilities. New artifacts ask you for permission the first time they want to use Claude.


Connect your apps to an artifact

Available on Pro, Max, Ultra, Team, and Enterprise plans, on Claude on web and desktop.

Artifacts can connect to the apps you've connected to Claude, so they can read from and write to tools like Asana, Google Calendar, and Slack. They can also connect to any custom connectors you've set up.

The first time an artifact needs a connected app, Claude shows which apps and tools it will use and asks you to approve them. You can turn individual tools off, and your choice carries over to later uses of that artifact. If your organization sets a tool to "Needs approval," you're asked each time an artifact uses it, unless "Always allow" is offered and you choose it.

Important: Everyone connects their own apps, even when using a shared or published artifact. The exception is live sharing, which shows results from the connection of the editor who shared it. On Team and Enterprise plans, an owner can turn this off for your whole organization. Learn more in the Artifacts admin guide for Team and Enterprise plans.


Store data in an artifact

Available on Pro, Max, Ultra, Team, and Enterprise plans, on Claude on the web and Claude Desktop.

Artifacts can store data between sessions, so you can build things like journals, trackers, and collaborative tools. Storage is either personal or shared:

  • Personal storage: Everyone keeps their own private data. In a journal artifact, your entries stay visible only to you.

  • Shared storage: Everyone sees and works with the same data. In a game leaderboard, everyone sees the same scores.

The first time you use an artifact with shared storage, Claude shows a confirmation explaining that your data will be visible to others using it.

Note: In legacy artifacts, storage works only after you publish. While you're building and testing, storage operations won't succeed until you publish. New artifacts don't need to be published to store data.

Storage limits: By default, an artifact can store up to 100 MB of data and 25,000 documents (saved records), whichever it reaches first.

Uploaded files: An artifact can include a control for uploading files, such as images, PDFs, or spreadsheets saved as CSV. The artifact’s owner and people in your organization who can edit it can upload. Each file can be up to 20 MB (2 MB for SVG images), and an artifact can hold up to 5000 files and 1 GB in total.

Legacy artifacts: Storage has a 20 MB limit per artifact and accepts text only, no images, files, or binary data. Unpublishing a legacy artifact permanently deletes all its stored data.

Warning: Whoever builds an artifact decides which data uses personal storage and which uses shared. Before entering anything sensitive, check whether the artifact uses shared storage.


Artifacts in Claude Code

Artifacts are available in Claude Code on every plan that includes Claude Code.

Claude Code can publish its session output as an artifact, a live interactive page at a private URL. The page updates in place as your session continues, and you can share it. An artifact might be a pull-request walkthrough with annotated diffs, a dashboard built from session data, or an investigation timeline that fills in as Claude works.

You can also make designs and docs from Claude Code. Use /design for Claude Design, or ask for a doc. On desktop, the doc opens in the side panel. In the terminal, Claude gives you a link to open it on the web.

To learn how to create, update, and share artifacts in Claude Code, see the artifacts documentation on Claude Code Docs.


Live artifacts from Claude Cowork

Artifacts made in Claude Cowork before August 19, 2026 are live artifacts. They keep working, but you can't edit them in place. Learn more in Use live artifacts in Claude Cowork.


Share an artifact

Artifacts start private to you. Learn more about sharing artifacts, including who can open them and what they see.

Did this answer your question?