# Monthly API credits for Max, Ultra, and Team plans

Max, Ultra, and Team plans include monthly credits for the Claude Platform. Use them to build Claude into your own apps and agents with the Claude API. This article explains who's eligible, how to claim your credit, what it covers, and what happens when it runs out.

Available on Max, Ultra, and Team plans, including discounted Team plans. Free, Pro, and Enterprise plans aren't eligible.

## Monthly credits by plan

| **Plan**                                      | **Monthly credit**                                        |
| --------------------------------------------- | --------------------------------------------------------- |
| Max                                           | $100                                                      |
| Ultra                                         | $200                                                      |
| Team (Standard seats)                         | $20 per seat\*                                            |
| Team (Premium seats)                          | $100 per seat\*                                           |
| Discounted Team plans (Nonprofit, Scientists) | $20 USD per Standard seat and $100 USD per Premium seat\* |

*On Team plans, credits for all seats are pooled into one monthly balance, capped at $500. For example, a team with three Standard seats and two Premium seats receives $260 a month. The pool is calculated from the seats on the plan when the credits are granted.

## Eligibility

- **Active plan.** Your Max, Ultra, or Team subscription must be active and in good standing.

- **Seven days on the plan.** New subscribers can claim once they've been on an eligible plan for seven days.

- **Mobile subscriptions.** You can subscribe on the web, iOS, or Android. Claim your credits on claude.ai in a web browser.

- **No payment method needed.** You don't need to add a card on Claude Platform to claim or use the credit.

## How to claim your credit

To claim your credit, you link a Claude Console organization to your plan. Credits go to that organization each month.

Before you begin, you need:

- **On your Claude plan:**

  - **Max or Ultra:** to be the subscriber

  - **Team:** to be a Primary Owner or Owner

- **In the Console organization:** the Owner, Admin, or Billing role. If you don't have a Console organization yet, you can create one during the claim flow or at **[platform.claude.com](https://platform.claude.com)**.

To claim your credit:

1. On claude.ai, go to **[Settings > Billing](https://claude.ai/settings/billing)** as a Max or Ultra subscriber, or **[Organization settings > Billing](https://claude.ai/admin-settings/billing)** as a Team Owner or Primary Owner.

2. In the **API credits** section, select "Link organization."

3. Choose the Console organization you want to receive the credits, or create a new one.

4. Review the **[Supplemental Credit Terms](https://www.anthropic.com/legal/credit-terms)**, then Link organization.

Your credits appear in that organization's balance, ready to use.

**Important:** You can link only one Console organization, and each Console organization can receive credits from only one plan. You can't change the linked organization yourself, so choose the one you plan to build in. To change it later, **[contact support](https://support.claude.com/en/articles/9015913-how-to-get-support)**.

**Tip:** Sign in to the Claude Console with the same email you use on claude.ai. If you’re seeing errors during the linking flow, please try again in a few hours.

## What the credits cover

The credits work with any available Claude model on the Claude Platform, including:

- The Claude API (Messages API and Message Batches API)

- The Playground in the Claude Console

- Claude Managed Agents

- The Claude Agent SDK

The credits don’t apply to:

- Interactive Claude Code in the terminal, IDE, desktop, or web

- Extra usage in Claude, Claude Code, or Claude Cowork

- Claude on Amazon Bedrock, Google Cloud Vertex AI, or Microsoft Foundry

- Claude usage in third-party apps that’s billed through **[linked billing](https://support.claude.com/en/articles/18467110)**

## How the credits work

- **Refreshes each billing cycle.** New credits arrive shortly after your plan payment goes through. On annual plans, credits arrive monthly.

- **Doesn't roll over.** Unused credits expire at the end of each billing cycle.

- **Used first.** For usage they cover, your monthly credits are spent before any credits you've purchased.

- **Shared across the organization.** Everyone with an API key in the linked organization draws from the same balance.

- **Separate from your plan limits.** The credits don’t change your usage limits in Claude, Claude Code, or Claude Cowork.

- **Visible in the Console.** All credits appear on the **Billing** page (platform.claude.com/spending/billing) in the Claude Console with their amount and expiry date.

## What happens when your credits run out

- **If the organization has purchased credits or auto-reload,** usage continues and draws from those.

- **If the organization has no other credits,** API requests stop until your next monthly credits arrive. Usage is never charged to your Claude plan. To keep going, buy credits or turn on auto-reload in the Console.

- **If your organization is invoiced through Anthropic sales,** usage beyond the credits is billed as usual.

## If your plan changes

- **Cancel, downgrade to an ineligible plan, or refund.** New credits stop. Credits you already have stay usable until they expire.

- **Upgrade from Max to Ultra.** You receive prorated credits right away, then $200 each billing cycle after that.

- **Move from Max or Ultra to Team.** Your Max or Ultra link ends. A Team Owner or Primary Owner can claim the team's credits once the Team plan has been active for seven days.

## For Team Owners and Primary Owners

**One claim for the whole team.** One owner links a Console organization and claims the pooled credit, up to $500 a month.

**The pool follows your seat count.** It's calculated from the seats on your plan each time credits are deposited. For example, a team with three Standard seats and two Premium seats receives $260 a month. Adding another Premium seat would increase the next cycle’s credits to $360.

**Control who spends it.** Everyone with an API key in the linked organization can use the balance. To limit usage by project or teammate, set **[workspace spend limits](https://platform.claude.com/docs/en/api/rate-limits#setting-lower-limits-for-workspaces)** in the Console.

---

## Frequently asked questions

### Why can't I use the credits for Claude Code?

The credits are for building your own apps and agents on the Claude Platform. They don't cover interactive Claude Code sessions or extra usage after you hit your plan's limits.

### Why don't I see the offer yet?

We’re rolling out API credits over a few days so we might not have gotten to you yet. The offer appears after you've been on an eligible plan for seven days. If you're past seven days and still don't see it, check that you're on a Max, Ultra, or Team plan and that you have one of the required roles. If you think you should be eligible but don’t see the API credits, **[contact support](https://support.claude.com/en/articles/9015913-how-to-get-support)**.

### Is this the same as the Agent SDK credits announced in June?

No. That credit isn't available. API credits cover the Claude API, Claude Managed Agents, and the Claude Agent SDK, and you claim it into a Console organization.

### Can I split my credits across multiple organizations?

No. Credits go to a single Console organization.

### I'm on a Pro plan. Can I get this credit?

No. The credits are available on Max, Ultra, and Team plans only.

### Does this cover claude -p ?

API credits cover `claude -p` and the Claude Agent SDK when you run them yourself with an API key from your linked Claude Console organization, because that usage is billed as Agent SDK usage. When you're signed in with your Claude plan instead, `claude -p` and Agent SDK usage still draw from your plan's usage limits and don't use your API credits. Runs started by the Claude Code GitHub Action, an IDE extension or the Claude desktop app count as Claude Code usage, so API credits don't cover them, even with `-p`.