Skip to main content

Why Claude switched models in your conversation with Sonnet models

This article explains why a request might fall back to another model or be blocked on Claude Sonnet 5.6 or Sonnet 5.5, what happens when your chat switches models, and how to manage automatic switching.

Why some requests get blocked

Because its cybersecurity capabilities are a substantial step up from Claude Sonnet 5's, Claude Sonnet 5.5 is the first Sonnet model with cyber fallbacks like those we’ve developed for our most capable models. Its biology safeguards are the same as Sonnet 5’s. Both safeguards target a narrow set of high-risk requests; routine software development and most life sciences work are unaffected.

Claude Sonnet 5.6 keeps the cybersecurity and LLM development safeguards from Sonnet 5.5. It adds safeguards for dual-use biology research, cryptanalysis, and visual content.

Most requests sent to Sonnet 5.6 or Sonnet 5.5 won't encounter these safeguards. A narrow set of higher-risk requests either fall back to another Sonnet model or are blocked directly, so we can keep supporting everyday work while limiting the risk of misuse. We continue to refine these safeguards so they block fewer legitimate requests, including fine-tuning our classifiers to reduce false positives. Your feedback helps guide this work.

What requests may fall back or get blocked

Sonnet 5.6 and Sonnet 5.5 run automated safety checks, or classifiers, on every request. The checks also review everything the model reads, not just your latest message. This includes memory, content from connectors, web search results, and files, so a fallback or block can be triggered by content you didn't type.

Fallbacks and blocks work differently depending on the type of classifier triggered: cybersecurity, biology, LLM development, cryptanalysis, visual content, or distillation.

Cybersecurity

Sonnet 5.6 or Sonnet 5.5 may fall back to Claude Sonnet 5 when our cyber classifiers flag potentially higher-risk offensive cybersecurity requests, such as:

  • Exploit generation

  • Binary-based vulnerability scanning

  • Penetration testing

You can still use Sonnet 5.6 and Sonnet 5.5 for secure coding use cases, such as scanning source code for vulnerabilities.

Biology

Sonnet 5.5 blocks requests that could help someone cause serious biological harm. On Sonnet 5.5, biology blocks don't fall back to another model, and the request is blocked outright.

Sonnet 5.5 uses the same set of biology safeguards as Sonnet 5. These target harmful requests; most research, education, and clinical work is unaffected, though some microbiology and virology requests may be flagged in error. Organizations can apply to our Life Sciences Verification Program for access to safeguards designed for the full breadth of biology-related work.

Sonnet 5.6 also has safety classifiers for dual-use biology research. They cause Claude to fall back from Sonnet 5.6 to Sonnet 5.5 when you submit dual-use requests in areas like virology, toxicology, and molecular design. You can still use Sonnet 5.6 for everyday health and educational questions, but our safeguards may sometimes flag harmless ones. Requests that could help someone cause serious biological harm are still blocked.

Frontier LLM development

Sonnet 5.6 and Sonnet 5.5 have classifiers for a small set of capabilities related to developing the most advanced LLMs, such as kernel development for certain nonstandard ML accelerators. They shouldn't affect the vast majority of traditional AI or ML development, research, or general coding. When these classifiers flag a request, Claude falls back to Sonnet 5.

Cryptanalysis (Sonnet 5.6 only)

Sonnet 5.6 has classifiers for research aimed at finding new and improved ways to break widely used cryptography in real-world systems, such as attacks on today's standard algorithms, their post-quantum replacements, or secure communication protocols. They also flag most research in cryptography, number theory, complexity theory, and quantum algorithms, and some in related fields like algebraic geometry and combinatorics. Math coursework, applied math, and routine cryptography engineering should work as usual. They may sometimes block legitimate work in these areas, as well as the design of new cryptography. When these classifiers flag a request, Claude falls back from Sonnet 5.6 to Sonnet 5.5.

Visual content (Sonnet 5.6 only)

Sonnet 5.6 has classifiers that check images and other visuals in Claude's responses. They block harmful images, such as adult content and content that endangers children. Visual content blocks don't fall back to another model. Claude stops the response, and you can edit your message and try something else. If you're blocked again, an earlier image may be the cause. Try starting a new chat without it.

These checks sometimes flag harmless images. They apply in Claude, Claude Cowork, and Claude Code on individual and Team plans.

Distillation

Sonnet 5.6 and Sonnet 5.5 have classifiers that detect and directly block attempts to extract the model's internal reasoning. Distillation blocks don't fall back to another model, and the request is blocked outright.

Examples of blocked requests include prompts that ask Claude to repeat its reasoning verbatim or write its full chain of thought to an external output. You can still ask Claude to explain its reasoning, teach you a concept, or walk through a code review. Conversational requests like "why did you do that?" aren't affected.

What happens after a fallback

Automatic model switching is active by default. When your request falls back, Claude re-runs it on another Sonnet model in the same conversation. When Claude switches models in your main conversation, you'll see a notice, and the response is labeled with the model that answered.

After the switch, the model picker stays on the fallback model for the rest of the chat. You can switch back to Sonnet 5.6 or Sonnet 5.5 anytime from the model picker.

Note: If you switch back to Sonnet 5.6 or Sonnet 5.5 after an automatic model switch, the same safeguards may cause Claude to fall back again if your original request is still part of the conversation. Editing your previous message before retrying often helps.

If the fallback request is also blocked

The fallback model has its own safety systems. If your request is also blocked on that model, you can edit your message and retry.

For biology, if your organization does legitimate life sciences research and is affected by these safeguards, you can apply for the Life Sciences Verification Program (LSVP) for expanded capabilities. On Sonnet 5.6, LSVP relaxes the safeguards for dual-use biology research. On Sonnet 5.5, LSVP relaxes biology safeguards only through the High-risk Use add-on. Learn more in our blog: Introducing the Life Sciences Verification Program.

Note: Claude Sonnet 5.6 and Sonnet 5.5 are compatible with Zero Data Retention (ZDR).

Manage automatic model switching

Automatic switching is enabled by default for Sonnet 5.6 and Sonnet 5.5, and you can turn it off anytime:

  1. Go to Settings > Capabilities (or Config > MODEL & OUTPUT in Claude Code).

  2. Toggle Switch models when a message is flagged off.

With automatic model switching off, a request that falls back pauses the chat instead of switching models. You can then:

  • Edit your message and retry on Sonnet 5.6 or Sonnet 5.5

  • Send the same message to a different model manually

Usage and billing

How a request that falls back or is blocked is billed depends on when the block happens and which classifier triggered it:

  • Blocked before Claude responds: To disrupt coordinated attacks on our safeguards, refusals that arrive before any output are billed when they stop or fall back due to biology, distillation, or LLM development safety classifiers. Requests blocked before any output in other categories aren't charged.

  • Blocked after Claude starts responding: If a request is blocked midstream, the input tokens and those streamed before the block are charged at the rates of the model that produced them.

  • Fallback requests: If you're opted into automatic model switching and the chat switches to another model after a block, the fallback response is charged separately, at the responding model's rates. We provide a credit to compensate for the cache miss of the fallback request.

Learn more about refusals and fallback.

Give feedback

If your request is blocked but seems unrelated to one of the classifiers listed above, or if your legitimate work keeps falling back, let us know. Use "Send feedback" to report it. Reports of incorrectly blocked requests help us narrow and improve these safeguards.

Where automatic model switching applies

Automatic model switching works the same way everywhere you can use Claude Sonnet 5.6 or Sonnet 5.5:

  • Claude on the web

  • Claude Mobile

  • Claude Desktop

  • Claude Cowork

  • Claude Code

  • Claude Design

  • Claude for Microsoft 365

  • Claude Tag

  • Claude Science

Important: If you're using the Claude API, model switching works differently. Automatic switching isn't active by default, and API customers must opt into and configure fallbacks. Until fallbacks are configured, the model returns a 200 response with a stop reason on the API. See the developer documentation for details.

Read our blog to learn more about Claude Sonnet 5.6 and Claude Sonnet 5.5.

Our safeguards are built to match the capabilities of a model. For how safeguards work on Claude Opus models, see Why Claude switched models in your conversation with Opus models. For Claude Fable models, see Why Claude switched models in your conversation with Fable models.

Did this answer your question?