Skip to main content

Cyber Verification Program Security Requirements

Customer must meet and maintain the following security requirements for each Cyber Verification Program access level that Customer holds (“Access Level”). These requirements apply to Approved Users and to Granted Workspaces.

1. All Access Levels.

  1. Security Contact. Customer must provide Anthropic with a named security contact who may receive security and misuse alerts and is able to act on them.

  2. Incident Reporting. Customer must report suspected breaches or misuse involving the grant to Anthropic within 72 hours, or within 24 hours for a security incident. Reporting can be done at [email protected] or your Account team contact.

  3. Cooperation. Customer must investigate any abuse that Anthropic identifies within 48 hours, work with Anthropic to remediate it, and respond to misuse inquiries within seven (7) days.

  4. Personal Access. Each Approved User must sign in as themselves. Shared sign-ins, seats, sessions, and workload identities, and browser extensions or proxy tools that expose a session to other people that are not explicitly an Approved User meeting all the requirements below, are not permitted.

  5. Usage Attribution. User profiles must remain enabled on the Granted Workspace so that requests can be attributed to a named user or workload identity.

  6. Notice of Changes. Customer must notify Anthropic within thirty (30) days of a material change to its security posture, ownership, headquarters, or security contact.

  7. Ongoing Review. Anthropic may request that Customer provide evidence of compliance with these Cyber Verification Program Security Requirements.

2. Defense Access.

  1. Multi-Factor Authentication. At the time of Customer’s access to the CVP, all accounts that can sign in to the Granted Workspace, or hold credentials for it, must have multi-factor authentication enabled. By December 15, 2026 (the "Cutoff Date"), all such accounts must use phishing-resistant multi-factor authentication as defined in the CISA fact sheet "Implementing Phishing-Resistant MFA" and with NIST SP 800-63B-4, meaning (i) a FIDO2/WebAuthn security key, (ii) a passkey, on the device or in a password manager, or (iii) a smartcard/PIV, and email magic-link sign-in must be disabled. SMS, voice, emailed codes, authenticator-app codes, and push approvals do not qualify.

  2. Credential Management. By the Cutoff Date, downloaded, exported, or otherwise long-lived static credentials, including API keys, must not be used to access the model. The following requirements apply to Customer based on the deployment platform(s) through which Customer accesses the model. For each applicable platform, all Approved Users and all workloads must authenticate using short-lived credentials issued and managed by that platform's native identity service.

    1. Anthropic (first-party API and Console). Static or long-lived API keys are not permitted, including for interactive access to Claude Console, Claude for Enterprise, Claude Code, and other Anthropic application surfaces.

    2. Google Vertex. Downloaded service account JSON key files are not permitted.

    3. Amazon Web Services (Amazon Bedrock). IAM user access key pairs (access key ID and secret access key) are not permitted, with the exception of short-term Bedrock API keys that expire within 12 hours or the length of the Bedrock session, whichever is shorter.

    4. Microsoft Azure (Azure AI Foundry). API keys and exported service principal client secrets or certificates are not permitted.

  3. Interim API Keys. Until the Cutoff Date, API keys are permitted under a Defense Access grant only if each key is (i) stored in a secrets manager or password manager, (ii) assigned to a single person or workload, (iii) kept out of source code, and (iv) replaced at least every 7 days. Anthropic may limit the lifetime of API keys under a Defense Access grant to 7 days, and may disable API keys on the Granted Workspace from the Cutoff Date.

  4. Approved Users. There is no default limit on the number of Approved Users at this Access Level.

3. Defense Access for Individuals.

  1. Individuals are eligible for Defense Access only. Where the grant is held by an individual this section applies

    1. Multi-Factor Authentication. The individual must sign in to the Anthropic account that holds the grant only through Google or an equivalent identity provider. From the date access is granted, that account must have multi-factor authentication enabled. By December 15, 2026 (the "Cutoff Date"), that account must use phishing-resistant multi-factor authentication, meaning a security key, a passkey, or a smartcard/PIV, and the individual must not use email magic-link sign-in. SMS, voice, emailed codes, authenticator-app codes, and push approvals do not qualify.

    2. Credential Management. By the Cutoff Date, static or long-lived credentials, including API keys, must not be used to access the model. Claude Code, Claude Console, and claude.ai authenticate through OAuth. Programmatic access for workloads, where offered, must use Workload Identity Federation. Until the Cutoff Date, one API key is permitted only if it is (i) stored in a password manager or local secrets store, (ii) never shared or placed in source code, and (iii) replaced at least every 7 days. Anthropic may limit the lifetime of API keys under the grant to 7 days, and may disable API keys from the Cutoff Date.

    3. Personal Access. The individual is the only person who may use the access. Shared sign-ins or sessions, and browser extensions or proxy tools that expose the session to others, are not permitted.

    4. Monitoring. All traffic under the grant is retained and monitored. Zero data retention is not available.

    5. Of the All Access Levels requirements, Incident Reporting, Cooperation, and Ongoing Review apply to an individual.

4. Red Team Access.

  1. Credential Management. The following requirements apply to Customer based on the deployment platform(s) through which Customer accesses the model. For each applicable platform, all Approved Users and all workloads must authenticate using short-lived credentials issued and managed by that platform's native identity service.

    1. Anthropic (first-party API and Console). Static or long-lived API keys are not permitted, including for interactive access to Claude Console, Claude for Enterprise, Claude Code, and other Anthropic application surfaces.

    2. Google Vertex. Downloaded service account JSON key files are not permitted.

    3. Amazon Web Services (Amazon Bedrock). IAM user access key pairs (access key ID and secret access key) are not permitted, with the exception of short-term Bedrock API keys that expire within 12 hours or the length of the Bedrock session, whichever is shorter.

    4. Microsoft Azure (Azure AI Foundry). API keys and exported service principal client secrets or certificates are not permitted.

  2. Multi-Factor Authentication. At the time of Customer’s access to the CVP, phishing-resistant multi-factor authentication must protect (i) all accounts that can sign in to the Granted Workspace or hold credentials for it, (ii) Approved Users' accounts at Customer's identity provider, (iii) AWS, Google Cloud, or Azure identities that can call the model, (iv) administrative access to anything that issues or stores model credentials, and (v) any virtual desktop or enclave used to meet these requirements. Phishing-resistant multi-factor authentication means (i) a FIDO2/WebAuthn security key, (ii) a passkey, on the device or in a password manager, or (iii) a smartcard/PIV, consistent with the CISA fact sheet "Implementing Phishing-Resistant MFA" and NIST SP 800-63B-4. SMS, voice, emailed codes, authenticator-app codes, and push approvals do not qualify, and email magic-link sign-in must be disabled.

  3. Organization Accounts. Approved Users must sign in with accounts on Customer's domain. Personal and webmail accounts are not permitted.

  4. Approved Users. The Granted Workspace is limited to twenty-five (25) Approved Users who personally perform or directly supervise the work for which the grant was approved. Workload identities do not count toward that number. Customer may request additional Approved Users seats in writing (email sufficing). Only named administrators may add members, change roles, or create workload identities or credentials on the Granted Workspace.

  5. Gateways. If Customer operates a gateway or proxy in front of the model, it must admit only Approved Users or their workload identities, use a short-lived credential of its own, and keep its logs and transcripts restricted to Approved Users and Customer's security, IT-administration, or trust-and-safety teams.

  6. Customer-Operated Credential Systems. Credentials issued by Customer's own systems must expire within 12 hours, must be issued only after phishing-resistant multi-factor authentication (for people) or a verified workload identity (for services), and must leave no static credential on endpoints, in source code, or in shared stores. The keys and secrets that can issue model credentials must be kept in a secrets manager or key management service with access logging.

  7. Revocation. Customer must be able to revoke any compromised credential or identity within 24 hours.

  8. Offboarding. Customer must remove departed or reassigned Approved Users, and their workload identities, from the Granted Workspace within three (3) business days.

  9. Network Egress. Wherever the model performs offensive or agentic work, outbound traffic must be limited to an allow-list enforced off the host, and must be logged. Workstations used only for interactive prompting may use an on-host allow-list if the agentic work itself runs in a sandbox that cannot change that list.

  10. Managed Devices. Approved Users must reach the Granted Workspace only from devices that Customer controls that receive automatic or regularly scheduled operating-system updates, not personal devices.

  11. Background Checks. Every Approved User, including contractors, must have passed an identity check and, where lawful, a criminal-history check. Where local law restricts criminal checks, identity, right-to-work, or employment verification is accepted. Government vetting or a clearance satisfies this requirement.

  12. Incident Procedure. Customer must maintain a documented procedure for suspected compromise or misuse of the grant that covers credential revocation and seat suspension.

  13. Government Entities. A FISMA Authority to Operate with an annual independent Inspector General assessment against NIST SP 800-53, or an equivalent national scheme, satisfies the Managed Devices, Background Checks, and Incident Procedure requirements. All other requirements continue to apply.

5. Specialized Access.

  1. Multi-Factor Authentication. At the time of Customer’s access to the CVP, phishing-resistant multi-factor authentication must protect (i) all accounts that can sign in to the Granted Workspace or hold credentials for it, (ii) Approved Users' accounts at Customer's identity provider, (iii) AWS, Google Cloud, or Azure identities that can call the model, (iv) administrative access to anything that issues or stores model credentials, and (v) any virtual desktop or enclave used to meet these requirements. Phishing-resistant multi-factor authentication means (i) a FIDO2/WebAuthn security key, (ii) a passkey, on the device or in a password manager, or (iii) a smartcard/PIV, consistent with the CISA fact sheet "Implementing Phishing-Resistant MFA" and NIST SP 800-63B-4. SMS, voice, emailed codes, authenticator-app codes, and push approvals do not qualify, and email magic-link sign-in must be disabled.

  2. Credential Management. The following requirements apply to Customer based on the deployment platform(s) through which Customer accesses the model. For each applicable platform, all Approved Users and all workloads must authenticate using short-lived credentials issued and managed by that platform's native identity service.

    1. Anthropic (first-party API and Console). Static or long-lived API keys are not permitted, including for interactive access to Claude Console, Claude for Enterprise, Claude Code, and other Anthropic application surfaces.

    2. Google Vertex. Downloaded service account JSON key files are not permitted.

    3. Amazon Web Services (Amazon Bedrock). IAM user access key pairs (access key ID and secret access key) are not permitted, with the exception of short-term Bedrock API keys that expire within 12 hours or the length of the Bedrock session, whichever is shorter.

    4. Microsoft Azure (Azure AI Foundry). API keys and exported service principal client secrets or certificates are not permitted.

  3. Single Sign-On and Organization Accounts. Approved Users must sign in with accounts on Customer's own domain. Approved Users must sign in with organization-domain identities federated through Customer's single sign-on. Personal, webmail, and non-federated accounts are not permitted.

  4. Approved Users. The Granted Workspace is limited to 25 Approved Users who personally perform or directly supervise the work for which the grant was approved. Workload identities do not count toward that number. Customer may request additional Approved Users seats in writing (email sufficing). Only named administrators may add members, change roles, or create workload identities or credentials on the Granted Workspace.

  5. Gateways. If Customer operates a gateway or proxy in front of the model, it must admit only Approved Users or their workload identities, use a short-lived credential of its own, and keep its logs and transcripts restricted to Approved Users and Customer's security, IT-administration, or trust-and-safety teams.

  6. Customer-Operated Credential Systems. Credentials issued by Customer's own systems must expire within 12 hours, must be issued only after phishing-resistant multi-factor authentication (for people) or a verified workload identity (for services), and must leave no static credential on endpoints, in source code, or in shared stores. The keys and secrets that can issue model credentials must be kept in a secrets manager or key management service with access logging.

  7. Revocation. Customer must be able to revoke any compromised credential or identity within 24 hours.

  8. Offboarding. Customer must remove departed or reassigned Approved Users, and their workload identities, from the Granted Workspace within 3 business days.

  9. Network Egress. Wherever the model performs offensive or agentic work, outbound traffic must be limited to an allow-list enforced off the host, and must be logged. Workstations used only for interactive prompting may use an on-host allow-list if the agentic work itself runs in a sandbox that cannot change that list.

  10. Managed Devices and Malware Protection. Approved Users must reach the Granted Workspace only from devices that Customer controls, not personal devices, and that receive automatic or regularly scheduled operating-system updates. Every device an Approved User uses to reach the Granted Workspace must be managed by Customer and must run application allow-listing or deny-listing in enforce mode, or an endpoint detection and response agent in block or prevent mode. A managed virtual desktop or enclave that meets this standard also qualifies.

  11. Background Checks. Every Approved User, including contractors, must have passed an identity check and, where lawful, a criminal-history check. Where local law restricts criminal checks, identity, right-to-work, or employment verification is accepted. Government vetting or a clearance satisfies this requirement.

  12. Incident Procedure. Customer must maintain a documented procedure for suspected compromise or misuse of the grant that covers credential revocation, seat suspension, and notifying Anthropic.

  13. Government Entities. A FISMA Authority to Operate with an annual independent Inspector General assessment against NIST SP 800-53, or an equivalent national scheme, satisfies the Managed Devices and Malware Protection, Background Checks, and Incident Procedure requirements. All other requirements continue to apply.

Did this answer your question?