# Set up Claude for Intune

Claude for Intune is a managed version of Claude for iOS for organizations that use Microsoft Intune. This article explains how Intune admins add Claude for Intune in the Microsoft Intune admin center and which app to tell employees to install.

## What is Claude for Intune?

Claude for Intune is built for organizations that manage mobile devices with Microsoft Intune, including organizations that let employees work from personal iPhones and iPads.

- Claude for Intune is a separate app from the standard Claude app. Both are listed on the App Store.

- IT teams can apply Intune app-protection policies to Claude for Intune on company-owned and employee-owned iPhones and iPads.

- It signs in with Microsoft only.

- It supports Intune app-protection policies and Microsoft Entra Conditional Access.

## Requirements

Before you set up Claude for Intune, check that you meet these requirements:

- You have an Enterprise plan.

- Your organization uses Microsoft Intune, and you have access to the Microsoft Intune admin center.

- Employees sign in to Claude for Intune with Microsoft. Other sign-in methods aren't available in Claude for Intune.

- You’re using iOS or iPadOS version 18.0 or later.

- Anthropic has enabled Microsoft sign-in for your organization's email domains.

- If you use Conditional Access, Claude for Intune is registered in your Microsoft Entra tenant.

- An admin in your Microsoft Entra tenant has granted admin consent for Claude for Intune. This is required for every organization.

- You have an Intune app-protection policy that includes Claude for Intune and is assigned to everyone who will use it. Claude for Intune signs employees out if no policy applies to them.

- Each employee who will use Claude for Intune has a Microsoft Intune license.

## Get your organization ready

### 1. Ask Anthropic to enable Microsoft sign-in

Before employees can sign in to Claude for Intune, Anthropic needs to enable Microsoft sign-in for your organization's email domains. Contact your Anthropic account team or support, and tell them which email domains your employees use to sign in.

### 2. Register Claude for Intune in your Entra tenant

Before employees can sign in, an admin in your Microsoft Entra tenant needs to grant admin consent for Claude for Intune. This is required for every organization. It approves the permission Claude for Intune uses to work with Microsoft Intune app protection, and it registers the app in your tenant so you can select it in a Conditional Access policy.

**Grant admin consent.** A tenant admin opens the following URL, replacing {organization} with your tenant ID or domain: `https://login.microsoftonline.com/{organization}/adminconsent?client_id=bb747f0e-002b-4882-9960-916fe00a2b90`

After you select “Accept,” the browser may show a blank page. This is expected. Confirm consent on the Permissions page, as described below. To confirm it worked, in the Microsoft Entra admin center go to Enterprise applications, open "Claude for Intune (Public)", and select Permissions. "Microsoft Mobile Application Management" should be listed on the "Admin consent" tab. If it isn't, select "Grant admin consent" on that page.

**Note:** Employees signing in to Claude for Intune with "Continue with Microsoft" does not grant this consent; an Entra admin has to grant it.

If employees are signed out within a few seconds of signing in, see **[Employees are signed out right after signing in](#h_d28e61fd3f)** below.

To require app protection at sign-in, target the Conditional Access rule at "All resources" with Grant = Require app protection policy. A rule that names only Office 365 or Claude SSO does not cover Claude for Intune. Microsoft Authenticator must be installed on the device.

## Add Claude for Intune in the Microsoft Intune admin center

### 1. Install Claude for Intune on employees’ devices

Create the app-protection policy in step 2 before anyone signs in. Employees who sign in without one are signed out right away.

How employees get Claude for Intune depends on how their iPhone or iPad is managed:

- **Personal devices not enrolled in Intune (app protection only):** You don’t need to add or assign the app in Intune. Employees install Claude for Intune from the App Store (it appears there as "**[Claude Intune](https://apps.apple.com/us/app/claude-intune/id6812855318)**") and sign in with "Continue with Microsoft." Your app-protection policy (step 2) applies after they sign in.

  - Optional: to also list it in Company Portal, add it as an iOS store app and assign the user group as "Available with or without enrollment."

- **Devices enrolled with Apple User Enrollment:** Employees install Claude for Intune from the App Store themselves. Intune can’t install an app added as an "iOS store app" on these devices, and Company Portal shows "This device needs to be managed before you can install apps."

- **Company-owned devices enrolled in Intune:** Add Claude for Intune as an iOS store app and assign it to a user or device group using the steps below. Employees install it from Company Portal, or you can make the assignment Required to push it to their devices.

To add Claude for Intune for enrolled company-owned devices:

1. In the Microsoft Intune admin center, select "Apps" from the left side navigation panel:

![](https://downloads.intercomcdn.com/i/o/lupk8zyo/2700192269/ce2bf95a18aba11042da50f4c1ad/dda0f9a2-d585-4b09-ae4f-a1ff70b1e010?expires=1795540500&amp;signature=139b54c5ffc9b9ef90a05550ea7463f0846fa42c73f066bc2f2ea76505d7cd59&amp;req=dicnFsh3n4NZUPMW1HO4ze7khjTU5mtlAMLV2Uu0R4WYDzJMS3ejWXmy8EYG%0AWgMI%0A)

2. Under Platforms, select "iOS/iPadOS":

![](https://downloads.intercomcdn.com/i/o/lupk8zyo/2700195036/b70c6c0bdeff5f2b72568ef4943b/67cc834c-5e91-42da-9d3b-1f32c8dd8c05?expires=1795540500&amp;signature=bbe97c2e1e219d2f8b97cd729fde37c87067d8faa82852b1f90f5cdb37b026bd&amp;req=dicnFsh3mIFcX%2FMW1HO4zeH1oUjitXORQ7hR7Wh%2Bi71unGVKUI7OWj1%2BeusX%0Avem9%0A)

3. Click "+ Create." For the App type, select the "iOS store app," and click the "Select" button on the bottom:

![](https://downloads.intercomcdn.com/i/o/lupk8zyo/2700195791/9a01290b4189e6a39c473af0a448/cfed06da-f35a-4b22-b687-286ea48864c1?expires=1795540500&amp;signature=3bfa392d27ec94e82d853a9eb4dfdabf7f8fcfd81dd78229db473bdc835fe010&amp;req=dicnFsh3mIZWWPMW1HO4zTni3cMsZp4p2SRx6amjj9FH1NiGlTVfG%2F4Efabh%0AeYaR%0A)

4. Search "Claude Intune" and click the "Select" button on the bottom.

5. In **App Information**, set **Minimum operating system** to iOS 18, then click the "Next" button:

![](https://downloads.intercomcdn.com/i/o/lupk8zyo/2700196458/588327ab209e9524c45111a244a1/258697c2-2f82-471b-9104-2bccb1b01614?expires=1795540500&amp;signature=07beaf97a29b873c65e8aaceff44b8235945da7c7971d519a6eac39e75d04e26&amp;req=dicnFsh3m4VaUfMW1HO4zbxl5Y1SczIrDNNSLAHCCFpIpFjtH3ONxwDBFhU6%0AqaeP%0A)

6. For **Assignments**, add the groups that should get the app: under Required to install it automatically, or under Available for enrolled devices so employees can install it from Company Portal. You can use user groups or device groups.

![](https://downloads.intercomcdn.com/i/o/lupk8zyo/2741107114/8f15b0d179a54c2ca4effaad8577/55bed25a-4b20-47b0-9e89-7f8adc86c04f?expires=1795540500&amp;signature=305e8e82fe7b4d97d4a87181925793e83b01f91376b637971a25ef716c6927b2&amp;req=dicjF8h%2BmoBeXfMW1HO4zYaZMe25ffObmN%2B6UXepdg9Fvl%2FFQM13gI0rENjR%0Auvwe%0A)

7. Click "Next," review and create.

8. If you assigned the app as Required, it installs automatically; if Available, employees install it from Company Portal.

### 2. Apply an app-protection policy to Claude for Intune

1. In the Microsoft Intune admin center, select "Apps" from the left side navigation panel:

![](https://downloads.intercomcdn.com/i/o/lupk8zyo/2700190760/9f6412fe68632cffee29826f7d30/42fdeb30-64af-4089-a976-5094bb6b8292?expires=1795540500&amp;signature=ca8e6158235eeca30bc6b5efc74ff0729c70ba3cbc9536200a00207d08b90942&amp;req=dicnFsh3nYZZWfMW1HO4zQwrZI8HV9I5LtTCoSp4D6piGojV%2FRuxObb9pe3y%0AchKM%0A)

2. Under **Manage apps**, select "Protection":

![](https://downloads.intercomcdn.com/i/o/lupk8zyo/2700200858/a7ddd4265aeb6d61a7a096297cd5/fc9a1fe2-3d0e-4038-9b2c-f96bd19e4020?expires=1795540500&amp;signature=bb75b69305ef8b6ce45007909e10614506ead98a314c6415ade4d7a738a818f3&amp;req=dicnFst%2BnYlaUfMW1HO4zeBHXBo48f3onJWY0xu8hzK%2BLz7nkgnEwHANL63d%0ACHJn%0A)

3. Click "+ Create" and then select "iOS/iPadOS":

![](https://downloads.intercomcdn.com/i/o/lupk8zyo/2700201382/6240e257b2b498b5fa5ac1111561/11ef4f59-aba1-4d2b-ac58-9aec1dd60a4d?expires=1795540500&amp;signature=d6cf4f5d69bd035cd0efabdf6e5843ef9065d2588996aa0753c5d38b98652b06&amp;req=dicnFst%2BnIJXW%2FMW1HO4zc89y05TBnpLV2VWh%2B9zzEqLEaB1eP8IcsKuFUDj%0Ay4Vf%0A)

4. Enter Name in the **Basics** tab, then click "Next" to **Apps**. Set **Target policy to** "Selected apps." Click "+ Select custom apps":

![](https://downloads.intercomcdn.com/i/o/lupk8zyo/2700201929/2edf45cedc0bc03204f86d01a49e/4d96c12d-962b-43f6-8b3f-668e3247d4c1?expires=1795540500&amp;signature=9fb394b0e4b778794d7c35c596855cff5f21b076b78e0ba9f0997d3fbb8cb18f&amp;req=dicnFst%2BnIhdUPMW1HO4zVmMRJQRVz0NKETwku7gMst%2B1xKzG8zabwe5WeV0%0ALuud%0A)

5. Type in the bundle ID `com.anthropic.claudeforintune`. Select it so it appears under **Selected Apps** before clicking "Select":

![](https://downloads.intercomcdn.com/i/o/lupk8zyo/2700202816/3565aea2d1b9c22a5f8d105825c5/3de6d241-6259-463e-a503-a6ca9f2095e0?expires=1795540500&amp;signature=14a8d83ddf02c6a0e2796cdcd55c6f7e7fab4b5eecb9fda71a7e53d1dbbdb973&amp;req=dicnFst%2Bn4leX%2FMW1HO4zf6tYiYtzKpy12LT9vQL0W6yTrN%2BjAU4lJlppqmV%0A6Xup%0A)

6. In Apps, confirm the bundle ID now appears under **Custom apps** before clicking "Next":

![](https://downloads.intercomcdn.com/i/o/lupk8zyo/2700203780/24ed354ef0de87bf0a0c1bc129a1/46eed662-f488-48ee-a4d1-8a9a76079884?expires=1795540500&amp;signature=459a7cf64b24c0a45d44ef492d523e211c8bb0c6161ef1f4741fecef7231c217&amp;req=dicnFst%2BnoZXWfMW1HO4zQd95NCP38ja8F6Cfy2R7u%2FbE9VLlitHUm2ofmuo%0ADgj9%0A)

7. Configure the Data protection, Access requirements, and Conditional launch settings as needed.

8. In the **Assignments** tab, assign the policy to a user group that includes everyone who will use Claude for Intune—app-protection policies can only target user groups, not device groups. Make sure it also applies to unmanaged devices: don't limit it to Intune-managed devices with the device-type setting or an assignment filter, even if all your phones are company-owned. A copy of Claude for Intune installed from the App Store can count as unmanaged on an enrolled phone, so the policy skips it and the employee is signed out right after signing in. Also check that no excluded group leaves out anyone who will use the app*.*

9. Review and create.

10. The app only becomes "managed" after the user signs in with org credentials post-install (may require a restart).

11. Wait about 30 minutes for the policy to reach your employees, then have one employee sign in before you tell everyone else.

12. In the Microsoft Intune admin center, go to "Apps," then "Monitor," then "App protection status." Claude for Intune should be listed for that employee with your policy applied.

## Tell employees which app to install

Claude for Intune and the standard Claude app are separate apps. Your Intune app-protection policies apply to Claude for Intune.

Wherever your organization requires Intune protection, tell employees on managed or employee-owned iPhones and iPads to install **[Claude for Intune](https://apps.apple.com/us/app/claude-intune/id6812855318)**, not the standard Claude app.

## Before Microsoft lists Claude for Intune as a protected app

Claude for Intune doesn't yet appear in Microsoft's list of protected apps, so you can't search for it when you create an app-protection policy. Until it's listed, add it to your policy by entering its bundle ID manually:

1. Follow the steps in **[Apply an app-protection policy to Claude for Intune](#h_4ca21beece).**

2. When you select apps, choose "Select custom apps" and enter the bundle ID `com.anthropic.claudeforintune`.

After Microsoft adds Claude for Intune to its protected apps list, you'll select it from the list of public apps instead of using "Select custom apps."

## Employees are signed out right after signing in

Sign-in appears to work, then Claude for Intune returns to the sign-in screen with the message "Couldn’t sign in with Microsoft. Something went wrong."

If it happens once, have the employee try again on a stable connection. If it happens every time, the fix is in your Intune or Entra setup. Check both causes below, because fixing one can reveal the other.

Most often, no app-protection policy applies to that employee. Check that:

1. An iOS/iPadOS app-protection policy includes the custom app `com.anthropic.claudeforintune`.

2. The policy is assigned to a user group that includes the employee.

3. No excluded group or assignment filter leaves the employee out.

4. The policy applies to all device types, not only Intune-managed devices.

5. The employee has a Microsoft Intune license.

6. About 30 minutes have passed since your last change.

Less often, admin consent is missing. Follow the steps in **[Register Claude for Intune in your Entra tenant](#h_4889891bcc)** to confirm it. After granting admin consent, ask employees to delete Claude for Intune, reinstall it, and sign in again.

To tell the two apart, open the Microsoft Entra admin center and go to "Sign-in logs," then "User sign-ins (non-interactive)." Filter by the application "Claude for Intune (Public)." A failed entry for the resource "Microsoft Mobile Application Management" points to admin consent or a Conditional Access policy. If every entry succeeded, check the app-protection policy.

If it happens only on your company network or VPN, check that the network allows Microsoft Intune’s endpoints and doesn’t inspect their TLS traffic.

If employees are still signed out, contact Anthropic support with the employee’s email address, the time they tried to sign in (with time zone), and the app version. We can look up the cause. Support may refer to it by its Intune error code: 225 (no policy), 203 (consent), or 200 (no license).