Skip to main content

Unified Claude Coverage for HIPAA customers

The unified HIPAA configuration is an organization setting on Enterprise plans. It includes chat, Claude Code, and Claude Cowork on members' computers, and several cloud features, and your Business Associate Agreement (BAA) with Anthropic can cover them under one configuration. This article is for the Primary Owner, who applies the configuration, and for Owners who help prepare for it.

"HIPAA-ready" means the product is configured to support your HIPAA obligations under the BAA. Compliance remains your organization's responsibility.

Find your path

Start here:

Choose where your organization is today:

Then:


What the unified HIPAA configuration is

The unified HIPAA configuration includes:

  • Chat

  • Claude Code (local mode): Claude Code in the terminal and in the Code tab of Claude Desktop

  • Cowork (local mode): Cowork in Claude Desktop

  • Unified Claude, which combines chat and Cowork in one experience

  • Claude Code cloud sessions, such as Claude Code on the web

  • Scheduled tasks that run in the cloud

  • Remote Control

Know these points before you start:

  • Applying it doesn't turn any cloud feature on. Your BAA covers unified Claude, cloud sessions, cloud scheduled tasks, and Remote Control only after the configuration is applied and an Owner has the feature turned on.

  • It applies to your whole organization, and you can't undo it. Some settings turn off, and your earlier settings aren't restored automatically.

  • It doesn't cover every feature. Cowork in the cloud, for example, isn't included. See Check what's covered.

  • Two names sound alike. "Unified Claude" is a product experience. The "unified HIPAA configuration" is the organization setting that this article describes. You can have the configuration without turning on unified Claude.

Only the Primary Owner can apply the configuration. If Apply is grayed out and tells you to contact Anthropic Support, your organization can't apply it on its own.


Compare the configurations

An organization that has enabled HIPAA has one of these configurations. "Covered" means your BAA covers the feature once it's on, on the conditions in Check what's covered.

Feature

Chat only

Claude Code and Cowork (local mode)

Unified

Chat

✅ Covered

✅ Covered

✅ Covered

Claude Code (local mode)

⚠️ Not covered, unless you have ZDR for Claude Code

✅ Covered

✅ Covered

Cowork (local mode)

⚠️ Not covered

✅ Covered

✅ Covered

Unified Claude

❌ Not available

❌ Not available

✅ Covered

Claude Code cloud sessions

⚠️ Not covered

❌ Not available

✅ Covered

Scheduled tasks in the cloud

⚠️ Not covered

❌ Not available

✅ Covered

Remote Control

⚠️ Not covered

❌ Not available

✅ Covered

Cowork in the cloud

⚠️ Not covered

❌ Not available

❌ Not available

What changes depends on where your organization starts:

Where you start

What changes

Chat only

Most changes. Many settings turn off, and some features become unavailable.

Claude Code and Cowork (local mode)

Fewest changes. Up to four kinds of settings turn off. No feature you can use today becomes unavailable.

HIPAA not enabled

Most changes. Everything in the chat-only path, plus the limits that come with enabling HIPAA.

ZDR for Claude Code

Extra steps. Your account team helps you replace ZDR first. The chat-only changes then apply.


Move from chat only

Use this section if your organization has enabled HIPAA but hasn't applied a HIPAA configuration to Claude Code and Cowork. You move in one step. These changes affect chat too, where chat uses the same setting.

What turns off

An Owner can turn these back on. Turning a feature on doesn't change whether your BAA covers it. Pages are in Organization settings.

What turns off

Where an Owner turns it back on

Connectors whose terms no Owner has accepted. Their tool permissions change to Blocked

Connectors, one connector at a time. Accept the terms, then set tool permissions again

The built-in GitHub integration, even if an Owner accepted its terms

Connectors

Desktop extensions whose terms no Owner has accepted. They're removed from the allowlist

Connectors > Desktop extension allowlist. Add each one again

"Always allow" for connector tools that make changes, in Cowork, unified Claude, and cloud sessions

Capabilities > Tool approvals

Network egress, unless an Owner accepted its terms. Your domain list is kept

Capabilities > Code execution

Code execution and file creation

Capabilities > Code execution

Cowork (local mode)

Cowork

"Automatically approve" mode

Capabilities > Tool approvals

The Code tab in Claude Desktop

Claude Code > Desktop

Dynamic workflows

Capabilities > Dynamic workflows

Skills, skill creation, and skill sharing

Plugins & skills > Policy

Plugins that your organization distributes

Plugins. Distribute each one again

Claude in Chrome

Claude in Chrome

Inference hooks. Requests aren't inspected while hooks are off

Data and privacy > Inference hooks. Turn on hooks, then Enforce verdicts

Artifacts, including existing ones. They aren't deleted

Artifacts. Accept the notice again

Ask your org and interactive content

Capabilities > Data sources

Connectors in artifacts

Capabilities > Visuals

Claude for Microsoft 365: "Let Claude work across apps"

Office Agents

Claude Design and Claude Science

Each product's own page

Cloud session sharing and Computer access

Sharing: Data and privacy > Sharing

Computer access: Capabilities > Remote sessions

Members also need to approve their local scheduled tasks again.

Cloud features that are already on: Cloud sessions, Remote Control, and cloud scheduled tasks stay on only if they were already on and available to your members. If one was off, or never set, it's off after you apply. Remote Control stays on only if cloud sessions do. Unified Claude starts off.

What becomes unavailable

No setting turns these on after you apply:

  • Cowork in the cloud, and Dispatch

  • Claude Code Review, Claude Security, and Claude Tag

  • Self-hosted environments and MCP tunnels, including existing tunnels

  • Web fetch in Claude Code. Web fetch in Cowork is already unavailable

  • The built-in browser, and "Skip all approvals" mode

  • Claude Code usage and GitHub analytics, and Channels

  • The plugin directory, team memory, and memory sync in Claude Code, and export of Cowork and local sessions

Chat, Projects in chat, web search, and Research keep working. Claude Code in the terminal stays available, with the limits above.

Do these first

  1. Record which settings are on, and each connector's tool permissions.

  2. In GitHub, remove any required Claude Code Review check. Otherwise, pull requests that need it can't merge.

  3. Plan how to replace MCP tunnels, and who turns inference hooks back on right away.

  4. Ask members to save work from Cowork in the cloud. They can't open it after you apply.

  5. Ask members to back up local work. Their computers can permanently delete Code tab sessions, Cowork (local mode) tasks, and Claude Code transcripts and prompt history that have been idle for 30 days, or for the cleanup period you set. This can start within minutes of the app next opening.

  6. Ask your IT team to update Claude Code and Claude Desktop and prepare members' computers. Older versions stop working. See Set up Claude Code (local mode) for a HIPAA-ready organization.


Move from Claude Code and Cowork (local mode)

Use this section if your organization already has the HIPAA configuration for Claude Code (local mode) and Cowork (local mode). You keep that coverage, and no feature you can use today becomes unavailable.

What turns off

Only these settings turn off, and only if they're on today. An Owner can turn them back on in Organization settings. If none of them is on, nothing you use today turns off.

What turns off

Where an Owner turns it back on

Network egress, unless an Owner accepted its terms. Your domain list is kept

Capabilities > Code execution

The built-in GitHub integration, even if an Owner accepted its terms

Connectors

"Always allow" for connector tools that make changes

Capabilities > Tool approvals

Connectors whose terms no Owner has accepted. Their tool permissions change to Blocked

Connectors, one connector at a time. Accept the terms, then set tool permissions again

What stays the same

  • Cowork (local mode), the Code tab, code execution, Skills, and Claude in Chrome stay as you've set them.

  • Features that are unavailable today stay unavailable, except the four newly covered features: unified Claude, cloud sessions, cloud scheduled tasks, and Remote Control. They start off until an Owner turns them on.

  • The move itself doesn't delete local work. The cleanup that already runs on members' computers continues.

Do these first

  1. Record which of the four settings above are on, and each connector's tool permissions.

  2. Review your own network policy before you turn network egress or GitHub back on. Both can open an outbound path from cloud sessions.

  3. Tell members what will turn off, and when.

  4. Read the local Cowork note in Turn features on before you turn on unified Claude.


Enable HIPAA for the first time

Use this section if your organization hasn't enabled HIPAA. When the Primary Owner enables HIPAA, the unified HIPAA configuration is applied in the same step. For eligibility and steps, see HIPAA-ready Enterprise plans.

Everything in Move from chat only applies, with these differences:

  • Connectors and extensions: All connectors, built-in integrations, and desktop extensions turn off, and some default connectors are removed. Network egress also turns off.

  • Cloud features: Cloud sessions, Remote Control, and cloud scheduled tasks turn off, even if they were on. Only unified Claude can stay on, with code execution, if members could already use it.

  • Also unavailable: Computer use, feedback, ratings and surveys, sharing chats outside your organization, and some other features.

Enabling HIPAA can't be undone from organization settings. Before you enable it, download and review the BAA and the Implementation Guide, and follow the steps in Do these first.


Move from zero data retention (ZDR) for Claude Code

Use this section if your organization has ZDR for Claude Code. If you want to keep your existing access through ZDR, don't apply the configuration. With ZDR, your BAA covers Claude Code (local mode) through ZDR. It doesn't cover Cowork, unified Claude, cloud sessions, cloud scheduled tasks, or Remote Control.

The configuration is meant to replace ZDR for Claude Code, but applying it doesn't remove ZDR. Contact your Anthropic account team before you change anything. They'll help you switch.

When you switch:


Check what's covered

These tables apply after the unified HIPAA configuration is applied. Process protected health information (PHI) only with features marked ✅. The Implementation Guide for HIPAA Entities on the Anthropic Trust Center is the authoritative list. For more detail, see Business Associate Agreements (BAA) for Commercial Customers.

✅ Covered

Coverage depends on the version of your BAA. Chat and Cowork (local mode) need a BAA accepted after December 2, 2025.

Feature

Covered when

Chat, including voice, web search, and Research

HIPAA is enabled

Projects in chat

Used in chat

Artifacts in chat

Only legacy artifacts created in a chat. New artifacts aren't covered

File creation and code execution

An Owner has it on. Network access and external websites aren't covered

Claude Code in the terminal

Members sign in with their Claude Enterprise account, and Claude Code connects directly to Anthropic

Claude Code in the Code tab (local sessions)

An Owner has Desktop on

Cowork (local mode)

An Owner has Cowork on

Unified Claude

An Owner has Chat and Cowork unified on

Claude Code cloud sessions

An Owner has cloud sessions on

Scheduled tasks in the cloud

An Owner has them on, after unified Claude

Remote Control

An Owner has it on

Skills

An Owner has Skills on. Only storage of skill files is covered, not actions that skills drive. Don't put PHI in skill names

Inference hooks

An Owner has set them up. The endpoint that receives requests isn't covered

Compliance API

Covered for chat, local session, and cloud session records

⚠️ Available but not covered

Keep PHI out of these features, even after an Owner turns them on:

  • Connectors and MCP servers, including the GitHub integration, and Ask your org. An Owner must accept the terms for each connector managed in organization settings before members can use it. Accepting the terms doesn't add BAA coverage.

  • Plugins, desktop extensions, and Claude in Chrome

  • Network access from code execution or cloud sessions, and external websites

  • New artifacts, Claude for Microsoft 365, Claude Design, and Claude Science

  • Claude Code extensions for VS Code and JetBrains

  • Claude Code through a cloud provider, LLM gateway, or custom base URL

  • Claude Code with a Claude Console API key, unless that Console organization has ZDR

  • Computer access

  • Any other beta or research preview feature that isn't marked ✅ above

❌ Not available

No setting turns these on:

  • Web fetch, including in cloud sessions

  • Cowork in the cloud, and Dispatch

  • Claude Tag, Claude Code Review, and Claude Security

  • Self-hosted environments and MCP tunnels

  • Computer use, the built-in browser, and "Skip all approvals" mode

  • The new version of projects (beta). Classic projects in chat stay covered

  • The plugin directory, Channels, and Claude Code usage analytics

  • Sharing artifacts outside your organization, session export, and feedback


Apply the configuration

Use these steps if you're moving from chat only or from Claude Code and Cowork (local mode). You must be the Primary Owner and have a verified email address. Choose a quiet time, and keep an Owner available afterward to turn features back on.

Warning: Settings start turning off as soon as you confirm. You can't undo this, and earlier settings aren't restored automatically.

  1. Sign in to Claude as the Primary Owner and go to Organization settings > Data and privacy.

  2. Find Unified HIPAA configuration and select Apply unified HIPAA configuration.

  3. Review what changes. Download the Implementation Guide, and the BAA if your organization has none on file. Have your legal and compliance teams review both.

  4. Select Apply unified HIPAA configuration. This accepts Anthropic's updated BAA.

  5. Check which features are on. Wait one hour before you turn on any cloud feature.

Sessions and scheduled runs that started before, or just after, you apply aren't stopped. They can keep their earlier network access.

If the button is grayed out, check that you're the Primary Owner and that your email address is verified. If it's still grayed out, follow the message next to it, or contact your account team if you have one.


Turn features on

Turn on only what your policies allow. To restore a setting that turned off, use the table for your path. For new cloud features, wait one hour after you apply, then use this order. If you use custom roles, also check that each role includes the feature.

  1. Unified Claude: Go to Organization settings > Capabilities. Make sure chat and code execution are on, then turn on Chat and Cowork unified.

  2. Cloud sessions and Remote Control: Go to Organization settings > Claude Code. Turn on cloud sessions before Remote Control.

  3. Scheduled tasks: Go to Organization settings > Capabilities > Remote sessions. Turn on unified Claude first, or cloud tasks created in chat or Cowork fail. Existing Claude Code routines start running again by themselves when you turn scheduled tasks on, so review them first. Some organizations see Routines instead of Scheduled tasks.

  4. Network access and GitHub: Review your own network policy first. Both can open an outbound path from cloud sessions, and your BAA doesn't cover data that leaves through them.

Important: After unified Claude is on for a member, their new tasks run in the cloud, and they can't start a new Cowork (local mode) task. To keep some members on Cowork (local mode), give them a custom role without unified Claude.


Confirm the configuration and manage data

Confirm it's applied

Keep PHI out of newly covered features until all the checks that apply pass:

  • Organization settings: Data and privacy shows that the unified HIPAA configuration is applied. If your organization was already on Claude Code and Cowork (local mode), an older HIPAA label doesn't confirm the move.

  • Cloud features: At least one hour has passed, and an Owner has turned on the feature you plan to use.

  • Claude Code (local mode): After a restart, /status lists HIPAA on the Organization configuration line.

  • Claude Desktop: After a restart, the title bar shows a HIPAA configured label. On a Mac, open the sidebar to see it.

The Claude Code and Claude Desktop checks confirm local coverage only. They don't confirm that the unified HIPAA configuration is applied.

Manage local data

Claude Code (local mode) and Cowork (local mode) store session data on members' computers. Securing and deleting that data is your organization's responsibility. Automatic cleanup runs only when a member opens the app. Keep full-disk encryption on, and wipe a computer when a member leaves.

Monitor sessions

  • Compliance API: Reads chat activity, and local Claude Code and Cowork sessions for up to 30 days, or for your retention period if it's shorter. It must be on for your organization. Claude Code sessions aren't captured while you have ZDR for Claude Code. The Compliance API also reads cloud sessions.

  • Audit logs: Record administrative changes, such as applying the configuration. They don't include session content.

  • OpenTelemetry: Sends local Claude Code and Cowork events to your own tools. Exported data isn't covered. By default, Cowork events include prompts, responses, and tool inputs, which may contain PHI. Your IT team can turn this content off on each computer.


Get help

For questions about your BAA, the Implementation Guide, or the configuration, contact your Anthropic account team. If you don't have one, contact our support team. Don't include PHI in a support request.

Did this answer your question?