Skip to main content

Move from standalone Claude Design to Claude

Claude Design now lives in Claude. The standalone Claude Design site (claude.ai/design) will close on December 14, 2026, and you can still access it until that date. This article explains what's changing and when, how to move your work, and what happens to it.

Claude Design is available on Free, Pro, Max, Ultra, Team, and Enterprise plans.

What's changing and when

You can keep using the standalone version until it closes on December 14, 2026. Move or download your projects before then.

When you start a new design, design system, or slide deck in Claude, it's created as an artifact.

What happens to your work

When you move a design system, the original stays in the standalone version. Your chats and comments can't move to Claude, so they stay in the standalone version and are deleted some time after it closes.

Important: Design systems that have already moved are read-only for everyone in the standalone version. If you've kept editing one there, those changes didn't move, so make them again in Claude.

What you need to do

  • Move your design systems now.

  • On Team and Enterprise plans, ask your organization's owner to set a default design system to get the most out of artifacts.

  • Move the projects you want to keep. See What happens to your projects.

  • If you're a Team or Enterprise owner, check that artifacts and design systems are turned on. On Enterprise plans, design systems are off by default.


Move your design systems

Note: Design systems move the same way as projects. Each design system's owner can move it, or an owner of your organization can move everything at once. With the HIPAA-ready configuration, design systems move only when an Owner or Primary Owner uses "Move everything." See What happens to your projects.

  • Each design system keeps its owner and the people it's shared with. If the owner has left your organization, the Primary Owner becomes its owner.

  • Empty design systems aren't moved, and neither are ones made from a built-in starter theme, even if you've edited them.

Important: If Organization-wide sharing is on, most published design systems that aren't private are shared with everyone in your organization. They also appear in each person's design system menu. On individual plans, nothing is shared.

If the setting is off during the move, what moves arrives shared only with its owner and the people added by name. Turning the setting on later doesn't share it.

To keep one design system from being shared with everyone, turn off "Published" in the standalone version before the design system moves. Once it moves, the design system is shared only with its owner and the people added to it by name. Turning off "Published" after the move doesn't change anything in Claude. Keep your organization's default design system published.

If a design system moved while the setting was on, it stays shared after you turn the setting off. It stays shared until someone who manages it stops sharing it.

If a design system isn't shared with everyone after the move, an Owner or Primary Owner can share it. If that Owner didn't create the design system, its creator must first invite them in the Share dialog at the highest access level.

After the move

Your moved design systems appear in the design system menu when you make designs and slide decks in Claude. To see them all, choose "View design systems" from the Claude Design menu on the Artifacts page (called Library for some accounts).

Owners can set your organization's default design system here. Open a design system's menu and choose "Set as default." Click a design system's name to open it.

A moved design system keeps its files as they were, and Claude can use it right away. Its page shows only the overview and files. Pages in the design system show as code instead of running.

People who can edit it see "Finish setting up," which asks Claude to reorganize the files so you can preview and edit sections.

Important: You can't undo "Finish setting up," and your own navigation or interactive pages may not come back as they were. Download a copy from the standalone version first.

If a design system can't move

The results of the move list the design system with a short reason.

Anyone who can edit the design system can fix problems with its files or size. If you can't edit it, ask its owner.

If you can't open a design system, it shows as "Private," with no name or owner. This applies to Owners too. Ask the people in your organization to check their own design systems.

"View last move" in the Claude Design menu shows the most recent organization-wide move, however long ago it ran. A reason listed there may be out of date.

To fix a design system:

  1. Open the design system in the standalone version.

  2. Click "Check" on the Check whether this design system can move to Claude card.

  3. Fix the files the check lists, using the table below.

  4. Click "Check again" until it says "Nothing found in the way."

  5. Move the design system the same way you move a project. See What happens to your projects.

What the check says

What to do

Too large for an artifact

Shrink or remove them

With a name an artifact can't use

Rename them

A kind an artifact can't hold

Convert or remove them

Can't go in a design system artifact

Remove them

Can't be opened

Save them again, or remove them

With characters that can't be read

Fix or remove them

Contents missing

Remove them

If the whole design system is too large, the card says "It's too large. Make it smaller." instead of listing files. Remove files you don't need, then check again.

Note: The uploads folder often contains duplicate files, so it's an easy place to start trimming down a design system.

Some reasons need an Owner of your organization to fix them. For example, Design systems is off for your organization, or the design system owner's role doesn't include design systems. Once they're fixed, move the design system again.

Sometimes the card says "Can't move this design system" without saying why. If this happens, click "Download design system" to keep a copy of its files. You can click "Check again" later, and if it still can't move, let us know. See Get help.

If a design system has already moved

A later move doesn't update a design system that has already moved. Moving many projects at once, including with "Move everything," skips it, even after its artifact is deleted.

Important: Deleting a moved design system's artifact in Claude removes its link, version history, comments, and any changes or sharing made in Claude. Don't delete the artifact in any of these cases. If you do, the design system can't be moved again.

  • The design system's owner has left your organization.

  • Someone other than the owner would do it. An admin or the Primary Owner can delete the artifact but can't move the design system.

  • Artifacts, Design systems, or Claude Design is off for your organization or for the owner's role, or a payment is past due.

  • You're on the Free plan.

  • Your organization has the HIPAA-ready configuration.

If you're not sure, contact us before you delete anything.

What happens to your projects

Until they're moved, your projects stay in the standalone version and keep working until it closes. The Artifacts page in Claude also lists up to 300 of your most recent ones, and they open in the standalone version.

When you move a project to Claude, it becomes an artifact.

  • On Team and Enterprise plans, artifacts also need to be on for your organization. On Enterprise plans with custom roles, your role needs them too.

  • Organizations with customer-managed encryption keys (CMEK) can move individual projects, lists of projects, design systems, or everything at once. Standalone Claude Design doesn't support CMEK, and its data might not be encrypted under your key. Once a project moves to Claude, CMEK applies to it the same way it applies to artifacts you create in Claude.

  • Organizations with the HIPAA-ready configuration can move projects once an owner turns on Artifacts and Design. Moved projects and design systems aren't covered under your Business Associate Agreement (BAA), so keep protected health information (PHI) out of them. See For Team and Enterprise owners.

  • Organizations with zero data retention (ZDR) for Claude Code can move projects once an owner turns on artifacts. ZDR doesn’t cover artifacts. If artifacts stay off there, download your projects before the standalone version closes.

To move a project:

  1. Open the project in the standalone version at claude.ai/design. Only the project's owner can move it.

  2. Start the review from the pop-up or from the banner at the top of the project.

  3. Read the review. It lists what moves, anything that will work differently, and what stays behind. You can also download a copy as a .zip file. Then confirm the move.

  4. Keep the tab open until the move finishes.

  5. Open the project in Claude. It's now an artifact on the Artifacts page.

After the move, the copy in the standalone version is read-only for everyone, and this can't be undone. Your chats and comments stay in that copy, where you can read them until the standalone version closes. Most sharing carries over.

To move several projects at once:

  1. Open the Artifacts page in Claude on the web. If you belong to more than one Claude organization, make sure the right one is selected first.

  2. Click "Move" in the Claude Design lives here now banner, or "Move your projects" above your list.

  3. If you see neither, open the Claude Design menu and choose "Move from standalone…" or "Move." To open the menu, click the "…" button on the Design tile. If there's no Design tile, click the "…" button at the top right of the page.

Most people get a list of their own projects, templates, and design systems to choose from.

On Team and Enterprise plans, Owners and the Primary Owner see three choices:

  • "Choose projects" and "Move all your projects" cover only what you own.

  • "Move everything" covers your whole organization's projects, templates, and design systems. If a move of everything has already run and some items were left behind, the option reads "Move what's left."

If you don't see "Move everything," check that you're an Owner or the Primary Owner, and that Claude Design and Artifacts are both turned on in Organization settings. Only an Owner or the Primary Owner can start it, not an Admin.

Most projects keep their owner, and private projects stay private. If a project's owner has left your organization, it goes to an owner of your organization, usually the Primary Owner, and Claude shows that person a list called "Projects moved to you." Anything that can't move stays in the standalone version, and the results say why. Before December 14, 2026, download anything that can't move. As with any move, the standalone copies of moved projects become read-only for everyone.

Important: If your organization has a retention period that covers artifacts, a project or design system that moves, or has already moved, to Claude can be permanently deleted if nobody opens it for that period. The period starts on the day of the move and restarts when someone opens or edits the artifact. Learn more in Configure custom data retention controls for Enterprise plans.

Before you delete a moved project

If you delete a moved project's artifact in Claude, links to it stop working. Anything that existed only in the artifact is lost, including changes, comments, and sharing set in Claude.

If someone else owns the artifact, such as your Primary Owner when the project's owner has left, deleting it means the project can't be moved again. Only the read-only copy in the standalone version and its download are left.

Moving several projects at once, including with "Move everything," skips a project that has already moved, even after its artifact is deleted.

If a project can't move

Most projects move whole. If something is in the way, that project doesn't move, and nothing in it changes. When you move one project, the review says why. When you move several, the results say why. Templates follow the same steps.

If some files can't move

The review says how many files can't move. To see each file and the reason, open "Stays here." If you started the move from the Artifacts page in Claude, open "Left out" instead.

Then choose one:

  • Fix the files first. Click "Cancel," fix the files in the standalone version, then start the review again. Fixing files requires a paid plan.

  • Move without them. Click the button with the file count, such as "Move without 3 files." Everything else in the project moves.

Important: Files you leave behind can't be moved later. They stay in the read-only copy in the standalone version and are deleted some time after it closes. They're included when you download the project as a .zip file. If you need them, download the project from the standalone version before it closes. To see which files were left out, open the moved project in Claude and look under "Left out" in its "Move report." See What happens to my originals after the standalone version closes?

Before you fix files, download the project so you keep a copy of anything you remove. Then use this table:

Reason

What to do

Too large for an artifact

Shrink or remove them. The list shows each file's size and the limit.

With a name an artifact can't use

Rename them

A kind an artifact can't hold

Convert or remove them

Can't be opened

Save them again, or remove them

With characters that can't be read

Fix or remove them

Can't go in an artifact

Remove them

A file can be up to 32 MB. If a file and a folder have the same name, rename or delete the file. The project can't move until you do. If a project is too large, the list can show files in your uploads folder marked "Duplicate." Each is an exact copy of another file that moves, so you can move without it.

If the project can't move even without those files, the banner at the top of the project says "This project can't move yet." To fix it:

  1. Click "See what's in the way."

  2. Fix what's listed.

  3. Click "Check again."

If you're moving several projects

Projects with files in the way stay in the standalone version, and the rest move. The results list them under Can move without some files.

  • To keep those files, open each project in the standalone version and fix the files first.

  • To move without those files, check which projects are selected, then click "Move without those files."

If you've closed the results, look for the notice about projects that didn't move. You'll find it on the Artifacts page in Claude and on the home page of the standalone version, with a button such as "Review 3 projects."

After "Move everything," an Owner or the Primary Owner can move everyone's projects without those files. Use this last.

Important: This leaves those files out for good, including in private projects. The projects' owners aren't asked and don't get a message. They may want to fix their files first, so tell them first.

  1. After people fix their files, click "Move what's left" in the banner or in the Claude Design menu on the Artifacts page, and let that move finish.

  2. In the results, open "Can't move in full yet."

  3. Click "Move without those files."

If the reason isn't a file

The review or the results say what's wrong and what to do next. For example:

  • Artifacts, Design, or Design systems are off for your organization, or your role doesn't include them. Ask an owner of your organization. See For Team and Enterprise owners.

  • The whole project is too large: it has more than about 4000 files or 1 GB. Download a copy, remove files you don't need, then start the move again.

  • You've reached a limit on artifacts in Claude. Deleting artifacts you don't need may make room, but everything in them is lost. Then start the move again.

  • Billing for your account or organization needs attention. On Pro or Max plans, fix your billing, then start the move again. On Team or Enterprise plans, ask an owner of your organization.

  • Another move may already be running. Wait for it to finish. Then check whether the project is already in Claude before you start again.

  • Nothing has been made in the project yet. Empty projects don't move.

If there's nothing you can fix, click "Download project" to keep a copy of its files. Then let us know. See Get help.

What isn't carried over

These stay in the standalone version and are deleted some time after it closes, per our data retention practices:

  • Your chats with Claude

  • Comments on your projects and design systems

Pages you published with "Publish as artifact" are artifacts in Claude, so closing the standalone version doesn't affect their links. Temporary public links expire on their own in about an hour.

Important: Downloads don't include your chats or comments. Save anything you need from them before the standalone version closes.

What works differently after a move

Your files come with a moved project, but some things work differently in Claude:

  • Toolbar: A moved project opens one page at a time, with no canvas. It has no drawing or insert tools. The bar at the bottom has only Comment and Ask Claude. Pages, Export, and Properties are at the top. For the full canvas and its tools, convert the page as described below.

  • Editing by hand: Pages built in React or plain HTML open and run. You can't edit them by hand in the Properties or Code panel. If you can edit the project, open the page and click "Convert to Artboards." Some pages show "Convert to Slides" or "Convert to Doc" instead. If there's no button, ask Claude in a chat to rebuild the page as a new design. Either way, Claude makes a new artifact and leaves the page as it is. Behavior such as sorting may not carry over, so try one page first. The button works best on a computer, using Chrome, Edge, or Claude Desktop. This counts toward your usage limits.

  • Presenting: A moved slide deck has a play icon at the top right that presents it full screen in a computer's browser. There's no presenter view. Other moved pages have no full-screen mode.

  • Links: Click links right on the page. There's no Play mode. Links pause while Properties or comments are open. These links don't open:

    • Links to files that aren't pages, like Excel or PDF

    • Some links that jump to a spot on the same page

  • Pages and files: Pages in folders and other files are under All project files in the Pages menu. A project with no page opens on a blank page, and its files are there too. To delete a page, open the Pages menu, click "…" next to the page, and choose "Delete." This can't be undone.

  • Your templates: A moved template arrives like any other project and isn't listed as a template. To start from it, duplicate it.

  • Local folders: You can't attach a local folder on the web. Use Claude for Mac, Claude for Windows, or Claude Code instead.

  • Videos from other websites: Videos embedded with the Google Drive, Vimeo, or Loom player can play on the page for people signed in to Claude who can open the video. Other embedded content, such as YouTube videos or Google Slides, doesn't. In most cases, a link shows in its place and opens it in a new tab. With the HIPAA-ready configuration, videos from other websites, including YouTube, don't play on the page. Videos uploaded to the project aren't affected. Pictures linked from other websites don't show, so add them to the project. Video files up to 32 MB move with the project.

  • Exports: To export every page in one file, choose "All pages (.pdf)" or "All pages (.png)" in the Export menu. Keep the tab on screen until it finishes. HTML exports include only the page you have open. To get every file, choose "Entire project (.zip)."

  • Video export: On an animation page, click the download icon and choose "Video (.mp4)." The export pauses while the tab is in the background. If your browser can't export video, try Chrome on a computer.

  • Project rules: A project's CLAUDE.md file moves with the project, but Claude doesn't follow it automatically. Tell Claude the rules in the chat, or ask it to read the file.

  • Changes on several pages: If your project has several pages, name the page you want Claude to change. If pages share a style or script file, a change to that file shows on all of them.

Claude Code and the MCP server

After the standalone version closes on December 14, 2026, you can't read or change its projects through any of these:

  • Its MCP server

  • A /design-login sign-in

  • /design-sync

/design-sync can publish your design system to Claude instead. It needs Claude Code version 2.1.329 or later, running on your own computer.

The close doesn't affect using /design in Claude Code to create new designs as artifacts in Claude.


For Team and Enterprise owners

Claude Design in Claude depends on artifacts. If artifacts are off for your organization, people can't create designs in Claude or move anything, and they won't see the "Claude Design lives here now" banner.

To check your settings, navigate to Organization settings > Artifacts:

Setting

What it's for

Default

Artifacts

Everything below depends on it

On

Design systems, under Templates

Moving design systems and creating new ones

On for Team plans, off for Enterprise plans

Design and Slides, under Templates

Creating new designs and slide decks in Claude

On

Organization-wide sharing

Sharing moved work with everyone in your organization

On

On Enterprise plans with custom roles, each role also needs these permissions, which the role editor lists under Artifacts. This lets you turn on artifacts for just the people who use Claude Design. A design system can't move if its owner's role doesn't include design systems.

While Design systems is off, design systems don't move. "Move everything" still moves projects and templates.

After an Owner turns on Design systems, go to the Artifacts page. Click "Move what's left" in the banner, or choose it from the Claude Design menu.

While the Design systems setting is off, no one can pick a design system for new decks, designs, or chats, and no default applies. Nothing is deleted, and existing design systems still open from their links. If your organization uses the HIPAA-ready configuration, existing design systems don't open until the setting is turned back on. Custom roles control who can create and move design systems. Custom roles don't hide design systems that are shared with everyone in your organization.

If your organization's default design system moves and is shared with everyone, it also becomes the default in Claude. This doesn't apply if you've already set a default there.

Organizations with zero data retention (ZDR) for Claude Code can move projects once an owner turns on artifacts, which are off until then. ZDR doesn’t cover artifacts, so moved projects are kept until deleted unless your organization has a retention period that covers artifacts. If you leave artifacts off, people can download their projects before the standalone version closes. See Can I download all my projects?

Organizations with the HIPAA-ready configuration can move projects once an owner turns on Artifacts and Design. Projects arrive private to their owner, and design systems move only when an owner also turns on Design systems and moves everything. For these organizations, this replaces what the rest of this article says about sharing and about who can move design systems. An owner can turn on Claude Docs, Slides, Design, Dashboards, and Motion in Organization settings > Artifacts after accepting the terms. These artifact types, moved projects and design systems, and standalone Claude Design aren't covered under your BAA, so keep PHI out of them.

If the standalone version of Claude Design is off, an Owner turns it on in Organization settings > Claude Design. While it's off, no one can move or download projects. If your organization uses custom roles, each person's role also needs Claude Design [standalone].

Before you click "Move everything"

A move can't be undone. Check these first:

  • Roles: On Enterprise plans with custom roles, each project owner's role needs Artifacts. If they own a design system, their role also needs Design systems. With the HIPAA-ready configuration, each project owner's role needs Design too. If a role is missing something, that person's projects and design systems stay in the standalone version until the role is fixed.

  • Design systems: Turn on Design systems if you want design systems to move.

  • Sharing: Review Organization-wide sharing. If it's off when the move runs, work arrives shared only with its owner and the people added by name. If it's on, a published design system that isn't private can arrive shared with everyone. To review these first, open the Design systems tab in the standalone version in list view and check the Published column.

  • Your organization: Tell people before you start. Their standalone copies become read-only, including private ones. While the move runs, they can't move several projects at once.

After you fix roles or files, click "Move what's left" in the banner or in the Claude Design menu on the Artifacts page. It skips anything that's already moved. If someone rebuilt a project by hand in Claude, the original still moves as a separate artifact, and the rebuilt one doesn't change.

If someone's role loses Artifacts after the move, nothing is deleted. They can still open their projects from a link, export them, and delete them. They can't edit them, change sharing, or use Claude on them until their role has Artifacts again.


Frequently asked questions

Why is a project read-only in the standalone version?

It has most likely moved to Claude. If so, the banner at the top of the project says it moved. Its owner may have moved it, or someone may have moved it with other projects, for example with "Move everything." After a move, the copy in the standalone version is read-only for everyone, and work continues in Claude.

To keep working, click "Open in Claude" in the banner:

  • If Claude says "This artifact is private," click "Request access." If there's no "Request access" button, ask an admin in your organization.

  • If the banner names someone to ask, ask that person to share the artifact with you.

If there's no banner, you may only have view access, or your individual plan may have ended. If your plan has ended, you can still move your own projects to Claude, download them, or delete them. To download them, see Can I download all my projects?

In the read-only copy, you can still:

  • Read its chats and comments. Open the project from the home page of the standalone version. A link to the project usually opens the artifact in Claude instead.

  • Download its files. Click "Export," or click "Share" if you own the project and it's still shared. Then choose "Project HTML." For a slide deck, it's under "More formats." You get a .zip file with every file in the project, including any that didn't move.

If you own the project, you can also:

  • Change sharing (Team and Enterprise plans). Use "Share" to remove people, lower their access, or turn off its link. This isn't available for design systems. To add someone, share the artifact in Claude.

  • Delete the copy. This also deletes everyone's chats and comments in it and any files that didn't move. It can't be undone, and you can't move the project to Claude again later. The artifact in Claude isn't affected.

Nobody can edit the copy, chat with Claude in it, upload files, add comments, or duplicate it.

Everything you can still do in the copy keeps working until the standalone version closes. See What happens to my originals after the standalone version closes?

What happens to my originals after the standalone version closes?

Your originals stay in the standalone version until it closes on December 14, 2026, and moved ones are read-only. Anything left there is deleted some time after it closes, per our data retention practices, so move or download what you want to keep before December 14.

What if the owner of a design system or project has left my organization?

When it moves to Claude, your organization's Primary Owner becomes its owner.

What if a project's owner is away, such as on leave?

Only the owner can move the original project on its own, and it can't be given to someone else. If you can open the project in the standalone version, you can move a copy instead. Open the menu next to the project's name, choose "Duplicate project," and then move your copy. You own the copy, so share it again in Claude. Make the copy before the original moves, because a moved project can't be duplicated in the standalone version.

"Move everything" also moves the original. It stays with its owner as long as they're still a member of your organization and their role includes Artifacts. If they were removed by mistake, add them back with the same email before the move. If they've left your organization, the project usually goes to the Primary Owner.

Can an owner of my organization see everyone's projects and who owns them?

Not in the standalone version or the move results. In the results of a move, work you can't open shows as "Private," and project rows don't name an owner.

"Move everything" still moves private work. But downloads don't include other people's private projects. To reach everyone, ask people in your organization to check their own projects in the standalone version before December 14, 2026.

Why can't I open the standalone version before December 14?

The standalone version may be off for your organization or missing from your role. This can happen after your organization upgrades from a Team plan to an Enterprise plan. An Owner can turn it on in Organization settings > Claude Design. If your organization uses custom roles, the Owner also adds Claude Design [standalone] to your role. While it's off, you can't move or download your projects.

Can I download all my projects?

To download every project you own, click "Download" on the home page of the standalone version, then click "Download everything." The download includes your files but not your chats or comments. With the HIPAA-ready configuration, download projects one at a time instead:

  1. Open the project in the standalone version.

  2. Click "Share" (or "Export," if the project has already moved), then choose "Project HTML." For a slide deck, it's under "More formats."

  3. Keep "Project archive" selected and click "Export."

You get a .zip file with every file in the project. It's free and doesn't count toward your usage limits.

Get help

If something didn't come over right, your original is still in the standalone version. Please let us know if your design system can't move and there's no way for you to fix it. Learn more about how to get support.

Did this answer your question?