Skip to main content

Claude Haiku 4.5 was removed from the model selector

On October 29, 2026, we removed Claude Haiku 4.5 from the model selector in chat, Claude Cowork, and Claude Design on the Free, Pro, and Max plans, including in Claude Desktop and Claude Mobile. Claude Haiku 5.5 replaced it. This article explains what changed, where Haiku 4.5 is still available, and what happened to your existing chats.

What changed and when

We announced this change on October 15, 2026. As of October 29, 2026, you can no longer select Haiku 4.5 under “More models” in the model selector. If it was your selected model, Claude switched you to Haiku 5.5.

Where Haiku 4.5 is still available

This change didn't affect Haiku 4.5 in:

  • Claude Code

  • Team and Enterprise plans

  • Claude Platform (API)

What happened to your existing chats

Your Haiku 4.5 chats are still in your account, and nothing was deleted. When you continue one after October 29, Claude responds using Haiku 5.5. You can switch to a different model at any time.

To keep a copy of your chats, you can export your data at any time. Learn more about exporting your Claude data.

Switch models in a chat

You can change the model at any point in a chat. The change applies starting with Claude’s next response.

  1. Click the model name next to the send button.

  2. Choose a model, or click “More models” to see additional options.

Did this answer your question?