The new unified Claude experience brings chat and Cowork together on web, desktop, and mobile. Members no longer choose between chat and Cowork before they start. Every conversation starts as a chat, and when a task needs to run code or work with files, Claude continues the same conversation in an isolated cloud sandbox managed by Anthropic, then returns the finished work for review.
This article explains how admins turn on the new unified Claude experience, which settings apply to it, and how it fits your security, compliance, and data retention setup.
The new unified Claude experience is available on Enterprise plans, where it appears in admin settings as Chat and Cowork unified. It's off by default in existing organizations and turns on by default on November 16, 2026.
How the new unified Claude experience works
One conversation, two modes. The new unified Claude experience starts as a chat and moves into a Cowork cloud session when a task needs agentic work. Members aren't asked to switch modes.
Longer tasks run in an isolated cloud environment. Each conversation that needs one gets its own virtual machine, managed by Anthropic. After a few minutes idle, the virtual machine is stopped and its disk is saved as an encrypted snapshot. The sandbox environment expires 30 days after it was created.
The conversation stays on record. Chat history, sharing, export, the Compliance API, and your data retention setting all work from the conversation.
Work moves across devices. Members can start a task on the desktop app and pick it up on web or mobile.
Local access stays optional. Through the Claude desktop app, members can link their computers so Claude can work with local folders, local MCP servers, and applications. Your Computer access and device policies govern this.
Before you begin
The new unified Claude experience requires two capabilities to be on for your organization:
Chat, since chat is where every conversation starts.
Cloud code execution and file creation, since agentic work runs remotely.
It doesn't require Cowork or Cowork in the cloud to be on. It is meant to replace both over time.
If members have earlier Cowork tasks that ran on their computers, keep Cowork on for their roles and your organization while they still need those tasks. These tasks don't need Cowork in the cloud. When Cowork is off for a member's role or your organization, those tasks open read-only, and scheduled tasks on that member's computer stop. Before you turn Cowork off, ask members to type /export in each task they want to keep. This saves the task's transcript as a zip file for reference only. It can't be reopened as a task.
Earlier cloud tasks don't need Cowork or Cowork in the cloud. They keep working with Chat and Cowork unified as long as the role has Chat and Code execution and file creation, plus Scheduled tasks for scheduled ones.
Your organization today | What to do |
Chat only | Turn on Chat and Cowork unified. You don't need to turn on Cowork or Cowork in the cloud separately. Make sure Cloud code execution and file creation is on. |
Cowork only, or Cowork and Cowork in the cloud | Turn on the Chat capability, then turn on Chat and Cowork unified. Make sure Cloud code execution and file creation is on. |
Chat and Cowork | Make sure Cloud code execution and file creation is on, then turn on Chat and Cowork unified. |
The new unified Claude experience isn't available yet for organizations that use zero data retention (ZDR), the HIPAA-ready configuration, or customer-managed encryption keys (CMEK). See Current limitations below.
Turn on the new unified Claude experience
For your whole organization
Sign in to Claude as an Owner or Primary Owner.
Turn on Chat and Cowork unified.
If you have eligible custom roles (roles with both Chat and code execution selected), a list opens with every eligible role selected, including roles where you turned it off. Roles without Chat or code execution are grayed out and not selected. Clear any role that shouldn’t have it, then confirm.
Ask members to refresh the Claude app if they don't see the new experience right away.
This turns on the new unified Claude experience for members with the User, Admin, Owner or Primary Owner role. Members on a custom role get it only if their role also includes Chat and Cowork unified.
Scheduled tasks and session history will continue working after the change. You don’t need to update or recreate anything. Scheduled tasks in the cloud may wait for approval or finish without tools on Needs approval. Turning off Cowork for a role or your organization is a separate change that affects tasks on members' computers. See Before you begin above.
If you haven't changed this setting
On November 16, 2026, Chat and Cowork unified turns on by default if no admin has turned it on or off for your organization. Owners and Primary Owners can turn it off at any time in Organization settings > Capabilities. If the setting was already turned on or off, that choice stays.
If Chat or Cloud code execution and file creation is off, nothing turns on. After November 16, the new experience turns on as soon as both are on.
Custom roles on December 8, 2026: If your organization is still on by default, the new unified Claude experience turns on for custom roles that have both Chat and code execution selected, even if an admin turned it off for that role. Admins can turn it off again by role after that. If an admin has turned it on or off for your organization, this change doesn’t apply.
For specific members, using roles
The organization setting above must also be on. Once it is, everyone with the User, Admin, Owner or Primary Owner role has access. Before you turn it on, move anyone who shouldn’t have it to a custom role with Chat and Cowork unified turned off. New roles start with All capabilities, which includes it.
When you turn it on for your organization, clear that role in the list that opens, because every eligible role starts selected. If your organization is still on by default instead, it turns on for eligible roles on December 8, 2026, even if you turned it off for them.
If your organization uses custom roles, you can grant the new unified Claude experience to specific roles:
Open the role you want to update and go to “Capabilities.”
Turn on Chat and Cowork unified for that role.
Assign the role to the members who should have access. You can sync role membership through SCIM to add members in waves.
Access is checked on every request. If you remove a member's role or turn the setting off, they lose access to the new unified Claude experience.
To learn how to create a role, see Set up role-based permissions on Enterprise plans.
Recommended rollout
Share this article with your IT, security, and procurement teams.
Complete your security review. Most teams review two components they already know: Claude chat and Cowork in the cloud. If a review of Cowork in the cloud is already underway, it carries over.
Start in your sandbox organization, if you have one, or with a pilot group through a role. If you pilot through a role, clear every other role you can in the list when you turn on the organization setting. Built-in roles and roles on "All capabilities" or "All generally available" can’t be cleared, so users with those roles get it too unless you move them first.
Review your network egress, connector, sharing, and Computer access settings before you turn the experience on.
Monitor usage and gather feedback for two to four weeks, then expand in waves.
Admin settings that apply to the new unified Claude experience
Setting | Where | How it applies to the new unified Claude experience |
Chat and Cowork unified | Organization settings > Capabilities | Turns the new unified Claude experience on for the organization. Changes are recorded in the activity feed. |
Chat and Cowork unified (per role) | Organization settings > Roles > Capabilities | Grants the new unified Claude experience to members of a role. |
Allow network egress | Organization settings > Capabilities > Code execution | Controls which internet destinations code in the sandbox can reach: off, package managers only, a custom list of domains, or all domains. Off by default for Enterprise. |
Connector policies (Blocked, Needs approval, per-role restrictions) | Organization settings | Enforced by Anthropic outside the sandbox, on every connector call. |
Always allow for connector tools | Organization settings | When off, members can't give a connector tool a standing approval, and Claude asks each time. This setting doesn't cover scheduled tasks, or tasks on a member's computer in Automatically approve mode. To limit a tool in scheduled tasks in the cloud, set it to Needs approval or Blocked. |
Allow "Skip all approvals" mode | Organization settings | When off, users can’t let Claude act without asking for approval — including using tools, editing files, and browsing websites. This specifically applies to scheduled tasks and the built-in browser in the unified experience. |
Allow “Automatically approve” mode | Organization settings | When off, users can’t let Claude approve actions on its own. The user must approve each one — including using tools, editing files, and browsing websites. |
Share chats and Share cloud sessions | Organization settings | A conversation that has used its sandbox can be shared only when both settings are on. The more restrictive setting applies. |
Computer access | Organization settings | When off, web, mobile, and scheduled tasks can't use a member's linked computer. |
Computer use (beta) | Organization settings > Capabilities | Lets Claude use a user's computer through Claude Desktop. Off by default. This is rolling out to organizations gradually. Learn more in Set up computer use for Team and Enterprise plans. |
Computer use (per role) | Organization settings > Roles > Capabilities | Grants computer use to members of a role. Members also need Chat and Cowork unified, from this role or another. |
Require Trusted Devices | Organization settings | Require members to verify each new device before it can connect to Claude on their computer remotely. |
Scheduled tasks | Organization settings | When off, scheduled tasks that execute remotely are disabled for your org. Users will not be able to create new scheduled tasks in the cloud. |
Custom data retention | Organization settings | Governs conversations, projects, and artifacts. See Data retention and deletion below. |
Compliance API | Organization settings | Covers conversations in the new unified Claude experience with your existing access keys. For setup and endpoint reference, see Access the Compliance API and the Compliance API documentation. |
Analytics API | Organization settings | Covers analytics for the new unified Claude experience with your existing access keys. Please refer to the Analytics API documentation.
|
Admin API | Organization settings | Works with your existing access keys. The new unified Claude experience appears as the |
Open Telemetry (OTEL) | Organization settings | If you've set up OpenTelemetry export, a conversation's cloud session sends the same events as other cloud sessions (metadata only, by default). Anthropic recommends using Compliance API. |
Device policy for the Claude desktop app | Your device management (MDM) tool | On managed computers, limits which folders can be connected, disables user-added local MCP servers and extensions, can require sign-in to your organization, and can turn off computer use. On the Enterprise plan, owners can also control auto-updates, workspace folders, local MCP servers, and desktop extensions, and block other accounts, in Organization settings without MDM. See Enterprise configuration for Claude Desktop. |
Endpoint detection and response (EDR) sensor | Your device management (MDM) tool | Runs your EDR sensor inside the VM on a user's computer (beta). It doesn't cover the cloud sandbox, because Anthropic manages that virtual machine. See Run your EDR sensor in Claude Cowork. |
Identity settings carry over unchanged. Members sign in to Claude as members of your organization, and your SSO (SAML/OIDC), SCIM provisioning, and tenant restrictions apply. The new unified Claude experience adds no separate sign-in.
For recommended Security settings and architecture, see Unified Claude and Cowork security best practices.
Data retention and deletion
Conversations. Conversations are kept until the member deletes them or according to your organization's custom data retention setting if you’ve set one (minimum 30 days). See custom data retention. Conversations in a project are deleted with the project, once deleted by the user or once the project and all its conversations have been inactive for the project’s retention period. The period is measured from the most recent activity in the conversation or in any cloud session Claude started from it.
Cloud sessions started from a conversation. When a conversation is deleted, whether by a member, by deleting its project, or under your retention period, the cloud sessions Claude started in it are deleted too, including their transcripts. Deletion finishes in the background after the conversation is removed.
Memory. Account memory is covered by your custom data retention setting for chats, and project memory is deleted when the project is deleted, including by your project data retention period. After moving to the new experience, the memory will be moved to a new memory system and the old memory may be deleted 14 days later, or sooner if it’s past the data retention period.
Artifacts. Artifacts, including those Claude creates in conversations, follow your retention periods for private and shared artifacts, or your period for all data, not the conversation's. These periods don't delete artifacts published with a public link. Some artifacts, such as Research reports and artifacts in some older conversations, are deleted with their conversation instead.
Files Claude gives you. Almost all files (like documents or spreadsheets) that Claude gives you in a conversation on or after October 8, 2026 are deleted with it, including under your retention period, unless another conversation or project in your organization uses them. Older files may remain after their conversation is deleted.
Not deleted with a conversation. Custom data retention doesn’t cover:
Cowork cloud sessions a member starts directly, including in a project. These are kept until the member deletes them.
Scheduled tasks and their runs, including tasks created from a conversation. These keep running after that conversation is deleted. To stop them from running, turn off Scheduled tasks.
Cowork history stored on a member’s computer.
Memory of members who have left your organization.
Transcripts and memory kept by Claude Code (including Claude Code on the web), Claude Tag, and other products outside chat and Cowork.
Deletion happens after the period ends rather than at an exact moment, and deleted data is removed from our back-end systems. As with chat, we may retain content flagged by our trust and safety systems or as required by law. See How long do you store my organization’s data?
Manage access and spend
Pricing stays usage-based, and the spend controls you have today apply.
Spend limits can be set at the organization, group, and member level.
Usage analytics break out chat, Cowork, and the new unified Claude experience.
Models: The model allowlist you set applies to both chat and agentic work in the new unified Claude experience.
Usage and analytics
The new unified Claude experience gets its own line in your reports. When a member has access to the new unified Claude experience, their chat and Cowork usage is reported under Chat and Cowork unified, not under Chat or Cowork. Think of it as a new folder for the same work: only where the usage is filed changes, so moving usage to this line doesn't change how it's counted or billed.
How usage is counted
Counting follows each member. Usage counts toward the new unified Claude experience if the member has access to it when the usage happens. If you turn it on for some roles first, your reports can show Chat, Cowork, and Chat and Cowork unified on the same day.
It covers chat and Cowork. A member's chats, their cloud sessions, and their use of the Cowork desktop app count toward the new unified Claude experience.
Other products keep their own line. For example, Claude Code and Claude in Chrome usage is still reported under those products.
Past usage stays where it is. Data for the new unified Claude experience starts the day a member first gets access. Usage from before then stays under Chat or Cowork. If you turn the new unified Claude experience off, past unified usage keeps its Chat and Cowork unified label, and new usage goes back to Chat and Cowork.
Include it when you add things up. When you add up spend, tokens, or messages for Chat and Cowork, include Chat and Cowork unified too. Otherwise your Chat and Cowork numbers will seem to drop as members move over. For the number of people, use the overall active users count rather than adding products together, since one person can be active in more than one.
In the analytics dashboard
A page of its own. Admins who can view analytics will find a Chat and Cowork unified page under Apps. It shows daily active users.
Across the dashboard. You can pick "Chat and Cowork unified" in the Active users, Active members, Total spend, and Spend by model charts. The See all members table on the Overview page has a "Messages in Chat and Cowork unified" column. The Top connectors and Top skills cards don't include it yet.
Who sees it. The page appears for every organization that can turn on the new unified Claude experience, whether or not it is on yet.
Give it a day or two. New activity can take up to two days to show up.
In the APIs
Your keys already work. If you already use these APIs, your existing access keys work. If your scripts check responses against a fixed list of fields or products, add the new ones.
Cost and Usage API. Tokens and spend for the new unified Claude experience are reported under the product value chat_cowork_unified. You can filter to it with products[]. The chat and cowork values still work, and cover usage from members who didn't have the new unified Claude experience at the time.
Analytics API. Member, skill, and connector rows have a chat_cowork_unified_metrics object with two parts: chat, for chat activity, and sessions, for cloud sessions and the Cowork desktop app. Daily summaries add daily, weekly, and monthly active user counts for the new unified Claude experience, such as chat_cowork_unified_daily_active_user_count.
What members see
Members with usage-based seats see their own usage of the new unified Claude experience on their usage page, listed as Chat and Cowork unified.
Unified smart report and analytics chat
To learn how to create a smart report, refer to Get started with smart reports. When choosing products to run the report for, choose “Chat and Cowork unified” to run the report against the new unified Claude experience.
Efficient mode for the new unified Claude experience
When on, org members can use only Sonnet and Haiku models in the new unified Claude experience, and new sessions start on Claude Sonnet 5.5 at low effort. Other products aren’t affected. As lower-cost models become available, Anthropic may update the default model and effort level to keep the best balance of performance and cost.
How to access it: Owners can turn it on for the whole org on the Models page, or for specific custom roles on each role's Models tab.
Current limitations
ZDR, HIPAA, and CMEK. The new unified Claude experience isn't available to organizations with zero data retention, the HIPAA-ready configuration, or customer-managed encryption keys. These organizations keep using chat and Cowork as they do today, and admins can't turn on Chat and Cowork unified. HIPAA support is expected after general availability; CMEK support is planned for a later release. If your organization turns on CMEK after turning on the new experience, it becomes unavailable.
