# Get started with Claude Data

Claude Data turns questions about your company’s data into dashboards, data stories, narrated short videos, and letters. Connect a data warehouse or another app, ask a question in plain language, and Claude writes the queries and builds the result.

This guide covers connecting your data, creating and refining your work, and sharing it. Claude Data was previously called Claude Dashboards, and dashboards you’ve already made keep working.

Claude Data is available on Pro, Max, Ultra, Team, and Enterprise plans. Certified queries and live sharing are in beta. On Team plans, Claude Data and both beta features are on by default. On Enterprise plans, Claude Data turns on by default on November 20, 2026, unless an owner has already saved a setting, and both beta features are off by default.

## How Claude Data works

Claude writes a query for the data each chart needs and runs it against your data source. Each chart shows its query, so you can see exactly what it’s counting, along with when its data was last refreshed.

Dashboards are one format you can make. You can also ask for:

- **Scrollyteller:** Scrolling stories built from your numbers

- **Visual short:** Short videos that walk through your numbers

- **Visual analysis:** Written summaries of your numbers

Dashboards are made for quick, exploratory questions, like how this week’s signups compare with last month’s. When a question needs deeper analysis, send the dashboard to another tool and continue there.

Everything you create is saved in the **Artifacts** tab. Learn more about **[artifacts and how to use them](https://support.claude.com/en/articles/17153992)**.

## Connect your data

Before you create anything, connect the data you want to ask about:

- **A data warehouse:** Connect your company’s data platform, such as Amazon Redshift, BigQuery, ClickHouse, Databricks, or Snowflake.

- **Other apps you’ve connected to Claude:** For example, ask for a dashboard of your Salesforce opportunities.

Learn more about **[connecting your apps to Claude](https://support.claude.com/en/articles/11176164)**.

## Create with Claude Data

### From a chat

Ask Claude in any chat. For example:

- "Build a dashboard of this quarter’s revenue by region."

- "Show weekly signups for the last six months, split by plan."

- "Turn this quarter’s revenue numbers into a data story."

### From the Artifacts tab

1. Go to the "Artifacts" tab.

2. Select "Data."

3. Describe what you want to make.

### Tips for better results

Say what you want to know, not just what to chart. "How do this month’s signups by channel compare with last month’s?" gets you further than "a signups chart." If the data lives in a specific table or app, name it.

### Refine your work

- **Ask Claude:** Ask for changes in the chat, like "Add a filter for region" or "Change this to a weekly view."

- **Edit directly:** Click a title, caption, or chart to change it yourself, without asking Claude.

- **Check the query:** Open a chart’s query to see how Claude got the number. If it isn’t counting what you meant, tell Claude what to change.

### Restore an earlier version

Version history shows earlier versions. Edits you make directly appear there too.

1. Open the dashboard and open its version history.

2. Select a version to preview it. The preview is read-only and doesn’t change the dashboard.

3. Click "Restore."

The dashboard returns to that version for everyone who opens it, and the restore appears as its own entry in version history. People with view-only access can’t edit a dashboard or restore a version.

### How data refreshes

Claude refreshes a dashboard's data when someone opens it and the data is due for a refresh. It doesn't refresh on a schedule, but **Refresh data** intelligently re-queries for data based on specified interval and user access patterns.

## Use certified queries (beta)

Certified queries are the official queries your data team has approved. Claude can reuse them when it builds new dashboards. Charts built on certified queries carry a badge. To check a number, click it or open the data sidebar.

Your data team can certify queries in directly Claude, or use the definitions it already has in dbt, Looker, or Cube (via existing MCP connectors).  Anyone with write access to a Data artifact can certify.

**To certify a query:**

1. Open a chart’s query and edit it.

2. Turn on "Certify query."

3. Add any instructions for Claude in "Additional context."

4. Click "Test."

5. Click "Publish."

The query shows as certified after a check finishes.

**Note:** If you have permission to certify, publishing your changes updates the certified query. If you don’t, you can still save your changes, but your version won’t have the certified badge. To remove a certification yourself, turn off "Certify query" and click "Save." Dashboards that use that query lose their certified badge.

## Share and send your work

Everything you make in Claude Data starts private to you. To share it, open it and click "Share." They can also be shared outside your organization. Learn more about **[sharing artifacts](https://support.claude.com/en/articles/9547008)**.

## Share live results with your organization (beta)

Without live sharing, a shared dashboard loads its data with each person's own connections. With live sharing, people in your organization can see results from yours, including saved results. It's limited to the exact queries the dashboard needs, and those can't change without an editor's approval.

To turn on live sharing, visit the **Sources** menu on an artifact and select "Your access" next to each MCP connector.

**Important:** Live sharing runs on your access to the data source. Anyone you share the dashboard with sees those results, even if they don’t have access to that source. Check what a dashboard shows before you share it this way.

## Usage

Claude Data counts toward your plan’s usage limits, like the rest of your work with Claude. Learn more about **[how usage and length limits work](https://support.claude.com/en/articles/11647753)**.

## Turn on Claude Data for your organization

This section is for Owners and Primary Owners on Team and Enterprise plans.

Owners manage Claude Data in **[Organization settings > Artifacts](https://claude.ai/admin-settings/artifacts)**, under **Templates**. Certified queries and live sharing have their own settings under **Data**. On Enterprise plans, owners can limit Claude Data to specific groups with custom roles. Learn more in the **[Artifacts admin guide for Team and Enterprise plans](https://support.claude.com/en/articles/16994751)**.