# Get started with Claude Motion

Claude Motion turns your content into short animations, like an explainer for an all-hands, an animated chart for a board deck, or a product walkthrough for customer onboarding. This guide covers creating an animation, editing it, and exporting or sharing it.

Claude Motion is available in beta on Team and Enterprise plans. It's on by default on Team plans. On Enterprise plans, it's off by default until an owner turns it on in **[Organization settings > Artifacts](https://claude.ai/admin-settings/artifacts)**.

## How Claude Motion works

An animation is an artifact made from the Motion template. Claude builds it from your prompt as code that animates the text, charts, shapes, and images in it, and it plays like a short video.

Claude Motion doesn't use a video generation model, so it doesn't create realistic footage or people. Because each animation is code, you can change one detail, like a word, a number, or the timing, and the rest stays as it was.

Every animation you create is saved in the **Artifacts** tab. Learn more about **[artifacts and how to use them](https://support.claude.com/en/articles/17153992)**.

## Create an animation

### From a chat

Ask Claude for an animation in any chat. For example:

- "Turn this quarterly report into a 30-second explainer for our all-hands."

- "Animate how our pricing plans compare, for the sales kickoff."

- "Make a short walkthrough of the setup steps for new customers."

You can also select "Output" in the message box and choose "Motion."

### From the Artifacts tab

1. Go to the **Artifacts** tab.

2. Select a Motion template.

3. Describe the animation you want.

### Tips for better results

Say who will watch it, where it will play, and roughly how long it should be. Attach the report, data, or images you want Claude to use, so the animation is built from your own content.

## Edit your animation

- **Ask Claude:** Ask for changes in the chat, like "Slow down the second scene" or "Change the Q3 number to 18%."

- **Edit directly:** Adjust the animation yourself in the editor.

## Export and share

To download an animation, click "Export" and choose MP4. Animations start private to you. To share one, open it and click "Share." Learn more about **[sharing artifacts](https://support.claude.com/en/articles/9547008)**.

## Usage

Claude Motion counts toward your plan's usage limits, like the rest of your work with Claude. Longer or more complex animations use more of your limit than a typical message. Learn more about **[how usage and length limits work](https://support.claude.com/en/articles/11647753)**.

## Turn on Claude Motion for your organization

This section is for Owners and Primary Owners on Team and Enterprise plans.

Owners turn Claude Motion on or off in **[Organization settings > Artifacts](https://claude.ai/admin-settings/artifacts)**. It's on by default on Team plans and off by default on Enterprise plans. On Enterprise plans, owners can also limit it to specific groups with custom roles. Learn more in the **[Artifacts admin guide for Team and Enterprise plans](https://support.claude.com/en/articles/16994751)**.