# Use artifacts with a keyboard or screen reader

This article shows you how to move in and out of an artifact, comment on it, and use the keys that Claude Docs, Claude Slides, and Claude Design share, with a keyboard alone or with a screen reader. Each template's own article covers the keys for its editor.

Claude Docs, Claude Slides, and Claude Design are available on Free, Pro, Max, Ultra, Team, and Enterprise plans. On Enterprise plans, they turn on by default on October 15, 2026, and owners can turn them on before then in **[Organization settings > Artifacts](https://claude.ai/admin-settings/artifacts)**. Design systems are available in beta on Pro, Max, Ultra, Team, and Enterprise plans. To edit an artifact, use Claude on the web or Claude Desktop.

Commonly-used shortcuts:

- Tab moves you into an artifact, and Escape moves you back out to the artifact panel.

- In a deck or a design, Return goes into a slide, an artboard, a group, or a text box, and Escape comes back out.

- F6, or Cmd+F6 (Ctrl+F6 on Windows), moves between the areas of the Slides and Design editors. In a doc, it moves from selected text to the formatting toolbar.

---

## How this article shows keys

Shortcuts are written for Mac first, with the Windows keys in parentheses, like this: Cmd+Option+M (Ctrl+Alt+M on Windows). Where only one key is shown, it's the same on both. Return is the key labeled Enter on Windows keyboards.

Focus is where your next key press goes. Most browsers draw an outline around the button, field, or object that has focus.

Several shortcuts use the F6 key. Some browsers keep F6 for their own toolbars, so Claude Docs, Claude Slides, and Claude Design each also accept Cmd+F6 (Ctrl+F6 on Windows). If F6 alone does nothing, use that.

On a Mac laptop, hold Fn to get the keys the keyboard doesn't have. Fn+Left arrow is Home, Fn+Right arrow is End, Fn+Up arrow is Page Up, and Fn+Down arrow is Page Down. If the top row of keys is set to brightness and volume, hold Fn for function keys as well: Fn+F6, or Fn+Shift+F10.

In Safari, Tab can skip buttons and links. If it does, press Option+Tab instead.

Plus is the key that has = and + on it. In a table cell, "or" separates keys that do the same thing, and a comma separates the keys for the two actions the row names.

---

## Move in and out of the artifact panel

An artifact opens in a panel beside your conversation. The panel has a header with buttons, and the artifact sits below it. This section is about artifacts you open from a conversation. It works the same for every new artifact, whether or not it was made from a template.

### Open an artifact and move into it

1. Press Tab until you reach the artifact in the conversation.

2. Press Return. The artifact opens and focus moves to the artifact panel.

3. Press Tab to move through the buttons in the panel's header.

4. Keep pressing Tab to move into the artifact itself.

Press Shift+Tab to move back from the artifact to the header.

### Leave an artifact

Escape moves you outward one step at a time.

1. Press Escape to close any menu, pop-up, or dialog that's open.

2. Press Escape again to step out of what you're working in, such as a text box on a slide or a comment box.

3. Keep pressing Escape until focus reaches the artifact panel. With a screen reader, you hear "Artifact panel" and the artifact's title. The panel stays open.

4. Press Escape once more to close the panel. Focus goes back to where you opened the artifact, or to the message box.

The last step works when focus is on the panel itself. On one of the header's buttons, Escape acts on that button instead.

**Note:** Legacy artifacts, the ones with controls at the top of the panel to view the code, copy the content, or download it, don't have the Escape route out of the artifact's content. An artifact opened on its own page, from the Artifacts tab, has no panel to close.

---

## The keys the editors share

In Claude Slides and Claude Design, the editor is divided into areas, such as a toolbar, the slide or the canvas, and the properties panel. Press F6 to move to the next area and Shift+F6 to move to the previous one. Cmd+F6 (Ctrl+F6 on Windows) works in place of F6, with or without Shift. In Claude Docs, F6 or Cmd+F6 (Ctrl+F6 on Windows) moves from the text to the formatting toolbar when text is selected, or to the "More actions" button of the table or code block the cursor is in, and Escape or Tab goes back to the text. In a doc, F6 doesn't work with Shift.

Inside an editor, F6 moves between the editor's areas. Tab and Escape move you between the conversation and the artifact panel, as described above.

In a deck or a design, things sit inside other things: the objects on a slide are inside the slide, layers are inside an artboard, and a group has its own objects inside it. The same few keys move you in and out:

- Tab reaches the slide, or an artboard's title, as a single stop.

- Return goes in: into a slide, an artboard, or a group, or into a text box to edit it.

- Tab and Shift+Tab move between the things at the same level. On a slide, Tab doesn't leave the slide.

- Escape finishes editing text, and then takes you back out to the slide, or out of the artboard.

- Shift+Return goes up one level at a time.

With a screen reader too, press Return to go into a slide or an artboard, and to choose what to comment on. Return or Space presses a button.

---

## Comment on a deck or a design

Docs have their own comment shortcut. See **[Get started with Claude Docs](https://support.claude.com/en/articles/16923645-get-started-with-claude-docs#h_3762015b90)**.

1. Move to "Comment" in the panel's header. If you're inside the artifact, press Escape until focus reaches the artifact panel, and then press Tab until you reach it. The button is an icon. When the artifact has open comments, its label includes how many there are, such as "3 open comments."

2. Press Return. This turns on comment mode, where the next thing you choose gets a comment. Focus moves into the artifact, and the button's name changes to "Done commenting."

3. Press Tab to move to what you want to comment on. In a deck, that's the slide and then each object on it. In a design, it's each artboard.

4. Press Return. The "Add a comment" box opens with focus in it.

5. Type your comment.

6. Press Return to post it. Cmd+Return (Ctrl+Enter on Windows) posts it too. The posted comment opens with focus in its reply field.

7. Press Escape to close the box.

8. Press Escape again to leave comment mode. Focus returns to "Comment." To close the panel from there, press Tab until you reach "Close."

A "Send to Claude" checkbox before the send button sets whether the comment also goes to Claude as a request. With view-only access, you can't add comments.

**Note:** To save an edit to a comment you've already posted, press Cmd+Return (Ctrl+Enter on Windows). Return on its own doesn't save an edit.

### Read and reply to comments on a deck or a design

Each comment has a marker on the artifact, named with the comment's author. The markers are there only while comment mode is on, so turn it on first. Press Tab until you reach a marker, and Return or Space to open the comment. Focus lands in its reply field. Return sends a reply, and Escape closes the comment and returns focus to the marker. Escape again leaves comment mode.

To see every comment in one list, open "More comment options," the button next to "Comment" in the header, and choose "Show all comments." Press Return on a row to move to that comment.

---

## Artifact panel shortcuts

These work for every artifact that opens in the current artifact panel, beside your conversation. Legacy artifacts, the ones with controls at the top of the panel to view the code, copy the content, or download it, don't have the Escape route out of their content. The comment mode rows are for decks and designs. In a doc, the header's comment button shows or hides the list of all comments instead, and you comment with the shortcut in **[Get started with Claude Docs](https://support.claude.com/en/articles/16923645-get-started-with-claude-docs#h_3762015b90)**.

| **Action**                                                            | **Mac**               | **Windows**          |
| --------------------------------------------------------------------- | --------------------- | -------------------- |
| Open the artifact from the conversation                               | Return                | Enter                |
| Move between the header's buttons and into the artifact               | Tab                   | Tab                  |
| Move back from the artifact to the header                             | Shift+Tab             | Shift+Tab            |
| Close an open menu or pop-up, then step outward to the artifact panel | Escape                | Escape               |
| Close the panel (with focus on the panel itself)                      | Escape                | Escape               |
| In a deck or design: turn comment mode on, with focus on "Comment"    | Return or Space       | Enter or Space       |
| In comment mode: move to the next thing you can comment on            | Tab                   | Tab                  |
| In comment mode: comment on it                                        | Return                | Enter                |
| Post a comment or a reply                                             | Return, or Cmd+Return | Enter, or Ctrl+Enter |
| Save an edit to a posted comment                                      | Cmd+Return            | Ctrl+Enter           |
| Close the comment box, then leave comment mode                        | Escape                | Escape               |
| Open a comment from its marker                                        | Return or Space       | Enter or Space       |

---

## Keys for each template

- Claude Docs: see **[Get started with Claude Docs](https://support.claude.com/en/articles/16923645-get-started-with-claude-docs#h_3762015b90)**, and the full list in **[Claude Docs keyboard shortcuts](https://support.claude.com/en/articles/17458093)**.

- Claude Slides: see **[What are artifacts and how do I use them?](https://support.claude.com/en/articles/17153992-what-are-artifacts-and-how-do-i-use-them#h_11975db891)**

- Claude Design: see **[Get started with Claude Design](https://support.claude.com/en/articles/14604416-get-started-with-claude-design#h_f646e56e6f)**.

- Design systems: see **[Set up your design system in Claude Design](https://support.claude.com/en/articles/14604397-set-up-your-design-system-in-claude-design#h_3a2152de27)**.

---

## Known limitations

One thing to be aware of in any artifact:

- **Web page artifacts:** If an artifact that Claude wrote as a web page has no links or buttons, Tab skips it and the arrow keys don't scroll it.

If something doesn't work with your keyboard or screen reader, we'd like to hear about it. Learn more about **[how to get support](https://support.claude.com/en/articles/9015913)**.