# Claude Docs keyboard shortcuts

This article lists every keyboard shortcut in Claude Docs, along with the keys that work in tables, images, links, and the list of doc tabs. For step-by-step instructions, see "Use Claude Docs with a keyboard" in **[Get started with Claude Docs](https://support.claude.com/en/articles/16923645-get-started-with-claude-docs#h_3762015b90)**. To get into and out of the artifact panel, see **[Use artifacts with a keyboard or screen reader](https://support.claude.com/en/articles/17457950)**, which also explains what focus means, what to do on a Mac laptop or in Safari, and how the tables show keys.

Claude Docs is available on Free, Pro, Max, Ultra, Team, and Enterprise plans. It's on by default for all except Enterprise plans. On Enterprise plans, it turns on by default on October 15, 2026, and owners can turn it on before then in **[Organization settings > Artifacts](https://claude.ai/admin-settings/artifacts)**.

This article calls a doc's tabs doc tabs, so they aren't confused with the Tab key. Shortcuts are written for Mac first, with the Windows keys in parentheses. Return is the key labeled Enter on Windows keyboards.

---

## Shortcuts anywhere in a doc

These tables are taken from the shortcut list in Claude Docs itself. To open that list, press Cmd+/ (Ctrl+/ on Windows) with focus anywhere inside a doc.

| **Action**                                                                      | **Mac**                   | **Windows**             |
| ------------------------------------------------------------------------------- | ------------------------- | ----------------------- |
| Open the keyboard shortcuts list                                                | Cmd+/, or ?               | Ctrl+/, or ?            |
| Leave the text                                                                  | Escape                    | Escape                  |
| Undo                                                                            | Cmd+Z                     | Ctrl+Z                  |
| Redo                                                                            | Cmd+Shift+Z or Cmd+Y      | Ctrl+Shift+Z or Ctrl+Y  |
| Select all                                                                      | Cmd+A                     | Ctrl+A                  |
| Move between the title and the body                                             | Tab or Shift+Tab          | Tab or Shift+Tab        |
| Move to the formatting toolbar, or to the actions of the block the cursor is in | F6, Cmd+F6, or Option+F10 | F6, Ctrl+F6, or Alt+F10 |

---

## Text

| **Action**                                                  | **Mac**                    | **Windows**                  |
| ----------------------------------------------------------- | -------------------------- | ---------------------------- |
| Bold                                                        | Cmd+B                      | Ctrl+B                       |
| Italic                                                      | Cmd+I                      | Ctrl+I                       |
| Underline                                                   | Cmd+U                      | Ctrl+U                       |
| Strikethrough                                               | Cmd+Shift+S or Cmd+Shift+X | Ctrl+Shift+S or Ctrl+Shift+X |
| Code                                                        | Cmd+E                      | Ctrl+E                       |
| Link                                                        | Cmd+K                      | Ctrl+K                       |
| Open the link                                               | Option+Return              | Alt+Enter                    |
| Open a mentioned doc tab or doc (with the mention selected) | Option+Return              | Alt+Enter                    |

---

## Blocks

| **Action**                                                                                          | **Mac**                      | **Windows**              |
| --------------------------------------------------------------------------------------------------- | ---------------------------- | ------------------------ |
| Normal text                                                                                         | Cmd+Option+0                 | Ctrl+Alt+0               |
| Heading 1 to heading 6                                                                              | Cmd+Option+1 to Cmd+Option+6 | Ctrl+Alt+1 to Ctrl+Alt+6 |
| Collapse or expand the heading's section (with the cursor in a heading that has something under it) | Cmd+Option+Return            | Ctrl+Alt+Enter           |
| Numbered list                                                                                       | Cmd+Shift+7                  | Ctrl+Shift+7             |
| Bulleted list                                                                                       | Cmd+Shift+8                  | Ctrl+Shift+8             |
| Checklist                                                                                           | Cmd+Shift+9                  | Ctrl+Shift+9             |
| Check or uncheck the item (on a checklist line)                                                     | Cmd+Return                   | Ctrl+Enter               |
| Quote                                                                                               | Cmd+Shift+B                  | Ctrl+Shift+B             |
| Code block                                                                                          | Cmd+Option+C                 | Ctrl+Alt+C               |
| New line in the same block                                                                          | Shift+Return                 | Shift+Enter              |
| Indent (on a list line)                                                                             | Tab or Cmd+]                 | Tab or Ctrl+]            |
| Outdent (on a list line)                                                                            | Shift+Tab or Cmd+[           | Shift+Tab or Ctrl+[      |
| Next cell, previous cell (in a table)                                                               | Tab, Shift+Tab               | Tab, Shift+Tab           |
| Repeat the last table action (in a table)                                                           | Cmd+Y                        | Ctrl+Y                   |
| Move into the selected object's controls (in a doc you can edit)                                    | Return                       | Enter                    |
| Delete the placeholder (with a placeholder selected)                                                | Backspace                    | Backspace                |
| New line below the placeholder (with a placeholder selected)                                        | Return                       | Enter                    |

A placeholder is a section Claude hasn't written yet in a doc it's still filling in. It appears as a line of text in square brackets, or as an ellipsis (…) if it has no text yet.

---

## Insert

| **Action**                                                      | **Key** |
| --------------------------------------------------------------- | ------- |
| Insert a block, such as a table, code block, checklist, or date | /       |
| Mention a person, a date, a doc tab, or another doc             | @       |
| Insert an emoji by name                                         | :       |

---

## Comments

The comments beside the text come right before the text: press Escape to leave the text, and then press Tab until you reach them.

| **Action**                                                                                    | **Mac**               | **Windows**          |
| --------------------------------------------------------------------------------------------- | --------------------- | -------------------- |
| Comment on the selection, or open the comment at the cursor                                   | Cmd+Option+M          | Ctrl+Alt+M           |
| Open the comment (with focus on a comment beside the text)                                    | Return or Space       | Enter or Space       |
| Close the comment                                                                             | Escape                | Escape               |
| Next comment, previous comment (with focus on a comment beside the text)                      | Down arrow, Up arrow  | Down arrow, Up arrow |
| Hide or show comments (with focus on one of the doc's own controls, for example after Escape) | Option+Shift+C        | Alt+Shift+C          |
| Post the comment (in a comment box)                                                           | Return, or Cmd+Return | Enter, or Ctrl+Enter |
| New line (in a comment box)                                                                   | Shift+Return          | Shift+Enter          |
| Mention someone (in a comment box)                                                            | @                     | @                    |
| Discard the draft or leave the box                                                            | Escape                | Escape               |

---

## The list of doc tabs

To open the list of doc tabs, press Escape to leave the text, and then press Return on the doc tabs button. If focus isn't already on a doc tab, press Tab until you reach the list. If the list of doc tabs is shown beside the text, the doc tabs button doesn't open it; see the paragraph after this table.

| **Action**                                                                                              | **Key**                   |
| ------------------------------------------------------------------------------------------------------- | ------------------------- |
| Next or previous doc tab, or heading                                                                    | Down arrow or Up arrow    |
| First or last item in the list                                                                          | Home or End               |
| Show or hide the rows under a doc tab: its subtabs, and any headings listed under the doc tab you're on | Right arrow or Left arrow |
| Open the doc tab and move into it, or move to a heading in the text                                     | Return or Space           |
| Close the list                                                                                          | Escape                    |

If the list of doc tabs is shown beside the text, the doc tabs button doesn't open it. Press Tab from the doc's toolbar to reach it. In a doc you can only view or comment on, Escape from the text goes straight to the list, and if the toolbar has no buttons for you, Tab from the panel's header reaches it too. With a screen reader, it's the "Tabs" landmark. In it, the Down arrow and Up arrow keys move between rows, and Home and End go to the first and last. Return or Space opens a doc tab, and focus stays in the list. The Right arrow key shows what's under a row (its subtabs, and on the doc tab you're on, its headings, if it has two or more), and the Left arrow key hides it again. Return or Space on a heading moves you to it in the text. In a doc you can edit, F2 renames a doc tab. Shift+F10 (Fn+Shift+F10 on a Mac laptop) opens a doc tab's menu.

---

## Keys inside the toolbars and menus

In the formatting toolbar, which you reach with Cmd+F6 (Ctrl+F6 on Windows) after selecting text: the Left arrow and Right arrow keys move between buttons, Home and End move to the first and last, Return or Space uses a button, the Down arrow key opens a button's drop-down, and Escape or Tab goes back to the text.

In the doc's toolbar above the text, where Escape from the text usually lands (on the doc tabs button, at the start of the toolbar): the Left arrow and Right arrow keys move between buttons, Home and End move to the first and last, and Return uses a button.

In the insert menu (/), the mention list (@), and the emoji list (:): keep typing to filter, press the Down arrow and Up arrow keys to move, Return or Tab to choose, and Escape to dismiss.

---

## Tables, images, videos, and links

In a table, pressing Tab in the last cell adds a row, and Cmd+Z (Ctrl+Z on Windows) removes it again. With nothing selected, Cmd+F6 (Ctrl+F6 on Windows) from a cell moves to the table's "More actions" button, where Return opens a menu for commenting on, reacting to, or deleting the table.

To add or delete a row or column, press Shift+F10 in a table cell (Fn+Shift+F10 on a Mac laptop). On a Windows keyboard that has a Menu key, that key does the same. A menu opens with focus on its first item. With a screen reader, you hear "Cell actions."

Press the Down arrow and Up arrow keys to move, Return or Space to choose, and Escape or Tab to go back to the cell. After you insert a row or column from this menu, Cmd+Y (Ctrl+Y on Windows) inserts another one.

With more than one cell selected, the menu also has "Merge cells." When a table has at least two rows below its header row and no cells merged across rows, the menu also has "Sort column ascending" and "Sort column descending." They sort by the column the cursor is in.

Move the cursor onto an image, video, or chart with the arrow keys to select it as one object. Cmd+F6 (Ctrl+F6 on Windows) then moves to its buttons, and Escape goes back to the text.

On an image, one of those buttons is "More actions." Move to it with the Left arrow or Right arrow key, and then press Return. A menu opens with focus on its first item. Move to "Edit alt text" with the Down arrow or Up arrow key, and then press Return. Type a description of the image for people who can't see it, and then press Return to save or Escape to cancel.

**Important:** Typing while an object is selected replaces it. Press Cmd+Z (Ctrl+Z on Windows) to bring it back.

With the cursor inside a link, Cmd+K (Ctrl+K on Windows) opens the link's actions: open, copy, edit, and remove.

To open a mention of a doc tab or of another doc, move the cursor onto the mention with the arrow keys to select it, and then press Option+Return (Alt+Enter on Windows). Return on its own doesn't open it.

To open a comment from the text, move the cursor into the commented text and press Cmd+Option+M (Ctrl+Alt+M on Windows) with nothing selected. Focus moves to the comment, and Escape puts the cursor back where it was. If the same words have more than one comment, press the shortcut again from the text to open the next one.

On some Windows keyboard layouts, such as German, Russian, and Greek, Ctrl+Alt+M still adds a comment to selected text, but it doesn't open the comment at the cursor. Reach the comment from the comments beside the text instead.

In a doc you can only view, Tab moves between the links in the text, mentions of a doc tab or another doc, any wide table (so that you can scroll it with the arrow keys), video play buttons, and the buttons beside headings that collapse or expand a section, if the doc has them (each one appears when focus reaches it). Return on a mention opens it, and Return or Space on a heading's button collapses or expands its section. Return on a link to a website shows its address with buttons to open or copy it. Press Return on "Open link" to open the website in a new tab. If focus is on "Full URL" instead, press the Right arrow key once to reach "Open link."