Skip to main content

Claude Fable 5.2 launch offers

To mark the launch of Claude Fable 5.2, we’re giving subscribers on eligible paid plans extra Fable usage for a limited time. Plans and seats that include Fable models get one to three Fable resets based on how long they’ve subscribed. Plans and seats that use Fable models with usage credits get Fable models included for one week, plus one Fable reset. This article explains what each plan gets, how a Fable reset works, and how to use one.

These offers are available on Pro plans, Max plans, Ultra plans, standard and premium seats on Team plans, and premium seats on legacy seat-based Enterprise plans. They aren’t available on the Free plan, standard seats on legacy seat-based Enterprise plans, self-serve Enterprise plans, or usage-based Enterprise plans.

What each plan gets

Plan

What you get

Pro plans and standard seats on Team plans

All Fable models included in your plan for one week, up to 50% of your weekly usage limits, plus one Fable limit reset

Max plans, Ultra plans, premium seats on Team plans, and premium seats on legacy seat-based Enterprise plans

One to three Fable limit resets, depending on how long you’ve subscribed

Both offers start when Fable 5.2 launches on November 9, 2026. They cover every Fable model, including Fable 5.2, Fable 5.1, and Fable 5.

Resets go only to accounts with paid billing in place before November 9, 2026 at 10:00 am PT. For Team and Enterprise seats, the organization's billing must have been in place by then. Seat holders must also have joined the organization before then. If your subscription started before then but is still in a free trial, you get your resets once it converts to paid. Self-serve Team trials count as paid.

Resets have no cash value, can't be transferred, and may be removed for fraud, abuse, or violation of our terms.

How a Fable limit reset works

A Fable limit reset does two things:

  • Weekly limit: gives you back the usage you’ve spent on Fable models. Usage you’ve spent on other Claude models stays where it is.

  • Five-hour limit, if your account has one: refills the whole five-hour window, including usage spent on other models.

For example, say you’ve used 80% of your weekly limit: 50% on Fable models and 30% on other models. After a Fable reset, you’re back to 30% of your weekly limit. If your account has a five-hour limit, it’s fully refilled.

A reset doesn’t raise your limits. It restores usage so you can keep working within your existing limits.

Once you use a reset, you can't undo it. If you cancel or downgrade before using a reset, it's no longer available. For more information, see What is a limit reset?

Note: You can use a reset at any time before it expires. You don’t have to wait until you hit a limit.

Verified Ultra accounts don’t have a five-hour limit, so a reset only affects your weekly limit. Learn more in What is a verified Ultra account?

Fable limit resets based on subscription length

If you’re on a Max or Ultra plan, a premium seat on a Team plan, or a premium seat on a legacy seat-based Enterprise plan, the number of Fable resets you get depends on how long you’ve been a paid subscriber:

Subscription length

Fable resets

Less than six months

One

Six to 12 months

Two

More than 12 months

Three

Subscription length is measured from the date of your first paid bill. If you canceled and came back, the time since your first paid bill still counts. On Team and Enterprise plans, subscription length is measured from your organization's first paid bill, so every premium seat in an organization gets the same number of resets.

These resets expire on March 8, 2027 at 11:59 pm PT. Any resets you haven’t used by then lapse. You can see the expiry date next to your resets in Settings > Usage.

A week of Fable models included in your plan

If you’re on a Pro plan or a standard seat on a Team plan, all Fable models are included in your plan’s weekly usage limits from launch on November 9, 2026 through November 16, 2026 at 11:59 pm PT. During that week, you can use up to 50% of your weekly usage limits on Fable models at no extra cost, the same way plans that include Fable models can. After you use that 50%, or once the week ends, Fable usage is billed to usage credits if you have them turned on.

You also get one Fable limit reset if you meet the billing cutoff above. The reset expires on November 16, 2026 at 11:59 pm PT.

Note: Your default model doesn’t change. To use a Fable model, select it from the model picker.

Important: Fable models use your usage limits faster than other Claude models. Keep an eye on your usage in Settings > Usage, and use your Fable reset if you run out of Fable usage before the week is over.

When the week ends, Fable models go back to running on usage credits on Pro plans and standard seats on Team plans. Learn more about Claude Fable models on your plan.

How to use a Fable reset

  1. Under Limit resets, select “Reset for free.”

Your Fable usage is restored right away. You can use a reset at any time before it expires, not only when you’ve reached a limit.


Frequently asked questions

Does a Fable limit reset raise my usage limits?

No, your usage limits stay the same, including the cap of 50% of your weekly usage limits on Fable models. A reset gives you back usage you’ve already spent, so you can use Claude more than you otherwise could before your limits reset next. It restores the Fable usage on your weekly limit and, if your account has a five-hour limit, refills that too.

Which models does a reset cover?

Every Fable model: Fable 5.2, Fable 5.1, and Fable 5. The same goes for the one week of Fable access on Pro plans and standard seats on Team plans.

What happens after the week of included Fable models?

Fable models go back to running on usage credits, and they no longer draw from your plan’s weekly usage limits. Any unused portion of the 50% allowance doesn’t carry over, and an unused reset expires at the end of the window.

Why did I get fewer Fable limit resets than someone else?

The number of resets is based on how long you've been a paying Claude subscriber, measured at launch from your first paid bill (or your organization's on Team and Enterprise plans), even if you paused or switched plans since. Under six months gets one reset, six to 12 months two, and more than 12 months three.

I canceled and resubscribed. How is my subscription length counted?

From your first paid bill, not from when you came back. A gap in your subscription doesn’t reset the clock.

Does this apply to Team and Enterprise plans?

Standard seats on Team plans get a week of included Fable models plus one reset. Premium seats on Team plans and premium seats on legacy seat-based Enterprise plans get one to three Fable resets based on subscription length. Standard seats on legacy seat-based Enterprise plans, self-serve Enterprise plans, and usage-based Enterprise plans aren’t included.

Can I use a Fable limit reset on other models?

On your weekly limit, a Fable limit reset only restores usage spent on Fable models. If your account has a five-hour limit, the reset refills all of it, including usage spent on other models.

Can I use a Fable limit reset on my HIPAA-ready Enterprise plan?

No, Fable limit resets are not available for HIPAA-ready Enterprise plans.

Did this answer your question?