# Get started with Claude Duet

**[Claude Duet](https://claude.com/product/claude-duet)** is a research preview of Claude that you message the way you'd message a person. Tell it what you need, typed or spoken, and it works in the apps you've connected, lets you know when something needs you, and is designed to ask before it sends a message, makes a payment, signs a document, or deletes anything. This article explains what Claude Duet does, who can get access, how to join the waitlist, and what it can't do yet.

Claude Duet is available through a waitlist as a research preview for users on Pro, Max, and Ultra plans in the US, India, Indonesia, Brazil, and Japan. It uses your Claude account settings and your plan usage limits. It isn't available on Enterprise plans yet, and we plan to bring it to those plans later. Access opens in waves, and features can change during the research preview.

## Who can get access

To use Claude Duet, you need:

- A Pro, Max, or Ultra plan

- A Claude account in the US, India, Indonesia, Brazil, or Japan

- An invitation from the waitlist or from a Claude Duet user

## Why you might not have access yet

- Invitations go out in waves, so joining the waitlist doesn't guarantee a specific date.

- During the research preview, Claude Duet is only available in the US, India, Indonesia, Brazil, and Japan.

- Claude Duet isn't available on Enterprise plans yet.

- The email address you used on the waitlist doesn't match your Claude account, or the Google or Apple account on your phone. Access is tied to the email address you gave us.

## How Claude Duet works

Claude Duet runs on your Claude account, so the memory, skills, and connectors you've set up in Claude are there from your first message. It works on its own computer in the cloud, so it can keep working after you close the app.

- **Message it like a person.** Type a message or record a voice message. Your main thread stays in one place, so Claude Duet picks up where you left off. You can also start separate channels for different topics, and they share the same memory.

- **Start the day with a brief.** Each morning, it looks across your email and calendar, picks what most needs your attention, and can start the first steps, like drafting replies for you to review. Through the day, it sends updates on the work it's doing and follows up on threads that have gone quiet.

- **Hand it larger jobs.** Describe what you need, and it works out which apps to use and how much effort the job takes. Bigger results come back as files you can review and edit, such as a research brief, a financial model, a slide deck, or a dashboard. Finished work appears in the **Make** tab.

- **Add plugins.** Claude Duet supports plugins, such as the small business plugin, and can suggest ones that fit your work.

- **Use websites without a connector.** For sites that don't have a connector, Claude Duet uses its own browser in the cloud.

### Example requests

- "Clear out anything in my inbox that I don't need to read."

- "Check Stripe for unpaid invoices and draft reminder emails for me to approve."

- "Pull together a brief on this company before my 2 pm meeting."

### Keep track of tasks

The **Tasks** tab shows what Claude Duet is working on and highlights tasks that need your input. Your main thread stays quieter: Claude Duet posts there when a task is done or needs a decision from you. It may suggest that a task looks finished, but only you can mark a task as completed.

## Join the waitlist and get the app

1. Go to the **[Claude Duet product page](https://claude.com/product/claude-duet)** and select "Join the waitlist."

2. Enter your name and email address. If you already use Claude, enter the email address on your Claude account.

3. Choose your Claude plan and your phone type (iPhone or Android). You can also tell us what you do and what you'd hand off to Claude Duet first.

4. Select "Submit". We're adding people gradually, and you'll get an email when it's your turn.

5. When it's your turn, open the invitation email on your phone and follow the setup steps for iPhone or Android. Use the Apple or Google account linked to the email address you gave us, since access is tied to that address.

6. Open Claude Duet and sign in with your Claude account. It can take a few minutes for the app to become available after you accept the invitation.

## Connect your apps

Claude Duet can use the apps you've already connected in Claude. You can manage access in your Claude settings. It works with the connectors you've connected in Claude, such as Gmail, Google Calendar, Google Drive, Slack, QuickBooks, HubSpot, Docusign, and Calendly. You start every connection yourself, and you can disconnect any app at any time. Disconnecting an app stops Claude Duet from accessing it from that point on, but memory of past information from earlier conversations is kept.

Learn more about **[using connectors](https://support.claude.com/en/articles/11176164)**.

### Partner integrations

Claude Duet also works with a few partner services:

- **Stripe:** Check your Stripe account for unpaid invoices and draft reminder emails for you to approve. This uses the Stripe connector, which is separate from Link.

- **Link:** Pay for purchases you approve with Link, Stripe’s digital wallet. Learn more about **[how to use Link by Stripe with Claude Duet](https://support.claude.com/en/articles/17666484)**.

- **Shop Pay:** Pay for purchases you approve with Shop Pay, Shopify’s wallet. Learn more about **[how to use Shop Pay with Claude Duet](https://support.claude.com/en/articles/17666489)**.

Claude Duet is designed to ask before each purchase, and each purchase uses a one-time card that only works for that purchase. Link and Shop Pay are available only in Claude Duet for now, and you connect them in Claude Duet, not in the connectors directory.

### Search your past chats

Claude Duet can search your past chats to pick up context from earlier work, so you don't have to repeat yourself. It searches your Claude Duet chats and your chats in Claude outside of projects. When you delete a chat, it's removed from search.

This uses the same **[Search and reference chats](https://support.claude.com/en/articles/11817273-use-claude-s-chat-search-and-memory-to-build-on-previous-context#h_a11816bb20)** setting as Claude. To stop Claude Duet from searching your past chats, turn off **Search and reference chats** in **Settings > Your Claude** (or **Settings > Memory** in the older Settings layout).

## Limitations

During the research preview, keep these limits in mind:

- You can't choose a model. Claude Duet runs on Claude Opus 5.5 and decides how much effort a job needs.

- You can't watch Claude Duet work in its browser or take over the browser.

- It checks your accounts at set intervals, so something urgent can arrive between checks.

- It can't see all of your projects or the files on your computer, and it can read your work in Claude but can't change it.

- It doesn't make phone calls or send text messages to other people. With your approval, it can send emails from the accounts you've connected.

- Some actions are off-limits even with your approval, such as trading securities, moving money between accounts, or accessing someone else’s account.

- Some connectors, such as Slack, work with limits in Claude Duet.

- Personal Finance isn’t available in Claude Duet.

Claude Duet can also make mistakes, such as misreading a thread or misjudging what's urgent. Review drafts and approval requests before you confirm them.

## Pricing and usage limits

**Pricing.** During the research preview, Claude Duet is included with Pro, Max, and Ultra plans at no extra cost.

**Usage limits.** Claude Duet uses your plan's usage limits, including any five-hour session limit and your weekly limits, at the same rate as chats in Claude. Work it does in the background, like the morning brief and check-ins, also counts, so you may reach your limits sooner than with chat alone. Learn more about **[usage limits](https://support.claude.com/en/articles/11647753-how-do-usage-and-length-limits-work#h_673be3815f)**.

**Limit resets.** During the research preview, we add full limit resets to your account so you have room to try Claude Duet. Each one refills both your five-hour session and weekly limits when you choose to use it in **[Settings > Usage](https://claude.ai/settings/usage)** on the web or in Claude Desktop. The number you get depends on your plan:

- Pro: three limit resets

- Max and Ultra: one limit reset

Unused limit resets expire on December 15, 2026. Learn more about **[limit resets](https://support.claude.com/en/articles/17007452-what-is-a-limit-reset)**.

## Privacy, safety, and control

Claude Duet is designed to show you what it's about to do and await your approval before sending a message, making a payment, signing a document, or deleting anything. If you can’t approve right away, Claude Duet finishes the rest of the task and brings the approval back to you later. When it gives you a number or a summary, it tells you which email, file, or spreadsheet it came from.

Claude Duet reads content written by other people, such as email and web pages, and that content can contain instructions meant to mislead it. This is called *prompt injection*. Claude Duet is built to treat what it reads as information and to act on what you ask, but no defense is perfect, which is one reason consequential actions need your approval.

In its browser, Claude Duet aims to follow the rules sites set for agents. When a site asks for a password, you type it into a separate form on your device. The form sends it straight to the browser, which is designed to keep it out of your chat with Claude Duet.

## Purchases with Link and Shop Pay

Where to get help with a purchase depends on the problem:

- **Order status, delivery, returns, or a product refund:** Contact the store you bought from.

- **A Link charge or Link account problem:** Select “Get help” in the Link app, or visit **[Link support](https://support.link.com/topics/link-agent-wallet)**.

- **A Shop Pay charge or Shop Pay account problem:** Contact **[Shop support](https://help.shop.app/en/shop/report-issue/contact-the-shop-support-team)**.

- **Claude Duet chose a different product, store, or option than you intended:** Contact us. Learn more about **[how to get support](https://support.claude.com/en/articles/9015913-how-to-get-support)**.

## Send feedback

You can send feedback or report any issues directly from the chat by telling Claude Duet in plain words what happened, and it will pass your report to our team.