You can choose to share recordings of your voice mode conversations and dictated prompts with Anthropic to help us improve those features. This article explains how sharing works, how to manage your choice, how we use and protect your recordings, and how long we keep them.
Sharing voice recordings is available on Free, Pro, Max, and Ultra plans, for voice mode and dictation. It isn't available on Team and Enterprise plans, or to organizations with zero data retention (ZDR).
Sharing is currently available only on Claude for iOS and Android. The setting doesn't appear on the web or in Claude Desktop, and we don't keep recordings from voice mode or dictation there
By default, we don't keep the audio from your voice mode conversations or dictated prompts. Your speech is converted to text, the recording is deleted, and the text is saved in your chat history. Your privacy settings apply to that text just as they do to the rest of your chats—if you've chosen not to share your chats with us to improve Claude, this setting holds.
If you'd like to help us improve voice mode and dictation, you can choose to share your voice recordings with Anthropic. This is off unless you turn it on.
How it works
After your first voice conversation, you'll see a prompt asking whether to allow us to use your voice chat data. Tap "Allow" to opt in, or "Not now" to leave it off.
Once you've opted in, you'll sometimes see a card after a conversation asking whether to share its audio recording and voice chat data. Tap "Allow" to share it, or "No thanks" to delete it.
The first time you tap "Allow," choose "Always allow" to share eligible conversations automatically, or "Ask each time" to keep deciding one at a time.
We only keep audio you choose to share. If you tap "No thanks," the recording is deleted. Unless you've chosen "Always allow," it's also deleted if you don't see a card.
Manage your settings
On Claude Mobile, go to Settings > Privacy. Turn off Allow us to use your voice data to stop sharing new recordings, or switch between "Ask each time" and "Always allow." In voice mode, you can also get there from the settings button in the bottom left corner.
To delete every recording you've shared, across every organization you use Claude in, tap "Delete shared recordings." Deleting your Claude account also deletes them.
When you export your Claude data, any recordings you've shared are included in the download.
How we use your recordings
We use the recordings you share to evaluate and improve voice mode and dictation, for example to check how accurately Claude understands what you say. We don't use your recordings to recreate your voice or to recognize who you are from your voice.
How your recordings are protected
Once saved, each recording you share, and its transcript, is encrypted with its own key.
Recordings are encrypted while they travel from the Claude app to our servers.
Access is denied by default. Only approved people and systems can open a recording, and each access is logged.
If you've chosen "Ask each time," the recording is held temporarily, usually for less than a day, until you decide. If you don't share it, it's deleted.
How long we keep your recordings
We keep the recordings you share for 30 days, after which we remove access and delete them from our systems. You can also "Delete shared recordings" or delete your Claude account at any time.
Turning off Allow us to use your voice data stops new recordings from being shared. It doesn't delete recordings you've already shared, so tap "Delete shared recordings" to remove those.
Deleting a chat also deletes any recording we kept from it.
Learn more about our privacy practices by visiting our Privacy Policy and Privacy Center.
