# How to use Link by Stripe with Claude Duet

Connect Link, Stripe's digital wallet, to Claude Duet so it can pay for purchases you approve.

Link is available in Claude Duet, a research preview for Pro and Max plans in the US with a US payment method. It isn't available in Claude, Cowork, or Claude Code for now.

Link is separate from the Stripe connector, which lets Claude work in your Stripe account. You can use either one without the other.

## What you can do

- **Approve every purchase.** Claude Duet is designed to ask you before each purchase and not submit the Link payment until you approve the maximum amount. When you approve, Link may place a temporary authorization on your selected payment method. The final charge is completed only if the merchant completes the purchase.

- **Pay with a one-time card.** Each purchase uses a one-time card that only works for that purchase.

## How to connect

Link isn't listed in the connectors directory. You connect it in Claude Duet.

1. Select your avatar in Claude Duet.

2. Select the option to connect payments, then choose Link.

3. Sign in to your Link account and approve access.

Claude Duet also suggests connecting Link when you ask for something that needs a payment.

Claude Duet can see the card type, last four digits of your card or bank account, nickname and expiration date of your saved payment methods, plus your shipping addresses. Claude isn’t given your full credit card number (PAN) or bank account number.

## How to pay with Link

1. Ask Claude Duet for what you need, like "Reorder ink for the office printer."

2. Claude Duet finds the item and asks you to approve the purchase.

3. Create or sign in to your Link account using the Link mobile app or app.link.com, then approve your Spend Request.

4. Claude Duet pays with a one-time card scoped to the merchant and amount.

## Current limitations

- Link is available only in Claude Duet, on Pro and Max plans in the US.

- A US payment method is required.

- Claude Duet can't pay with Link until you approve the amount in the Link app.

- A business may decline or block checkout after you approve the Spend Request.

- A failed purchase may temporarily appear as pending on the selected funding method.

- Claude Duet can’t make recurring payments with Link.

- Some sites can block Claude Duet from paying. If that happens, you may need to finish the purchase yourself.

---

## Frequently asked questions

### Can Claude Duet buy something without asking me?

Claude Duet is designed to ask before each purchase, and it can't pay with Link until you approve the amount in the Link app.

### Why can't I find Link in the connectors directory?

Link is built into Claude Duet, so you connect it there.

### Is Link the same as the Stripe connector?

No. The Stripe connector lets Claude work in your Stripe account, for example to check for unpaid invoices. Link pays for purchases. You connect them separately.

### Who do I contact about a charge, a refund, or a problem with a purchase?

- Contact the store for order status, delivery, cancellations, returns, damaged or incorrect products, and product refunds.

- Contact **[Link Support](https://support.link.com/topics/link-agent-wallet)** for Link account problems, approval problems, payment-method issues, duplicate or incorrect payment amounts, an unrecognized Link payment, or a payment authorization that remains pending after a failed purchase.

- Contact **[our Support team](https://support.claude.com/en/articles/9015913-how-to-get-support)** if Claude Duet selected a different product, store, quantity, or option than you requested, or if Claude Duet itself did not work correctly. You can tell Claude Duet what happened directly in the chat and it will pass your report to our team.

- If you do not recognize a purchase, deny any pending approval requests, disconnect Link from Claude Duet, and contact Link Support promptly.

### How do I disconnect Link?

1. In Claude Duet, select your Claude Duet avatar.

2. Select payments, then choose Link.

3. Select "Disconnect."