# How to use Shop Pay with Claude Duet

Connect Shop Pay, Shopify's wallet, to Claude Duet so it can pay for purchases you approve.

Shop Pay is available in Claude Duet, a research preview for Pro and Max plans in the US. It isn't available in Claude, Cowork, or Claude Code for now.

Shop Pay is separate from the Shopify connector, which lets Claude work in your Shopify store. You can use either one without the other.

## What you can do

- **Approve every purchase.** Claude Duet is designed to ask before each purchase.

- **Pay with a one-time card.** Each purchase uses a one-time card that only works for that purchase.

## How to connect

Shop Pay isn't listed in the connectors directory. You connect it in Claude Duet.

1. Select your avatar in Claude Duet.

2. Select the option to connect payments, then choose Shop Pay, or select from the recommended connectors list on mobile.

3. Sign in to your Shop Pay account and approve access.

Claude Duet also suggests connecting Shop Pay when you ask for something that needs a payment.

Claude Duet can see the card type, last four digits of your card or bank account, nickname and expiration date of your saved payment methods, plus your shipping addresses. Claude isn’t given your full credit card number (PAN) or bank account number.

## How to pay with Shop Pay

1. Ask Claude Duet for what you need, like "Order more shipping labels, same as last time."

2. Claude Duet finds the item and asks you to approve the purchase.

3. Click “Review in Shop Pay,” then approve the purchase.

4. Claude Duet pays with Shop Pay using a one-time card that is scoped to the approved amount.

## Current limitations

- Shop Pay is available only in Claude Duet, on Pro and Max plans in the US.

- Some sites can block Claude Duet from paying. If that happens, you may need to finish the purchase yourself.

## Frequently asked questions

### Can Claude Duet buy something without asking me?

No, Claude Duet is designed to ask before each purchase.

### Why can't I find Shop Pay in the connectors directory?

Shop Pay is built into Claude Duet, so you connect it there.

### Is Shop Pay the same as the Shopify connector?

No. The Shopify connector lets Claude work in your Shopify store, for example to manage products and orders. Shop Pay pays for purchases. You connect them separately.

### Who do I contact about a charge, a refund, or a problem with a purchase?

The store you bought from handles refunds, returns, and problems with an order. Contact the store directly. For questions about your Shop Pay account or a charge, contact **[Shop support](https://help.shop.app/en/shop/report-issue/contact-the-shop-support-team)**. For problems with Claude Duet itself, tell Claude Duet what happened in the chat and it passes your report to our team.

### How do I disconnect Shop Pay?

1. In Claude Duet, select your Claude Duet avatar.

2. Select payments, then choose Shop Pay.

3. Select "Disconnect".