Skip to main content

What is the Ultra plan?

This article explains what the Ultra plan includes, how much it costs, and how its usage limits work.

This article is about paid Ultra plans for individual consumers. If you're part of an organization looking to use Claude with your team, refer to Team and Enterprise plans.

Key benefits

  • More usage capacity: Get 10 times the Pro plan's usage every week.

  • No five-hour limit for verified accounts: Work at your own pace within your weekly limit. For more information, see What is a verified account?

  • Priority access: Be among the first to experience new models, features, and products.

  • Access to Claude Code: Use Claude Code for your terminal-based coding workflows with one unified subscription.

  • Longer, multi-step tasks: Hand Claude work like reports, spreadsheets, and presentations, and it keeps going in the background. Learn more in Claude Cowork and chat are one Claude.

  • Monthly API credits: Ultra plans include monthly credits for the Claude API. Learn more about monthly API credits for Max, Ultra, and Team plans.

What changed from Max 20x?

The Max 20x plan is now called the Ultra plan. Existing Max 20x subscribers move to Ultra automatically, with no price change.

Ultra includes 10 times the Pro plan’s usage every week and has no five-hour limit, for verified accounts.

How much does the Ultra plan cost?

The Ultra plan is available for $200 per month.

Note: This price is for web subscriptions only. Mobile pricing may vary depending on your app platform.

Price and plans are subject to change at Anthropic's discretion.

Billing information

  • The Ultra plan is currently available as a monthly subscription only.

  • When moving from an annual Pro plan to an Ultra plan, if the remaining balance on your annual Pro plan is greater than your Ultra plan price, you will receive a credit to your account for the remaining balance. This credit will be applied to future subscription costs.

    • To receive your credit, the billing address used to purchase your Ultra plan must be the same as your previous subscription’s billing address.

    • If your billing address has changed, you will need to cancel your Pro subscription and wait for the subscription end date before signing up for a new Ultra subscription with a new billing address.

    • If you subscribed through Google Play, you're charged the full price of your new plan when you upgrade. The unused value of your previous plan is converted into extra days on your new plan, so your renewal date will land a few days later than a full month.

Does the Ultra plan have any usage limits?

Yes. The Ultra plan includes 10 times the Pro plan's usage every week.

Verified Ultra accounts don't have a five-hour limit. If your account isn't verified yet, a temporary limit applies. For more information, see What is a verified account?

Ultra plans have a weekly usage limit that applies across all models, and a separate weekly limit for Fable.

Additional usage limits may apply to manage capacity and ensure fair access to all users. For example, we may limit your usage in other ways, such as weekly and monthly caps or model and feature usage, at our discretion. We don't guarantee uninterrupted service.

Note: If you have a limit reset, you can use it to reset your weekly usage limits back to full. Learn more about limit resets.

What is a verified Ultra account?

To help prevent fraud and abuse, we automatically verify Ultra accounts using factors like your account and payment history. Verified accounts don't have a five-hour limit.

If your account isn't verified yet, a temporary limit applies. We remove it automatically once your account is verified, so there's nothing you need to do. Verifying your phone number at checkout is a separate step and doesn't remove this limit.

To check, go to Settings > Usage. If you don't see a Current session bar, your account is verified.

Did this answer your question?