Skip to main content

Manage plugins, skills, and connectors from one Plugins page

Plugins, skills, and connectors are coming together in one Plugins experience. This article explains what's changing, which accounts are affected, and what you need to do. Most organizations don't need to do anything.

This change starts rolling out to Team plans on November 30, 2026, and reaches Enterprise plans in the following weeks. Free, Pro, Max, and Ultra plans have it now.

What's changing

You'll find, add, and manage plugins, skills, and connectors from one place. In the sidebar, what was previously Customize becomes Plugins, and one Plugins page replaces the separate Skills, Connectors, and Plugins tabs in Claude.

For users

  • New name: Customize now reads Plugins in the sidebar, the chat menu, and settings.

  • Your plugins first: Your plugins appear above the plugins you can browse. It includes plugins from your organization and plugins shared with you.

  • Quick filters: You can narrow the list to skills or connectors. Each card shows which type it is.

  • Categories: Browse plugins by topic, department, industry, or everyday life.

  • One detail page: Plugins and connectors open on the same page layout.

  • Directory labels: Public plugins show Verified or Community.

  • Skills work as plugins: To use a skill, click the “+” button or type “/” in chat. You can still share skills.

Your existing connectors, skills, and plugins stay installed. Removing a plugin that packages skills and a connector doesn't disconnect its connector, so you'll need to disconnect it separately.

For admins

  • Your controls: Most existing controls stay in place, with the changes below. Plugin and connector controls stay mostly separate in Organization settings.

  • Plugins and connectors keep separate pages: In Organization settings, Plugins & skills and Connectors become one Plugins group, with separate pages for plugins, connectors, policy, marketplaces, and requests.

  • Skills disabled setting: Starting November 30, if Skills are disabled for your organization, plugins are also blocked in the Claude Desktop app. This matches how Claude web and Claude Code work today.

Which accounts are affected

The timing depends on your plan. The new Plugins page is available on the web and in the Claude Desktop app.

Plan

When the change reaches you

Free, Pro, Max, and Ultra plans

Available now

Team plans

Rolling out gradually starting November 30

Enterprise plans

On by default, rolling out in the coming weeks

The change to the Skills-off rule applies to Team and Enterprise plans starting November 30.

What you need to do

Most users don't need to do anything. You will continue to be able to use your existing connectors, skills, and plugins that are already installed on your account.

Admins of organizations with Skills turned off need to turn on Skills before November 30 to keep plugins in Claude Desktop.

If you're a user

No action is needed. To find what you've already added:

  1. Click "Plugins" in the sidebar, or go to the Plugins page (claude.ai/plugins).

  2. Open Your plugins > Show all.

  3. Use the quick filters to show plugins that only contain skills or connectors.

If you're an admin on a Team or Enterprise plan

No action is needed if Skills are enabled for your organization.

If Skills are disabled for your organization, Plugins will stop working in Claude Desktop with this update given that Skills will become packaged into Plugins. Before November 30, choose whether to keep Plugins working on Claude Desktop:

  • To keep plugins available: Turn on Skills.

    • Note: This will be renamed to Plugins on November 30.

  • To block plugins: Leave Skills off. Plugins stop working in Claude Cowork and the Code tab starting November 30.

To enable Plugins, you'll need to be an owner:

  1. Go to Organization settings > Library > Policy. Turn on Cloud code execution and file creation if it's off. Plugins require it.

  2. Turn on Skills.

    • Note: This will be renamed to Plugins on November 30.

Important: If your organization uses the HIPAA configuration, your BAA doesn't cover connectors, plugins, or skills, including after an owner turns them on. Keep protected health information (PHI) out of them.

Did this answer your question?