Skip to main content

Run your endpoint detection and response (EDR) sensor in Claude Cowork on Claude Desktop

When Claude Cowork runs on a user's computer, either on its own or as part of the new unified Claude experience that brings chat and Cowork together, it runs shell commands and code in an isolated virtual machine (VM). The endpoint detection and response (EDR) sensor already on that computer can't see inside the VM. This article shows IT and security admins how to run the sensor inside the VM, so activity in the VM reports to the console your security team already uses.

Running an EDR sensor in Cowork is available in beta for Team and Enterprise plans. It’s available for Claude Desktop on macOS and Windows, and for Claude Desktop connected to Amazon Bedrock, Google Cloud Vertex AI, or Microsoft Foundry.

Important: This covers only the VM on the user's computer. Cowork sessions in the cloud run on Anthropic's servers, and you can't install a sensor there.

How it works

  1. Each time the Cowork VM starts, Claude Desktop copies your vendor's sensor package into the VM and checks its signature against the approved key of the vendor you named.

  2. If the signature is valid, Claude runs the vendor's install script inside the VM, at most once per VM start. If the setting isn't set, nothing is installed.

  3. The sensor connects to your vendor's cloud and reports activity, the same way it does from the rest of the computer. The sensor can send telemetry and data out of the VM, outside the Cowork network allowlist.

The VM starts the first time something needs it, usually when a user opens Cowork, and runs until Claude quits or the user signs out.

Supported vendors

Claude Desktop only installs a sensor package signed with the key of an approved EDR vendor.

Approved vendors:

  • AIR

  • CrowdStrike

  • Evoke Security

  • Kontext

  • Neo

  • Netzilo

  • Palo Alto Networks

  • Pluto Security

  • SentinelOne

  • Tanium

  • Upwind

  • Zscaler

If your vendor isn't listed, ask them to apply using the form in For EDR vendors below. If you have an Anthropic account team, let them know you need it.

Before you start

You'll need:

  • macOS: Claude Desktop 4.4212.0 or later

  • Windows: The .msix build of Claude Desktop, 4.4212.0 or later, on Windows 10 or 11 with hardware virtualization and the Virtual Machine Platform feature turned on

  • Device management: An MDM tool for macOS, or a way to set registry policy on Windows, such as Group Policy or Intune

Then follow your EDR vendor's setup guidance. Each vendor provides its own files and instructions.

Frequently asked questions

Does the integration cover Cowork sessions in the cloud?

No. Some Cowork tasks run in a cloud VM that Anthropic hosts, and your EDR sensor can't be installed there. The integration covers only the local VM on the user's computer.

What can the sensor see?

The sensor can see activity and content inside the VM, which can include prompts, files, and Claude's responses. It sends data to your EDR vendor. Anthropic doesn't receive or control that data.

Does the integration cost extra?

Anthropic doesn't charge extra for the integration during the beta. Your EDR vendor may charge for the sensor, so contact them for pricing details.

What happens if I remove the MDM settings?

Removing the settings doesn't remove a sensor that's already installed. Claude stops running the package at later VM starts.

How do sensor updates work?

Your vendor maintains the package. The signature covers only the package file, not updates the sensor downloads later. Signatures expire within two years, so you'll deploy a re-signed package from your vendor.

For EDR vendors

If you're an EDR vendor and want your sensor to run in the Cowork VM, apply to join the integration.

Terms

Your organization chooses the security vendor. Your organization uses the EDR Software under its own agreement with that vendor.

The EDR Software is a Third Party Feature under your agreement with Anthropic. It is not part of Anthropic's Services.

The EDR Software can see activity and content inside the virtual machine. This can include prompts, files and Claude's responses. It sends data to the vendor. Anthropic does not receive or control that data, and the vendor does not handle it on Anthropic's behalf.

Your organization is responsible for the EDR Software. This includes testing it before you deploy it and again after any update to Claude or to the EDR Software. Anthropic is not responsible for claims that arise from a failure to test.

Your organization is responsible for claims that arise from the EDR Software, as described in your agreement with Anthropic.

Did this answer your question?