Skip to main content

Get started with centralized management

Centralized management gives your parent organization its own admin console at admin.claude.com, where you manage company-wide settings such as single sign-on (SSO), directory sync, verified domains, and groups in one place. This article explains what changes when you enroll, how to enroll your parent organization, and how to use each part of the console.

Centralized management is available in beta on Enterprise plans.

How parent and child organizations work

Centralized management uses two terms throughout:

  • Parent organization: Represents your company and your commercial relationship with Anthropic. Company-wide settings live here, including identity providers, domain verification, and, where applicable, your Business Associate Agreement (BAA).

  • Child organization: An individual Claude organization under the parent, such as a Claude Enterprise organization, a Team plan, or a Claude Platform organization bought directly from Anthropic. Each one has its own users, admins, and settings.

Enrolling doesn't merge your child organizations. Each one stays a separate organization with a hard data boundary, and keeps its own users, roles, and projects.

Parent organization roles

Your parent organization gets two new roles to run the console. These roles are separate from child organization permissions.

Role

What they can do

Parent organization owner (new)

Everything at the parent level, including choosing who holds the owner and admin roles. Every parent organization needs at least one owner.

Parent organization admin (new)

Everything at the parent level except choosing owners and admins.

Child organization admin

Everything inside their own organization. They can't see or change parent-level settings, such as SSO enforcement.

A parent role doesn't add someone to a child organization or let them sign in to it. A parent owner or admin who needs to work in a child organization needs to be added like any other user. Parent owners and admins can audit configuration and view compliance data across child organizations through the API. Learn more in the API keys section below.

Controls that move to the parent organization

These controls already applied at the parent level, but you managed them from child organization admin settings. After you enroll, parent owners and admins manage them once for every organization, in the parent organization console.

Control

Now managed in

What it does

SSO and Require SSO

Identity providers and Domains

Sign-in for your verified domains, for Claude and Console. Require SSO is set per domain.

Directory sync (SCIM)

Identity providers

Provisions users and groups from your identity provider.

Domain verification

Domains

Verifies the email domains your users sign in with.

Connector domain restriction

Domains

Limits connectors on your domains to accounts in your enterprise.

Restrict organization creation

Organizations (Security section)

Blocks new organizations, including personal accounts, on your verified domains.

Compliance API keys

API keys

See, disable, and delete parent-level keys created from any child organization.

Groups

Groups

Directory groups synced from your identity provider, plus groups created by hand.

Invite organizations to the parent

Organizations

Self-serve for Claude Platform organizations and Team plans on a verified domain. For Claude Enterprise organizations, contact your account team.

Child organization admins keep everything inside their own organization: users, roles, organization settings, and organization-level security controls such as IP allowlisting and session duration.

New parent-level controls

Centralized management also adds controls that didn't exist before:

Control

Where

What it does

Organizations overview

Organizations

Shows every child organization in one place, with its type and ID

Parent organization roles

Admin roles

Assigns the parent owners and admins who manage company-wide settings

Multiple identity providers

Identity providers

Connects more than one SSO and SCIM configuration under one parent, with each domain routed to one or more of them

Split domains

Domains and Identity providers

Routes one domain to more than one identity provider for sign-in, and lets you choose who sees each identity provider at sign-in

Parent-level Compliance API keys

API keys

Creates parent-level keys from admin.claude.com. Child organizations can still create keys for their own organization

Group availability, which will let you choose which child organizations can see and use each group, isn’t available yet. Until it is, every Enterprise child organization admin can see every group under the parent.

Current limitations

These limits apply during the beta:

  • Child organization creation: New child organizations go through your account team. There’s no self-serve option.

  • Billing: Invoicing doesn't change when you enroll.

  • Cloud marketplace organizations: Claude Platform organizations bought through the AWS or Azure marketplace can't join a parent organization.

Two kinds of parent organization can't enroll:

  • Parent organizations with a HIPAA-enabled child organization

  • Parent organizations whose only child organizations are Team plans

Enroll your parent organization

An eligible admin of any child organization can start enrollment at admin.claude.com. Eligible admins are the Primary Owner of a Claude Enterprise or Team organization, and the Admins of a Console organization. Enrollment is a short approval flow in which every child organization signs off on who the parent organization admins will be. Everyone proposed who’s still eligible when enrollment completes becomes a parent organization owner. Owners can add admins afterward on the Admin roles page.

Warning: Enrollment can't be undone, and it can complete as soon as someone starts setup.

Before you start

If your network uses tenant restrictions, add the parent organization ID to your list of allowed organization IDs (the anthropic-allowed-org-ids header) before anyone starts setup, and keep the IDs already there. Without the parent ID, parent owners and admins on that network can't manage the parent console.

Copy the parent organization ID from Organization settings > Organization and access in Claude, or from Settings > Organization in Console. The child organizations you administer also need to be on the list, or setup may fail.

Complete setup

  1. Go to admin.claude.com and start setup. You see the child organizations you administer.

  2. Propose parent organization admins from those organizations. Search by name, email, or organization to find people. Starting setup counts as approval for the organizations you administer.

  3. If other child organizations remain, wait for their eligible admins to review the proposal. They can nominate admins from their own organizations, and approve. You can remind anyone who hasn't approved yet.

  4. When setup finishes, select "Done". The console opens on the Organizations page.

If you administer every organization under the parent, your parent organization is enrolled immediately. Otherwise, the last approval enrolls it. SSO, SCIM, verified domains, and security settings move to the parent, and each child organization keeps its own users, roles, and projects.

Changing the proposed admins asks every child organization to approve again. If an organization still hasn't approved after seven days, an eligible admin of another organization may be able to approve on its behalf.

Manage your parent organization

The console has a page for each area of your parent organization. Parent owners and admins can use all of them.

General

Change the parent organization's name here. The name appears wherever the parent is named, including the organization switcher. You can also find the parent organization ID on this page.

Organizations

This page lists every child organization under the parent, with its type (for example Claude Enterprise, Claude Team, or Claude Platform) and ID.

To bring an existing organization under your parent, select "Invite" under Merge organizations. Invites are self-serve for Claude Platform organizations and Team plans on one of your verified domains. To bring a Claude Enterprise organization under the parent, contact your account team.

Domains

This page holds the verified email domains for the parent, which every child organization shares. Each domain signs in through the identity provider you choose for it, or through several with split domains. A domain with no identity provider has no SSO sign-in.

To add and route a domain:

  1. Select "Add domain" and verify the domain. A verified domain can belong to only one parent organization.

  2. Select the pencil icon in the SSO sign-in at column.

  3. Select each identity provider the domain should sign in through, and clear any it should stop using.

  4. Select "Save.” The change applies to sign-in as soon as you save.

Turn on Restrict verified-domain connectors to your enterprise to stop Claude accounts outside your enterprise from connecting supported connectors, such as Google Drive, Gmail, Microsoft 365, and Slack, with an email on your domains.

Identity providers

This page lists each SSO and SCIM configuration connected to the parent, with its sign-in status, directory sync status, and domains. Open one to manage it:

  • Single sign-on: Select "Manage SSO" to open the setup portal and review or change the SAML or OIDC connection. Below that, choose who can sign in with this identity provider and whether it's shown on the sign-in page.

  • Directory sync: Select "Set up directory sync" to open the setup portal and connect SCIM. Once it's connected, select "Resync now" to pull the latest changes. The page lists the groups syncing from your directory.

  • Domains: Shows the verified domains that sign in here. Turn on Require SSO for Claude and Require SSO for Console to force SSO for those users. These settings apply per domain, and you can also change them on the Domains page.

To add, route, or remove an identity provider, learn more about setting up multiple identity providers and split domains.

API keys

This page shows parent-level keys, with each key's scopes, organization, creator, and creation date. Keys belong to the parent organization and stay active after the person who created them is removed from it. Keys scoped to a single child organization don't appear here. They stay in that organization's admin settings.

The Compliance API switch above the keys turns the Compliance API on or off for every organization under the parent. While it's off, existing API keys can't use compliance scopes.

Create a key

Creating keys requires at least one Claude Enterprise organization under the parent. Each key you create here works across every organization under the parent.

  1. Select "Create key.”

  2. Name the key and select its scopes. Compliance scopes, such as read:compliance_activities, give the key access to the Compliance API. If you don't see them, turn on the Compliance API switch first, which also turns on compliance event logging for every organization under the parent. Group scopes (read:rbac_groups and write:rbac_groups) let the key read or manage groups and their members.

  3. Select "Create.” A key with delete:compliance_user_data can permanently delete data in any organization under the parent, so you confirm it first.

  4. Select "Copy key" and store the key somewhere safe. You won't be able to view it again.

Manage keys

Select a key's actions menu to disable, re-enable, or delete it. A key you create here shows the parent organization's name in the Organization column. A key created from a child organization that works across every organization shows that organization's name with a warning icon. Those keys keep working, and you manage them here too.

Keys in child organizations

  • Child organization admins can still create keys scoped to their own organization.

  • They can't create a key that works across every organization, or turn one back on once it's disabled.

  • In Claude Enterprise organizations, primary owners can also create keys with read:org_audit or group scopes for their own organization. These keys still reach all of the parent's groups.

  • Keys scoped to one organization can't read sign-ins or other parent-level events, such as changes to Require SSO. To read those, use a key that works across every organization.

Security

On the Organizations page, under Security, turn on Restrict organization creation to stop anyone on your verified domains from creating a new organization, including a personal account. The Security page in the side menu lists each organization's HIPAA status.

Parent owners and admins also start a domain claim here, instead of from a child organization's settings. You choose one child organization for accounts to migrate to, and the claim covers every Free, Pro, Max, and Ultra account on the domains verified at that point. Each person chooses Bring what you can or Start fresh. Their personal account closes either way, and not everything can move (see What moves when you migrate). They need a seat in that organization to bring their data. Learn more about responding to an enterprise domain claim.

Session duration stays with each child organization during the beta, and each child organization keeps its own IP allowlist.

Tenant restrictions already apply to the parent console. If your network uses them, keep the parent organization ID from the General page on your list of allowed organization IDs, along with your child organization IDs, because the parent's ID doesn't cover them.

Groups

Groups are collections of users who share the same roles. They live at the parent, so one group can be given roles in any child organization. Child organization admins assign those roles inside their own organization.

  • The Groups tab shows every group under the parent, with its member count. You can filter by source and search by name.

  • Groups synced from your directory carry a SCIM badge. Open one to see its members. Its name and membership come from your identity provider.

  • Select "Add group" to create a group by hand. Open it to rename it, or to add and remove members by name or email.

  • Delete a group from its actions menu.

Note: Until group availability is available, every Enterprise child organization admin can see every group under the parent.

Admin roles

This page lists the people who administer the parent organization. Select "Add admin" to give someone a parent role.

Did this answer your question?