Some Claude products, including Claude Duet, can use a browser hosted by Anthropic to complete tasks at a user's direction. This is known as agentic browser use. This article explains how website owners can identify traffic from this type of agentic browser use and choose whether to allow it.
Agentic browser use is different from Anthropic's robots (crawlers and fetchers, including ClaudeBot, Claude-User, and Claude-SearchBot). To learn about those, see Does Anthropic crawl data from the web, and how can site owners block the crawler?
How to identify agentic browser traffic
User-Agent: Requests come from a real browser running on Anthropic's infrastructure. They carry the User-Agent header of the browser itself, with the addition of the token Claude-Agent to indicate that the browser is being driven by a hosted Claude agent.
For example:
Mozilla/5.0 (X11; Linux x86_64) AppleWebKit/537.36 (KHTML, like Gecko;
compatible; Claude-Agent/1.0) Chrome/154.0.0.0 Safari/537.36
Other parts of this string can change, so match on the Claude-Agent token rather than the full string.
IP addresses: This traffic comes from the IP addresses published at https://claude.com/.well-known/sail, listed under Claude-Agent. These addresses may change over time, so we recommend updating your rules from this file automatically rather than hardcoding them.
Anyone can send the same User-Agent header, so be sure to check that the traffic originated from one of the listed IPs before concluding that it is genuine. For technical details on the publication format and considerations around using it, see draft-kelley-webbotauth-sail-00. This is not yet a standard, so it may evolve over time.
Allowing or disallowing this traffic will control whether your users can ask their Claude services that leverage this type of agentic browser use to complete tasks on your website. Your preferences for Anthropic's robots (crawlers and fetchers) are independent and you can manage them separately.
