Skip to main content

Review your organization's security posture with the security center

The security center is a page in Organization settings for Claude Enterprise. It shows how your organization's Claude settings compare with Anthropic's recommended configuration across chats, Claude Cowork, and Claude Code, so your security and IT teams can review them in one place. It also shows which settings are new or recently changed.

For each control, the security center shows the current value, the recommended value where there is one, whether the control passed, and where to change the setting. It's built for the people who own your organization's Claude configuration: Claude Owners, and the IT and security teams who review how Claude is set up.

Open the security center

  1. In Claude, open your account menu and choose “Organization settings.”

  2. Select “Security posture.”

What the page shows

  • Control groups: controls are grouped into Org, chats, Cowork, and Claude Code, each with its own count of controls that passed. Each group covers both Organization settings and settings you manage through device management or Claude Code managed settings.

  • For each security control: its current value, its recommended value where there is one, and its status: Passed (matches the recommendation), Failed (doesn't match, with why it matters and where to change it), Not attested (needs a person to confirm it), or Shown for information (reported, not judged).

  • Trends over time: how your results have moved.

  • New and recently changed: markers on controls that were recently added or whose value recently changed.

Additional capabilities

  • Adoption and activity: figures on how your members use Claude, shown beside the controls.

  • Roles and connectors: what each of your custom roles allows across connectors and Claude features. Custom roles apply only to members whose role type is Custom.

  • Attestation: for controls the security center can't check, such as settings in your device management tool or network proxy, record the current state of each control, accept risks, and flag issues in one place. Security center shows who attested and when.

  • Download a report: in a web browser, select "Download report" and save it as a PDF to share with auditors. It marks which controls were checked automatically and which an Owner confirmed, and it isn't a security certification.

  • Compliance API and programmatic data: when Compliance API is enabled, you can read the data programmatically to bring it into your security tools. When a control's status changes, an event is sent to your organization's activity feed.

Frequently asked questions

Does the security center change any of my settings?

No. It's view-only. You change each setting on its own page in Organization settings.

Why does a control say "Check manually?"

The setting is managed outside Claude's admin settings, for example in your device management tool or Claude Code managed settings, so the security center can't read it. You can attest to it instead.

Who can see the security center?

Owners and the Primary Owner can open it, as can users whose custom role includes Security posture access through role-based access control (RBAC). Some organizations, including HIPAA-ready ones, can't give Security posture access through custom roles.

Important: Security center is guidance, not a guarantee. Its checks compare your settings with Anthropic's recommended configuration, and neither the page nor its PDF report is a security certification. Results Claude checks automatically are labeled separately from controls confirmed manually.

Did this answer your question?