Skip to main content

Track spend by cost code with project tags

This article explains how to tag projects with the codes your organization already uses, such as a work breakdown structure (WBS) code, charge code, or client-matter number. You can then see most spend in those projects by tag, in your organization settings or through the API.

Project tags are available in beta on Claude Enterprise plans. They aren't available to organizations with a HIPAA configuration, customer-managed encryption keys (CMEK), zero data retention (ZDR), including ZDR for Claude Code, minimal data retention, or data stored outside the US. They also aren't available to organizations that route Claude Desktop through their own model provider.

Important: Project tags only work inside projects. Work outside a project doesn't get a tag.

How project tags work

Project tags use two pieces:

  • Tag: The category you report on, like cost_code or client_matter.

  • Value: The code itself, like CC-1042.

An owner creates the tag and its values, and anyone who can edit a project can set the value for that project. Each tag holds one value per project, and a project can have up to 16 tags.

Before you begin

  • Role required to create tags and manage their values: Primary Owner, Owner, or a custom role with Owner access

  • Role required to set a project's tags: "Can edit" access to the project

  • Role required to view spend by tag: Primary Owner, Owner, or a custom role with Analytics view and Billing view access

  • Role required to create API keys: Primary Owner

Where project tags apply

Where the work happens

Is spend reported by project?

Chat in a project

Yes

The unified chat and Cowork experience in a project

Yes

Cowork task on your computer

Yes. Update to Claude Desktop 3.6556.1 or later and pick one project for the task.

The new version of projects (beta)

Yes, with limits

Claude Code in your terminal or on desktop

Yes, after you set the project for Claude Code. Requires Claude Code 2.1.305 or later, or Claude Desktop 3.6556.1 or later.

Project tags don't apply to:

  • Claude Code on the web, except in projects on the new version

  • Claude for Office

  • Claude in Chrome

  • Claude Design

  • Claude in Slack and Microsoft Teams

  • Artifacts

  • Voice mode

  • The Claude API or the Claude Console

  • Claude Code through Amazon Bedrock, Google Cloud Vertex AI, a gateway, or an API key

Set up project tags

Project tags are on automatically for eligible organizations, with no setting to turn on. To get started, create a tag.

Create a tag and add its values

Owners can follow these steps to create a tag:

  1. Click "Create tag."

  2. Enter a name, like cost_code. Names are lowercase with no spaces, and you can't change a name later.

  3. Under Allowed values, select "Predefined values only" to have users choose from your list, or "Any value" to let them enter their own.

  4. If you selected "Predefined values only," add your list under Values. Enter one value per line, or add a CSV file with a single column with value as the header.

  5. (Optional) Turn on the "Required" toggle to make users set a value on new projects.

  6. Click "Continue."

To add values later, open the tag on the Project tags page and click "Add values" or "Import CSV."

Note: Tag names and values are visible to all users in your organization, so keep sensitive information out of them.

Add a tag to a project

Anyone with "Can edit" access can add a tag to a project:

  1. Open the project.

  2. Under Tags, click "Add tag."

  3. Select the tag, then pick or enter a value.

Note: Tag names and values are visible to all users in your organization, so keep sensitive information out of them.

Set the project for Claude Code

Claude Code doesn't have a project picker, so users set the project in a settings file. If no project is set, Claude Code usage isn't tagged and there's no warning, so let your users know.

  1. Open the project in Claude and copy the ID that follows /project/ in its URL, stopping at any question mark.

  2. Open .claude/settings.json in a repository, or ~/.claude/settings.json to apply it across repositories.

  3. Add the line below, using your project ID.

  4. If you used a repository's settings file, trust the folder when Claude Code asks. The setting takes effect after that.

{ "attributionProject": "PROJECT_ID" }

Warning: Make sure the file stays valid JSON. A stray comma can break Claude Code on that computer.

View spend by tag

Primary Owners, Owners, and custom roles with Analytics view and Billing view access can view spend by tag:

  1. Navigate to Organization settings > Usage > Spend by project.

  2. Use the "Group by" menu to select your tag.

  3. Use the "Period" and "Product" menus to narrow the results.

Data runs through the end of yesterday (UTC). To download the results, click "Export CSV."

Note: The names of private projects are shown as “Private project” on this page and in the CSV. The Analytics dashboard, the Analytics API, and the Compliance API still show their real names.

Keep these points in mind when you read the numbers:

  • Add tags before work starts. Spend only counts toward a tag once the tag takes effect, which takes about two hours. Earlier spend in that project doesn’t count toward it.

  • Projects with no usage won’t appear. A project shows up after it’s been used in the dates you pick.

  • Reporting starts when project tags become available to your organization. Don't treat earlier dates as the full history.

  • New tags take about two hours to show up. Usage during that window may stay under the previous tag or no tag.

  • Changing a tag doesn't change past spend. Usage stays under whatever tag the project had at the time.

  • Spend outside a project shows as "Not in a project." This includes Claude Code sessions with no project set. Spend in a project with no value for the tag shows as "No tag value."

  • Amounts may not match your invoice. They're shown after your discount and before credits, and recent numbers can change until about a week after month end.

  • Usage covered by seats isn't counted. A project used mostly on seats may show little or no spend.

Manage tags and pull spend with the APIs

You can set tags and pull spend from your own systems. Both APIs are in beta, so paths and names may change. Your Primary Owner creates API keys in Organization settings > Organization > API.

Set tags with the Admin API

Create a key with the read:project_tags and write:project_tags scopes. The Admin API can list your tags, add values to a tag's list, and set a project's tags. It can't create tags, archive values, or create projects.

POST /v1/organizations/apps/projects/claude_proj_.../tags

Header: anthropic-beta: ce-project-tags-2026-10-09

Body: {"tags": {"cost_code": "CC-1042"}}

The Admin API uses the claude_proj_ ID, not the ID in the project's URL. To list IDs, call GET /v1/organizations/analytics/apps/chat/projects?date=YYYY-MM-DD with a date at least one day old. It only returns projects that had chat activity on that date. This call needs the read:analytics scope, so turn on the Analytics API and add that scope to your key.

Pull spend with usage and cost reports

Turn on the Analytics API and create a key with the read:analytics scope. Daily buckets cover up to 31 days per call, so use them to pull a full month.

GET /v1/organizations/analytics/cost?starting_at=...&ending_at=...&time_bucket_width=1d&group_by[]=tags.claude_project[cost_code]&limit=1000

Header: anthropic-beta: analytics-usage-cost-2026-08-24
  • Amounts are in cents, can include fractions of a cent, and already include your discount, but may not match your invoice.

  • Each call returns up to 1000 rows. If has_more is true, keep paging or your totals will come up short.

  • Tag filter text travels in the URL, so it may appear in request logs.

Current limitations

  • Sharing: Tag names and values are visible to all users in your organization, so keep sensitive information out of them.

  • Editing: Anyone who can edit a project can change its tags, and can clear one unless it's required. You can't lock a tag.

  • Required tags: These only apply to new projects created on the web, so existing projects aren't affected. On the web, a required tag's value can be changed but not removed. The Admin API can still remove it.

  • Characters: Values can be up to 256 characters and can include spaces and commas. Values that rely on invisible characters, like combined emoji or some Persian or Sinhala words, are rejected.

  • Not included in this beta: Tags on a single chat or session, splitting spend across tags, renaming tags or values, and spend limits by tag.

  • The new version of projects: Only the project’s creator can tag it. Upgrading a project copies its tags, but projects upgraded on or before November 30, 2026 may need them added again. They show as “Private project” in the Spend by project section of Organization settings > Usage. The Admin API and organizations that require trusted devices can’t tag them yet.

Frequently asked questions

Can a project have more than one tag?

Yes, using separate tags like cost_center and client_matter, up to 16 per project. Each tag holds one value, so a project's spend can't be split across two values of the same tag.

Does Claude check our tag values?

No. A list limits what users can pick, but values aren't checked against your finance systems.

How do I turn off project tags?

Project tags don't change anything until an Owner creates a tag. To turn them off, reach out to your account team.

Did this answer your question?