Skip to main content

Track spend by cost code with project tags

This article explains how to tag projects, chats, and sessions with the codes your organization already uses, such as a work breakdown structure (WBS) code, charge code, or client-matter number. You can then see most spend by tag, in your organization settings or through the API.

Tags on projects, chats, and sessions are available on Claude Enterprise plans. They aren't available to organizations with a HIPAA configuration, customer-managed encryption keys (CMEK), zero data retention (ZDR), including ZDR for Claude Code, minimal data retention, FERPA, Access Transparency, or data stored outside the US. They also aren't available to organizations that route Claude Desktop through their own model provider.

Important: Work in a project uses the project's tags. Work outside a project can be tagged on the chat or session.

How project tags work

Project tags use two pieces:

  • Tag: The category you report on, like cost_code or client_matter.

  • Value: The code itself, like CC-1042.

An owner creates the tag and its values, and anyone who can edit a project can set the value for that project. Each tag holds one value per project, and a project can have up to 16 tags.

Before you begin

  • Role required to create tags and manage their values: Primary Owner, Owner, or a custom role with Owner access or with Tags set to "Can manage"

  • Role required to set a project's tags: "Can edit" access to the project

  • Role required to view spend by tag: Primary Owner, Owner, or a custom role with Analytics view and Billing view access

  • Role required to create API keys: Primary Owner

Where project tags apply

Where the work happens

Is spend reported by project?

Chat in a project

Yes

The unified chat and Cowork experience in a project

Yes

Cowork task on your computer

Yes. Update to Claude Desktop 3.6556.1 or later and pick one project for the task.

The new version of projects (beta)

Yes, with limits

Claude Code in your terminal or on desktop

Yes, after you set the project for Claude Code. Requires Claude Code 2.1.305 or later (2.1.318 for the new version of projects), or Claude Desktop 3.6556.1 or later.

Project tags don't apply to:

  • Claude Code on the web, except in projects on the new version

  • Claude for Office

  • Claude in Chrome

  • Claude Design

  • Claude in Slack and Microsoft Teams

  • Claude Meetings

  • Artifacts

  • Voice mode

  • The Claude API or the Claude Console

  • Claude Code through Amazon Bedrock, Google Cloud Vertex AI, a gateway, or an API key

Set up project tags

Project tags are on automatically for eligible organizations, with no setting to turn on. To get started, create a tag.

Create a tag and add its values

Owners can follow these steps to create a tag:

  1. Click "Create tag."

  2. Enter a name, like cost_code. Names are lowercase with no spaces, and you can't change a name later. Claude shows cost_code as "Cost code," but CSV files and the APIs use the name you entered.

  3. Under Allowed values, select "Predefined values only" to have users choose from your list, or "Any value" to let them enter their own.

  4. If you selected "Predefined values only," add your list under Values. Enter one value per line, or add a CSV file with a single column with value as the header.

  5. (Optional) Set Projects to "Required" to make users set a value on new projects.

  6. (Optional) Set Chats and sessions to "Optional" to allow the tag on chats and sessions, or "Required" to make users set a value on new ones.

  7. Click "Continue."

To add values later, open the tag on the Tags page and click "Add values" or "Import CSV."

Note: Tag names and values are visible to all users in your organization, so keep sensitive information out of them.

Add a tag to a project

Anyone with "Can edit" access can add a tag to a project:

  1. Open the project.

  2. Under Tags, click "Add tag."

  3. Select the tag, then pick or enter a value.

Note: Tag names and values are visible to all users in your organization, so keep sensitive information out of them.

Tag a chat or session

To allow a tag on chats, Owners can follow these steps. It's off by default.

  1. Open the tag's Tag settings.

  2. Set Chats and sessions to "Optional." To make users set a value on new chats and sessions, select "Required" instead. The tag must be set to "Predefined values only."

To add a tag:

  1. In the message box, click "+" and select "Tags."

    1. In a chat or a new Cowork task, you can also type /tags.

    2. In a Cowork task that's already running, add tags from the menu on the task's name.

    3. In the Claude Code terminal or VS Code (2.1.345 or later), type /tags.

  2. Pick a value.

A chat can have up to five tags, with one value each. A tag applies from your next message. If Claude is still working when you change a tag, the rest of that work may count under the new tag, so wait until it finishes.

In the terminal, a conversation's tags come back when you resume it on the same computer (Claude Code 2.1.346 or later). On earlier versions or in a new conversation, run /tags again. In VS Code, run it again after you reload the window. If /tags isn't available, restart Claude Code, or in VS Code, run Developer: Reload Window. /tags and /project need feature-flag fetching, so they don't appear when telemetry is turned off.

If a tag allows any value, you can type one on web and desktop. Admins in your organization can see it, and it stays even if you remove the tag or the chat is deleted, so don't include sensitive information.

Tags work on:

  • Chats outside projects on web and desktop, including Research

  • Claude Code in your terminal, on the web, in VS Code (2.1.345 or later), in the desktop Code tab (sessions on your computer need Claude Desktop 19.9903.0 or later), and in routines

  • Cowork, in the cloud or on your computer

Tags don't work on:

  • Chats in a project, and Claude Code with a project set. These use the project's tags.

  • Incognito chats and Claude Mobile

  • Remote Control, self-hosted runners, and Cowork scheduled tasks in the cloud

  • Everything listed under "Project tags don't apply to," other than Claude Code on the web

Set the project for Claude Code

In Claude Code 2.1.345 or later, sign in with your Claude account on your own computer. Then, run /project with the project's ID or URL to set it until Claude Code restarts. In the terminal, add --save to keep it for that folder. A project your admin set with attributionProject can't be changed this way.

Claude Code and Cowork usage on your own computer only counts toward a project you can open. If a shared settings file names a private project, share the project with everyone who uses it, or use a separate project just for tracking spend. Anyone you share a project with can see its contents. If someone can't open the project, their usage shows as "Not in a project," or as "No tag" when grouped by a tag.

You can also set it in a settings file, using the steps below. If no project or tag is set, Claude Code usage isn't tagged. There's no warning unless your organization requires a tag, so let your users know.

  1. Open the project in Claude and copy the ID that follows /project/ in its URL, stopping at any question mark.

  2. Open .claude/settings.json in a repository, or ~/.claude/settings.json to apply it across repositories.

  3. Add the line below, using your project ID.

  4. If you used a repository's settings file, trust the folder when Claude Code asks. The setting takes effect after that.

{ "attributionProject": "PROJECT_ID" }

Warning: Make sure the file stays valid JSON. A stray comma can break Claude Code on that computer.

View spend by tag

Primary Owners, Owners, and custom roles with Analytics view and Billing view access can view spend by tag:

  1. Navigate to Organization settings > Spend > Usage > Spend by tag.

  2. Use the "Group by" menu to select your tag. Each value shows its split between projects and chats and sessions

  3. Use the "Period" and "Product" menus to narrow the results.

Data runs through the end of yesterday (UTC). To download the results, click "Export CSV."

Note: The names of private projects are shown as “Private project” on this page and in the CSV. For classic projects, the Analytics dashboard, the Analytics API, and the Compliance API still show their real names.

Keep these points in mind when you read the numbers:

  • Add tags before work starts. Spend only counts toward a tag from the time it's added. Earlier spend in that project doesn’t count toward it.

  • Projects with no usage won’t appear. A project shows up after it’s been used in the dates you pick.

  • Reporting starts when project tags become available to your organization. Don't treat earlier dates as the full history.

  • Recent usage can show under the previous tag or none. This is usually corrected within a few days.

  • Changing a tag doesn't change past spend. Usage stays under whatever tag the project had at the time.

  • Grouped by project, spend outside a project shows as "Not in a project." Grouped by a tag, spend with no value shows as "No tag."

  • Amounts may not match your invoice. They're shown after your discount and before credits. Past months can still change.

  • Usage covered by seats isn't counted. A project used mostly on seats may show little or no spend.

Manage tags and pull spend with the APIs

You can set tags and pull spend from your own systems. Both APIs are in beta, so paths and names may change. Your Primary Owner creates API keys in Organization settings > Organization > API.

Set tags with the Admin API

Create a key with the read:project_tags and write:project_tags scopes. The Admin API can list your tags, add values to a tag's list, and set a project's tags. It can't create tags, archive values, or create projects.

POST /v1/organizations/apps/projects/claude_proj_.../tags

Header: anthropic-version: 2026-10-21

Header: anthropic-beta: ce-project-tags-2026-10-09

Body: {"tags": {"cost_code": "CC-1042"}}

The Admin API uses the claude_proj_ ID, not the ID in the project's URL. For the new version, use the chan_ ID from the URL. To list IDs, call GET /v1/organizations/analytics/apps/chat/projects?date=YYYY-MM-DD with a date at least one day old. It only returns projects that had chat activity on that date. This call needs the read:analytics scope, so turn on the Analytics API and add that scope to your key. For the full guide, see Classify Claude Enterprise usage and cost with project tags.

Pull spend with usage and cost reports

Turn on the Analytics API and create a key with the read:analytics scope. Daily buckets cover up to 31 days per call, so use them to pull a full month. For the full guide, see Report usage and cost by project and project tag.

GET /v1/organizations/analytics/cost?starting_at=...&ending_at=...&time_bucket_width=1d&group_by[]=tags.claude_project[cost_code]&limit=1000

Header: anthropic-version: 2026-10-21

Header: anthropic-beta: analytics-usage-cost-2026-08-24
  • To group by a tag across projects, chats, and sessions, use tags.claude_apps[cost_code]. tags.claude_project[cost_code] only counts projects.

  • Amounts are in cents, can include fractions of a cent, and already include your discount, but may not match your invoice.

  • Each call returns up to 1000 rows. If has_more is true, keep paging or your totals will come up short.

  • Tag filter text travels in the URL, so it may appear in request logs.

Current limitations

  • Sharing: Tag names and values are visible to all users in your organization, so keep sensitive information out of them.

  • Editing: Anyone who can edit a project can change its tags, and can clear one unless it's required. You can't lock a tag.

  • Required tags: For projects, these only apply to new ones created on the web, so existing projects aren't affected. On the web, a required tag's value can be changed but not removed. The Admin API can still remove it. You can require up to five tags on chats and sessions, and each must be set to "Predefined values only." Claude asks for a value before the first message of a new chat, Cowork task, or Claude Code session (2.1.345 or later in the terminal and VS Code), or when someone creates a routine. It doesn't ask in existing chats or in projects. It's a prompt, not a block, so some work can still go untagged. This includes work in Claude Mobile, Claude for Office, Claude in Chrome, voice mode, incognito chats, the Claude API, Remote Control, background sessions, Cowork scheduled tasks, and earlier versions of Claude Code.

  • Characters: Values can be up to 256 characters and can include spaces and commas. Values that rely on invisible characters, like combined emoji or some Persian or Sinhala words, are rejected.

  • Self-reported: People choose the project or tag for their work. Claude doesn't check that the work belongs to it.

  • Chat tags: Some background work isn't tagged, and organization and personal data exports may not include chat tags yet. If a tag can't be checked in time, the message still sends without it, and that usage can't be tagged later.

  • Research: Part of each Research run's cost isn't tagged. The chat's own messages still count under its project or tags.

  • Not included: Splitting spend across tags, renaming tags or values, and spend limits by tag.

  • The new version of projects: Only the project's creator or an Admin API key can tag it. Upgrading a project copies its tags, but projects upgraded on or before November 30, 2026 may need them added again. They show as "Private project" in the Spend by tag section of Organization settings > Spend > Usage unless your whole organization can open them. Projects protected with trusted devices can't be tagged yet.

Frequently asked questions

Can a project have more than one tag?

Yes, using separate tags like cost_center and client_matter, up to 16 per project. Each tag holds one value, so a project's spend can't be split across two values of the same tag.

Does Claude check our tag values?

No. A list limits what users can pick, but values aren't checked against your finance systems.

How do I turn off project tags?

Project tags don't change anything until an Owner creates a tag. To turn them off, reach out to your account team.

Did this answer your question?