Skip to main content

Get started with Claude Sheets

Claude Sheets is a spreadsheet built into Claude. Ask for a tracker, budget, or model, and Claude builds a working sheet that you, your team, and Claude can edit together. This guide covers creating a sheet, working in it with Claude, importing and exporting data, and sharing it.

Claude Sheets is available in beta on Pro, Max, Ultra, Team, and Enterprise plans. It’s on by default on Team plans. On Enterprise plans, it’s off by default until it’s turned on in Organization settings > Artifacts.

How Claude Sheets works

A sheet is an artifact that you and Claude edit in the same cells. Claude can add tabs, write formulas that work across tabs, apply formatting and conditional formatting, and add dropdowns, checkboxes, and charts. Formulas stay in the cells, so you can see and check how each number was calculated.

When Claude changes a sheet, each edit is outlined as it lands, so you can see what changed. When other people are in the sheet, you all work in the same cells at the same time.

Every sheet you create is saved in the Artifacts tab. Learn more about artifacts and how to use them.

How Claude Sheets differs from Claude for Excel

Claude Sheets puts a spreadsheet inside Claude. Claude for Excel and Claude for Google Workspace bring Claude to the files you already keep in those apps.

Use Claude Sheets for trackers, budgets, plans, and models that you and your team build and update with Claude. If your file has to stay in Excel or Google Sheets, use Claude for Excel or Claude for Google Workspace there. You can also import the file into Claude Sheets, and export it as .xlsx.

Create a sheet

From a chat

Ask Claude for a sheet in any chat. For example:

  • “Build a campaign tracker with owners, dates, and status.”

  • “Make a hiring budget by team and quarter.”

  • “Forecast next quarter from these deals and flag what’s at risk.”

From the Artifacts tab

  1. Go to the Artifacts tab. If you have the new look, open "Library" and click "New" instead.

  2. Select the “Sheets” tile.

  3. Describe the sheet you want, or start with a blank sheet.

Tips for better results

Say what the sheet is for and what you want to track. If you already have the numbers, give them to Claude so the sheet is built from your own data.

Work in your sheet

  • Ask Claude: Ask for changes, like “Add a column for budget remaining” or “Highlight anything that’s overdue.”

  • Ask about a range: Select cells and ask Claude about them, like “Why is this total higher than last month?”

  • Edit directly: Type in cells, write formulas, and format your data yourself. Claude Sheets includes over 250 functions.

  • Comment: Add comments on cells for your team.

Edit your sheet yourself

You can do everyday spreadsheet work without asking Claude:

  • Sort: Right-click a cell and open the sort menu. To sort by several columns, select “Custom sort.” You can sort for yourself or for all users of the sheet.

  • Filter: Right-click a cell in a table and select “Filter.” You can filter for yourself or for all users of the sheet.

  • Find and replace: Press Ctrl+H (Cmd+Shift+H on Mac) to find and replace text in the current tab or in the selected cells. Formula results, dropdowns, and checkboxes can’t be changed this way.

  • Charts: Select cells with numbers, then select “Insert chart” in the toolbar, or right-click and select “Make chart.” Pick a chart type to add it to your sheet.

  • Conditional formatting: Select cells, then select “Conditional formatting” in the toolbar or the right-click menu to color cells by a rule.

  • People: On Team and Enterprise plans, type @ in a cell, then select a person from your organization. A cell can hold several people: click the cell to add more.

  • Dropdowns, checkboxes, and dates: Right-click a cell, select “Insert,” then select “Dropdown,” “Checkbox,” or “Date.” Double-click a date to change it in a date picker, unless a formula calculates it.

  • Rows and columns: Right-click a row number or column letter to freeze, group, move, or resize it. To merge cells, select them, right-click, and select “Merge cells.”

  • Number formats: Select “Number format” in the toolbar to show numbers as currency, percentages, dates, and more.

  • Tables: When Claude Sheets recognizes a block of cells with a header row as a table, it gives the block a table look and keeps the header in view as you scroll.

  • Cell history: Right-click a cell and select “View history” to see recent edits to that cell or its row, who made them, and when.

  • Keyboard shortcuts: With a cell selected, press Ctrl+/ (Cmd+/ on Mac) to see the full list.

Ask Claude from inside the sheet

If you can edit a sheet, you don’t need the chat for every change:

  • Write a formula in plain words: Type = in a cell and describe what you want, then select “Write this formula.” Select “Keep” or “Discard” when you see the result. For something simple, like “=sum B2 to B5,” the formula may appear right away, and you can select it.

  • Fix an error: Select a cell that shows an error, then select “Fix with Claude.” Select “Keep” or “Discard” when you see the fix. If you see “Ask Claude to fix” instead, it opens the chat.

  • Describe a chart: Select your data, select “Insert chart,” describe the chart you want, and select “Make this chart.”

  • Describe a rule: Select “Conditional formatting,” type a rule like “red if over budget,” and select “Write rules.”

  • Describe a filter: Right-click a cell in a table, select “Filter,” and type which rows to show, like “overdue” or “top 10 by revenue.”

  • Ask about cells: Select cells, right-click, and select “Ask Claude.”

  • Send a comment to Claude: When you write a comment, make sure “Send to Claude” is checked.

Note: When Claude does the work, it counts toward usage limits. On Team and Enterprise plans, an admin can turn off Sheets in Organization settings > Capabilities. Some options, including comments, aren’t available to people from outside your organization.

Undo Claude’s changes

When Claude finishes, a card says what Claude updated. If it shows “Undo,” select it to take back only that change. The card goes away a few seconds after you’re back in the sheet, or as soon as you work in the cells. After that, use Version history to restore an earlier version, which also removes edits made after it.

Import and export

To bring data into a sheet, you can:

  • Import a CSV file

  • Import from Google Sheets

  • Import from Excel

  • Start from a blank sheet

Pasting from Excel or Google Sheets is also available. To download a sheet, export it as an .xlsx or CSV file. To continue working in another tool, use "Send to."

Share a sheet

Sheets start private to you. To share one, open it and click "Share." People you share it with who have “Can edit” access can work on it alongside you and Claude. People from outside your organization can’t add comments. With “Anyone with the link,” the sheet opens only for people signed in to Claude, who can only view it. Learn more about sharing artifacts.

Usage

Claude Sheets counts toward your plan’s usage limits, like the rest of your work with Claude. Learn more about how usage and length limits work.

Turn on Claude Sheets for your organization

This section is for Owners and Primary Owners on Team and Enterprise plans.

Turn Claude Sheets on or off in Organization settings > Artifacts, under Templates. It’s on by default on Team plans and off by default on Enterprise plans. Artifacts must also be on for your organization. On Enterprise plans, once Claude Sheets is on, custom roles can limit it to specific groups. Learn more in the Artifacts admin guide for Team and Enterprise plans.

Current limitations

Claude Sheets is in beta and covers common spreadsheet work. We’re adding more over time.

  • Size: A sheet can hold over 500,000 filled cells.

  • Charts: Bar, line, and pie charts are available, as well as a wide range of other chart types Claude can generate.

  • Features not available yet: Multi-select dropdowns, and PDF export.

  • Excel features not supported: Macros, VBA, Power Query, DAX, and print layout.

  • Live data: Sheets can’t pull live data from connected apps, and docs, decks, and dashboards can’t use a sheet as a data source.

  • Platforms: Web, desktop, Claude for iOS, and Claude for Android.

  • Data controls: Claude Sheets is a beta product. It isn’t yet available to organizations with HIPAA-ready configurations. In organizations with zero data retention (ZDR) for Claude Code, Claude Sheets is available in chat and Cowork, and isn't covered by zero data retention. It isn't available in Claude Code.

Did this answer your question?