Skip to main content

Get started with Claude Whiteboards

Claude Whiteboards is a shared board for thinking through ideas with Claude. Talk, type, or sketch, and Claude organizes your ideas into diagrams, flows, and groups on the board. This guide covers starting a whiteboard, working on it with Claude and your team, using it in a call, and turning it into a doc or deck.

Claude Whiteboards is available in beta on Pro, Max, Ultra, Team, and Enterprise plans on web, Claude Desktop, and Claude Mobile. It’s on by default on Team plans. On Enterprise plans, it’s off by default until it’s turned on in Organization settings > Artifacts.

Claude Whiteboards isn't available in Claude for Teachers yet.

How Claude Whiteboards works

A whiteboard is an artifact that you, your team, and Claude work on together. Claude draws what you describe using shapes, arrows, and sections, and anyone on the board can rearrange what’s there.

A board is useful before you know what the final version should be: planning a launch, laying out the options for a decision, or running a retro. When the structure is settled, Claude can turn the board into a doc or deck.

Every whiteboard you create is saved in the Artifacts tab. Learn more about artifacts and how to use them.

Start a whiteboard

From a chat

Ask Claude for a whiteboard in any chat. For example:

  • “Start a whiteboard to plan our product launch.”

  • “Put the options for this decision on a whiteboard, with the trade-offs of each.”

  • “Map this process on a whiteboard from start to finish.”

From the Artifacts tab

  1. Go to the Artifacts tab. If you have the new look, open "Library," click "New," and select "More."

  2. Select the Whiteboards tile. The tile is labeled “Whiteboard.”

  3. Describe what you want to work through, or dictate it into the chat box and send it.

Say it out loud

Dictate a brain dump, like a plan, a list of options, or a messy process. Claude groups related ideas, puts steps in order, and connects the ones that depend on each other. You can also type or sketch. To dictate, select the microphone next to the send button in the chat box. To stop, select the microphone again or press Escape, and your words stay in the box. Select the send button or press Return to send them to Claude.

Dictation follows your browser’s language and works in Amharic, Chinese (Simplified), Czech, Danish, Dutch, English, French, German, Greek, Hebrew, Hindi, Indonesian, Italian, Japanese, Korean, Norwegian, Polish, Portuguese, Russian, Spanish, Swahili, Swedish, Thai, Turkish, and Ukrainian.

Work on the board with Claude

  • Reorganize the board: Ask Claude to regroup the board by theme or turn it into a timeline.

  • Find the gaps: Ask what’s missing between two steps. Claude adds its suggestions to the board for you to check.

  • Focus on one area: Drag across a region of the board to ask Claude about just that part.

Work on it together

Everyone on a board works on it live and can rearrange what’s there. To see what a teammate is looking at, follow them around the board.

To bring people onto a board, open it and click "Share." People outside your organization can join if you invite them by email. On Team and Enterprise plans, Email invitations outside your organization needs to be on in Organization settings > Artifacts. Learn more about sharing artifacts.

Turn your board into something else

When the thinking is done, ask Claude to turn the board into a doc or deck. For example: "Turn this board into a project plan." To continue working in another tool, use "Send to." You can send a board to Lucid, Miro, and Zoho Vani, and we’re adding more over time. To save a board as a file, click "Share," go to "Export," and choose PNG. You can add pictures and videos to a board, but you can’t import a board from a file.

Usage

Claude Whiteboards counts toward your plan’s usage limits, like the rest of your work with Claude.

Current limitations

Claude Whiteboards is in beta. At launch:

  • Connected apps: Claude works from what’s on the board and doesn’t use context from your connected apps.

  • Data controls: Claude Whiteboards isn’t available to organizations with HIPAA-ready configurations. In organizations with zero data retention for Claude Code, it’s available in chat and Cowork, isn’t covered by zero data retention, and isn’t available in Claude Code.

Did this answer your question?