Skip to main content

Set up and manage the new unified Claude experience for your Team organization

The new unified Claude experience brings chat and Cowork together on web, desktop, and mobile. Users no longer choose between chat and Cowork before they start. Every chat starts the same way, and when a task needs to run code or work with files, Claude continues the same chat in an Anthropic-managed cloud environment and returns the finished work for review.

This article explains how Team plan owners manage the new unified Claude experience, which settings apply to it, and how to manage its cost.

The new unified Claude experience is available on Team plans, where it appears in Organization settings as Chat and Cowork unified. It's on by default for new Team organizations. For eligible existing organizations, it turned on by default on December 1, 2026, unless an owner had turned it off or selected "Keep disabled."


How the new unified Claude experience works

  • One conversation, two modes. A chat moves into a Cowork cloud session when a task needs it. Users aren't asked to switch modes.

  • Longer tasks run in an isolated cloud environment. Each chat that needs one gets its own virtual machine, managed by Anthropic. After a few minutes idle, the virtual machine is stopped and its disk is saved as an encrypted snapshot. The environment expires 30 days after it was created.

  • Work moves across devices. A task started on the web can be picked up on desktop or mobile.

  • Local access stays optional. Through Claude Desktop, users can link their computers so Claude can work with local folders and applications.


Before you begin

The new unified Claude experience requires Cloud code execution and file creation to be on for your organization, since longer tasks run remotely.

It doesn't require Cowork or Cowork in the cloud to be on.

The new unified Claude experience isn't available yet for organizations that use zero data retention (ZDR). Learn more in Current limitations below.


Turn on the new unified Claude experience

For your whole organization

  1. Sign in to Claude as an Owner or Primary Owner.

  2. Turn on Chat and Cowork unified.

  3. Ask users to refresh the Claude app if they don't see the new experience right away.

Scheduled tasks in the cloud may wait for approval or finish without tools on Always ask (previously Needs approval). Scheduled tasks on a member's computer, other than Claude Code routines, do the same once Claude Desktop is up to date.

Default-on and deprecation dates

  • December 1, 2026: The new unified Claude experience turned on by default for your organization if no owner had turned it on or off. To turn it off, go to Organization settings > Capabilities and turn off Chat and Cowork unified. If Cloud code execution and file creation was off, nothing turned on. Before your organization's deprecation date, if no owner has turned off Chat and Cowork unified, the new experience turns on as soon as you turn that setting on. If you had already turned Chat and Cowork unified on or off, that choice stayed.

  • February 1, 2027: The separate chat and Cowork experience ends. Your organization moves to unified Claude and Cloud code execution and file creation is on, even if it was saved off. Before then, ask users to type "/export" in each Cowork task on their computer they want to keep. Owners can still limit network access, connectors, scheduled tasks, and Computer access.

These dates don't apply to organizations with zero data retention.

The separate chat and Cowork experience isn't planned to get new features, apart from new model launches. New features are planned only for the new unified Claude experience, so if your organization has it turned off, we recommend turning it on before February 1, 2027.


Organization settings that apply to the new unified Claude experience

Setting

Where

How it applies

Chat and Cowork unified

Organization settings > Capabilities

Turns the new unified Claude experience on for the organization.

Allow network egress

Organization settings > Capabilities > Code execution

Controls which internet destinations code in the cloud environment can reach: off, package managers only, a custom list of domains, or all domains.

Connector policies (Blocked, Always ask)

Organization settings > Connectors

Enforced by Anthropic outside the cloud environment, on every connector call.

File uploads to connectors and File downloads from connectors

Organization settings > Connectors

Control whether Claude can send files to connected apps and save files from them (beta). Both are off by default.

Allow "Always allow" for connector tools

Organization settings > Capabilities

When off, users can't choose "Always allow" for connector tools that can make changes, so Claude asks each time. Read-only tools aren't affected. Claude might still edit a doc in Claude Docs without asking. This setting doesn't cover scheduled tasks, or tasks on a member's computer in Automatically approve mode. To limit a tool in scheduled tasks in the cloud, set it to Always ask or Blocked.

Allow "Skip all approvals" mode

Organization settings > Capabilities

When off, users can't choose "Skip all approvals" for scheduled tasks and the built-in browser.

Allow "Automatically approve" mode

Organization settings > Capabilities

When off, "Automatically approve" doesn't appear in users' mode selector.

Share chats and Share cloud sessions

Organization settings > Data and privacy

A chat that has used its cloud environment can be shared only when both settings are on.

Computer access

Organization settings > Capabilities

When off, web, mobile, and scheduled tasks can't use a user's linked computer.

Computer use (beta)

Organization settings > Capabilities

Lets Claude use a user's computer through Claude Desktop. Off by default. This is rolling out to organizations gradually. Learn more in Set up computer use for Team and Enterprise plans.

Require trusted devices

Organization settings > Capabilities

Requires users to verify each new device before it can connect to Claude on their computer remotely.

Scheduled tasks

Organization settings > Capabilities

When off, scheduled tasks that run remotely are disabled for your organization.

OpenTelemetry

Organization settings > Data and privacy

If you've set up OpenTelemetry export, a chat's cloud session sends the same events as other cloud sessions.

Device policy for Claude Desktop

Your device management (MDM) tool

On managed computers, can disable local MCP servers and desktop extensions, and can turn off computer use.

For recommended security settings, see Unified Claude and Cowork security best practices.


Data retention and deletion

  • Conversations. Conversations are kept until the member deletes them. Conversations in a project are deleted with the project, once deleted by the user.

  • Cloud sessions started from a chat. When a chat is deleted, the cloud sessions Claude started in it are deleted too, including their transcripts. Cowork cloud sessions a member starts directly, scheduled tasks and their runs, and Cowork history on a member's computer aren't deleted with a chat. If a member continued a Cowork task in a chat, deleting that chat can also delete the task.

  • Memory. Project memory is deleted when the project is deleted.

Deletion finishes in the background. We may retain content flagged by our trust and safety systems or as required by law. See How long do you store my organization’s data?


Manage usage

Tasks that run code or work with files can use more of a member’s seat allowance than a quick chat. If your organization has turned on usage credits, work beyond that allowance is billed at standard rates, up to any organization-wide spend limit you set in Organization settings > Usage. Per-member limits are also available for some organizations.


Usage and analytics

The new unified Claude experience gets its own line in your reports. When a member has access to the new unified Claude experience, their chat and Cowork usage is reported under Chat and Cowork unified, not under Chat or Cowork. Think of it as a new folder for the same work: only where the usage is filed changes, so moving usage to this line doesn't change how it's counted or billed.

How usage is counted

  • Counting follows each member. Usage counts toward the new unified Claude experience if the member has access to it when the usage happens. Your reports can show Chat, Cowork, and Chat and Cowork unified on the same day.

  • It covers chat and Cowork. A member's chats, their cloud sessions, and their use of the Cowork desktop app count toward the new unified Claude experience.

  • Other products keep their own line. For example, Claude Code and Claude in Chrome usage is still reported under those products.

  • Past usage stays where it is. Data for the new unified Claude experience starts the day a member first gets access. Usage from before then stays under Chat or Cowork. If you turn the new unified Claude experience off, past unified usage keeps its Chat and Cowork unified label, and new usage goes back to Chat and Cowork.

  • Include it when you add things up. When you add up spend, tokens, or messages for Chat and Cowork, include Chat and Cowork unified too. Otherwise your Chat and Cowork numbers will seem to drop as members move over. For the number of people, use the overall active users count rather than adding products together, since one person can be active in more than one.

In the analytics dashboard

A page of its own. Admins who can view analytics will find a Chat and Cowork unified page under Apps. It shows daily active users.

Across the dashboard. You can pick "Chat and Cowork unified" in the Active members and Spend by model charts, and Total spend shows it as its own line. Spend charts appear only if usage credits are on.

Who sees it. The page appears for every organization that can turn on the new unified Claude experience, whether or not it is on yet.

Give it a day or two. New activity can take up to two days to show up.


Current limitations

  • ZDR. The new unified Claude experience isn't available to organizations with zero data retention. These organizations keep using chat and Cowork as they do today, and owners can't turn on Chat and Cowork unified.

  • Efficient mode. Efficient mode isn't available on Team plans.

Did this answer your question?