Skip to main content

Model router in unified Claude (beta)

Learn how the model router in unified Claude picks a model and effort level for each chat, and how to turn it on.

The model router is in beta for Enterprise plan organizations. It's available only in the new unified Claude experience, not in the separate chat and Cowork products or Claude Code. It isn’t available for some organizations, including those that use zero data retention, a HIPAA-ready configuration, or customer-managed encryption keys.

Important note:

  • The router is roughly cost neutral overall, but varies by organization. In our testing, total spend across organizations came out about even, though ones that defaulted or tended to select less intelligent models tended to pay slightly more. Your cost may go up or down with your mix of work: up when Auto picks a larger model than you’d normally use, down when it picks a smaller one.

How the model router works

The router shows up as "auto," a new option in the model picker. When someone starts a new chat on "auto," Claude reads their first message and picks the model and effort level for that conversation, choosing among Haiku 5.5, Sonnet 5.5, and Opus 5.5.

Model picker in Claude with Auto selected above Opus 5.5, Sonnet 5.5, and Haiku 5.5
  • More details: Simpler tasks tend to route to smaller models, and more complex tasks to larger ones. If the first message has no task yet, like a greeting, the chat usually starts on Sonnet 5.5. If Auto can't match a task, it uses the member's default model. The chat stays on the model it picked to preserve the prompt cache. It can change if the member switches models.

  • Models available to the router: Auto chooses among Haiku 5.5, Sonnet 5.5, and Opus 5.5. This set is not configurable, and it may change over time.


Turn on Auto

Note: Turning on Auto gives members access to Haiku 5.5, Sonnet 5.5, and Opus 5.5 in the unified Claude experience, overriding model and effort entitlements on those models for the role or organization. Other models and Claude Code keep their entitlements.

  1. Find "Auto model for unified Chat and Cowork."

  2. Choose "Default for whole organization," or choose "Default for specific roles" and select your custom roles.

  3. Save your changes.

To start with fewer members, turn it on for a custom role. If you don't have a custom role yet, create one and add members to it first. To test the model router before rolling it out to members, choose "Owners and Admins only."

Auto now appears in the model picker for those members and becomes their default. Members can still choose any other model they have access to.

Don’t see “auto”? Members with a role that has Efficient mode on don’t get Auto, and Auto and Efficient mode can’t both be on for the whole organization, so turn Efficient mode off and save first. To test the model router as an admin before rolling it out to members, choose “Default for specific roles” and select Owners, Admins, or both. Check that your users are testing with a “Custom” role under Organization settings > Members. Users should also reload Claude after enabling the router.


Analytics on how your organization uses Auto

Once Auto is on, you can track it in Analytics. To see how many members and chats use Auto, which models handle those chats, and how usage and spend have changed since you turned it on, follow the steps below:

  1. Go to Analytics.

  2. Select "Auto model" in the sidebar.

The page shows:

  • Adoption: The share of members who use Auto, and the share of their chats that run on it, week by week.

  • Model mix: The share of chats on Opus, Sonnet, Haiku, and other models, compared with the 30 days before Auto. You can also see which models Auto picked and which ones members picked themselves.

  • Cost: How usage and spend per member have changed since you turned Auto on.

  • Member feedback: Summarized results from the optional survey admins can send to their end users on Auto’s performance.

Usage and cost data can take up a couple of days to show up after you turn on Auto. Analytics for Auto isn't available for some organizations.

Under Settings > Usage, members can also see how many of their chats used Auto in the last 30 days and what it picked. It needs Member analytics on.


Cost and billing

Chats on Auto are billed at the normal price of the model Auto picks. There's no added charge for the router itself.

The router is roughly cost neutral overall, but varies by organization. In our testing, total spend across organizations came out about even, though ones that defaulted or tended to select less intelligent models tended to pay slightly more.

Your cost may go up or down with your mix of work: up when Auto picks a larger model than you’d normally use, down when it picks a smaller one.


Data handling

To pick a model, Auto has a Claude model read up to 2,000 characters of a chat’s first message, plus the types of any attached files. If that message is just a greeting or plain chat, Auto does the same with the next one, up to the third message. Anthropic keeps each request, with account and tool details, and its answer for 28 days, even if the chat is deleted or your retention period ends sooner. Anthropic keeps it longer if it’s flagged for safety, under a legal hold, or if your agreement with Anthropic sets a longer period. These requests aren’t currently part of data exports, and the same terms that cover your chats apply to them. The router classification is saved with the chat and in Anthropic’s usage records, and stays in those records if the chat is deleted.


Share feedback

Once Auto is on, tell us what's working and what isn't. Go to the Analytics tab for Auto model, and scroll to the bottom of the page, where you'll see a box that asks How is Auto working for your organization?

Did this answer your question?