Skip to main content

Use the cloud browser in Claude

The cloud browser is a browser that runs on Anthropic’s servers. This article explains how to take control of it, what Claude can see, and what to do before you hand it back.

The cloud browser is in beta and is rolling out gradually on Pro, Max, and Ultra plans, on web, desktop, and mobile. It isn't available on Free, Team, or Enterprise plans.

What Claude can see

Claude can see what you enter, and any pages that are still open when you hand the browser back.

We try to hide passwords, card numbers, card security codes, and one-time codes. This depends on how the website is built, so don’t rely on it. For example, a one-time code can be hidden only if the website marks the field as a one-time code field.

If you sign in to a site

If you sign in, Claude stays signed in to that site in that chat or task, and can act as you.

If you don’t want that, sign out before you hand the browser back. Closing the browser’s panel also hands control back to Claude, and so does the time limit, so sign out first. Sign out of the site, and of any account you used to sign in to it (such as Google or Apple). If it has already gone back to Claude, take control again and sign out.

Take control of the cloud browser

You can take control of the cloud browser, for example to sign in to a site, and then hand it back to Claude. Follow these steps:

  1. Open the cloud browser from its card in your chat or task:

    1. On web and desktop, select the side panel icon (its tooltip reads "Open browser in side panel").

    2. On iPhone and Android, tap the card, or "Open."

  2. Select "Take control."

  3. Complete your step, such as signing in. Claude can’t use the browser while you’re in control, but it can see what you enter.

  4. Select "Hand back to Claude" (or "Hand back" on iPhone and Android).

Note: Control also goes back to Claude by itself after a time limit, or when you close the browser's panel. "Take control" shows only while a page is open in the cloud browser. If the browser has stopped, ask Claude to open the page again.

Did this answer your question?