Skip to main content

Plan for restricted models and access programs

Some access is granted to your organization through a verification program and then turned on for each platform you use. If your organization relies on a program or a restricted model today, plan it as a separate step and allow lead time for it.

This guide is for admins of organizations on Claude Enterprise plans.

This article is part of Move from Claude Enterprise to Claude Desktop on a cloud provider, which defines the terms wave, overlap period, and cutoff date.

Custom roles and model access settings are set in your Claude Enterprise organization. In Claude Desktop on 3P, your own configuration decides which models the picker offers, so plan to set these up again.

Cyber Verification Program (CVP)

For eligibility, access tiers, data retention, and how to apply, see Cyber Verification Program. For the move, plan for these points:

  • Link each cloud account: In the Verification Portal, link your AWS account, Google Cloud project, or Azure subscription. The article gives the steps for each platform. You need an Anthropic account to use the portal, even if you only use a cloud provider.

  • Check availability: On Amazon Bedrock, availability is limited. Check the program article for who's eligible. On Google Cloud's Agent Platform, accept the Advanced AI Safety Addendum, then enable advanced AI capabilities and data sharing for each model and location you use. See Google's enrollment steps.

  • Allow lead time: On cloud providers, access to the program's restricted model follows approval by about five business days. A committed contract adds a form and a private offer in the cloud marketplace.

  • Credentials: The security requirements don't permit long-lived cloud credentials (for Defense Access, see the article for when this applies), and each approved user must sign in as themselves. Check them before you decide how users authenticate to your provider.

  • If you're already approved: Each Claude organization needs its own application. To add a cloud account, link it to the same Anthropic organization in the Verification Portal. You don't need a new application. Also turn on your tier for the new account.

Other programs

Each program lists the platforms it supports. For example, the Life Sciences Verification Program is in beta and isn't yet available on third-party platforms. Access under it stays on Enterprise plans, Team plans, and the API.

Restricted models

Some models are available only through limited access programs like these. Covered Models lists them, and each model's page lists the platforms it's available on.

Control who can use which models

Where

Control

Good to know

Claude Desktop on 3P

A user in several groups gets the list from the highest-ranked of their policies that sets one. The lists aren't combined.

Claude Code CLI

Set availableModels in managed settings. Add enforceAvailableModels to cover the Default option.

On a cloud provider, it arrives by file or OS policy, or through a Claude apps gateway.

Your cloud provider

AWS: Deny bedrock:InvokeModel by IAM policy or service control policy to block a model from the start. For a model already in use, deny all Bedrock actions on that model's ARN.

These controls apply at the provider, outside the app.

Important: Set hard limits at your provider. The Claude Desktop on 3P and Claude Code lists above set what users can pick in those apps. Sessions on a cloud provider authenticate against your provider, and its access policies govern them. Removing a user from the console doesn't end their access to the provider.

Did this answer your question?