Skip to main content

Use your Claude Platform account in a third-party app

This article explains linked billing, which lets an administrator (Admin or Billing member) link your Claude Console organization to an app. You pay Anthropic directly for your usage in that app, and you never share an API key.

Linked billing is in beta, and not every app offers it yet.

How linked billing works

Some apps run Claude for you, and you may have shared your API key with one. With linked billing, you approve a connection instead. The app never receives your API key or your Claude password. Anthropic bills your organization directly for Claude usage in that app.

The app runs Claude in its own organization, not yours. Only the billing goes to you. Settings in your organization, such as IP allowlists, encryption keys, and data retention (including zero data retention), don't apply to these requests.

This connection changes how this usage is billed. It doesn't change the terms or data arrangements that apply to your organization's use of Claude in the app.

Who can link an app

Your organization must be billed directly by Anthropic, and only a user with the Admin or Billing role in your organization can approve a connection. If you don't have one of these roles, pass the request to someone who does. Learn more about Claude Console roles and permissions.

The following can't be linked:

  • Organizations that get Claude through a cloud provider, such as Bedrock, Vertex AI, or Foundry, can't link

  • Claude subscription plans (Pro, Max, Ultra, Team, and Enterprise) can't be linked

  • Claude Console organizations that pay through the AWS, Google Cloud, or Azure marketplace can’t use linked billing

If you don't have a Claude account or Claude Console organization yet, you can create them for free while you link. Add credits before the app makes requests.

One approval covers your whole organization. The link belongs to the organization, so it stays active if the approver leaves. Your organization can have one link per app.

Link an app

To link an app:

  1. In the app, click the button to link your Claude organization.

  2. Sign in to Claude. If you have more than one organization, pick the one to link.

  3. Read how billing works, then set a monthly spend limit or select "Continue without a limit." If the app is still in testing, you must set a limit of $50 or less.

  4. Review the approval screen. It shows the app's name and asks for permission to bill your organization for the Claude requests the app makes for you. It also says usage is billed under your organization's existing billing terms.

  5. Select "Link and authorize." You return to the app.

Your organization's Admin and Billing members usually get an email that confirms the link.

Set a spend limit

Set a monthly limit (Console calls this a spend cap) for each app on the Linked platforms page in the Claude Console. You can also set a default limit that applies to each app separately. It isn’t a shared cap across apps.

To set a limit for one app, open its page under Linked platforms. A limit set there replaces your default limit. Your organization's own monthly limit is under Spend limits.

Limits are optional and in US dollars. The exception is an app in testing, which needs a limit of $50 or less. Set a whole-dollar amount from $1, or $0 to refuse every request from the app. Your organization's own monthly limit still applies, and requests are refused when you reach either one.

When you reach the limit, requests from that app are refused until you raise it or the month resets on the 1st (UTC).

The limit isn't exact. The request that crosses the limit is still served, and calls already running also finish, so your total can end up a little above the limit.

Your organization's admins get an email when usage in an app reaches 80% of the limit, and another at 100%. A $0 limit sends no email. Some organizations don't get these emails.

Usage is counted at list price. It includes tokens and web searches. The amount counted can differ from the amount on your invoice.

Unlink an app

A user with the Admin or Billing role can unlink an app on the Linked platforms page. An app may also let you unlink from inside it. The app's team can unlink it from their side. However the link ends, the app then shows as Unlinked on that page.

If you unlink the app, your organization's Admin and Billing members usually get an email. If the app's team unlinks it, they may not get one.

New calls usually stop within about 10 seconds. Calls already running finish and are billed to your organization. Past usage stays in Usage and Billing. To link the app again, approve the connection.

How linked usage is billed

Anthropic bills linked usage, not the app. Any subscription the app charges is billed separately by the app. Learn more about how to pay for your Claude API usage.

Linked usage is billed to your organization's prepaid balance or invoice. Some promotional credits can't be used.

What can pay

  • Credit you've purchased (your prepaid balance)

  • Your invoice, if you're billed monthly

  • Billing corrections from Anthropic

  • Credits written into your agreement

What can't pay

What to expect

  • If nothing on your account can pay, the app's requests may be refused. After you add funds, the purchase can take some time to apply.

  • Your purchased balance may go down while a promotional balance stays the same.

  • We may update this list as our credit programs change.

View linked usage

The Linked platforms page in the Console lists each linked app, and you can set limits and unlink there. The page also shows what each app has cost you this month.

Frequently asked questions

Can my organization link if it has HIPAA, FERPA, or CMEK requirements?

Not during the beta. Linked requests run in the app's organization, so your organization's business associate agreement (BAA), encryption keys, and retention settings, including zero data retention, don't apply.

Get help

For questions about the app, contact the app's team. For questions about your organization or your bill, contact our support team.

Did this answer your question?