Skip to main content

Install an artifact as an app

You can install an artifact that Claude makes for you as an app on your Mac, Windows, or Linux computer. It gets its own window and icon, opens like any other app, and can even interact with the operating system the way any other app might. It enables users to build and share custom apps. This article explains how to build, install, open, and uninstall apps, and how their permissions work.

Installing artifacts as apps is rolling out in beta on Free, Pro, Max, Ultra, Team, and Enterprise plans. You need Claude for Mac or Claude for Windows, version 6.28899.0 or later. On Linux, you need version 18.19841.1 or later.

On Team plans, it's on by default, but the highest permission tier, full access to the computer, is off by default until an admin enables it. On Enterprise plans, the entire feature is off until an owner turns it on in Organization settings > Artifacts. Learn more in the Artifacts admin guide for Team and Enterprise plans.

How it works

An installed app shows your artifact in a window of its own. It's still the same artifact: when you or another editor changes it, the app changes too. To open an app, you need to be online and signed in to Claude Desktop.

An app can use Claude and your connectors the same way the artifact does. In addition, when you explicitly allow it, installed artifacts can interact with the operating system. This lets them run programs, read files, send notifications, or add macOS menu bar items, depending on what you allow. Learn more about artifacts and how to use them.

Note: "Add to Dock," "Add browser shortcut," and "Add to Home Screen" in your browser only add a shortcut. They don't have the desktop features described here.

Build an app

Describe the app you want in a chat. For example:

  • "Make a Pomodoro timer that lives in my menu bar."

  • "Make a small Mac app that reminds me to stretch every hour."

  • "Make a Windows app that renames the photos in a folder by date."

Install an app

To install an artifact as an app:

  1. Open the artifact in the main Claude Desktop window.

  2. Open the artifact's title menu, or right-click the artifact.

  3. Select "Install as app." If you don't see it, look under Details.

  4. Select "Install" to confirm.

You can also find Install as app under Share. Artifacts can also build their own install button, if asked to do so. Claude asks you to confirm installation no matter which path you take.

If you don't see "Install as app," update Claude Desktop. On macOS, go to Claude > Check for Updates. On Windows, go to Help > Check for Updates under the menu button (☰). On Team and Enterprise plans, ask an owner if it's turned on. Some kinds of artifacts can't be installed. See Current limitations below.

Open an app

To open an installed app:

  • macOS: Open it from the Claude Apps folder inside the Applications folder in your home folder. To keep one in the Dock, right-click its icon and select Options > Keep in Dock. You can also find your apps in macOS Spotlight and the Apps launcher.

  • Windows: Open it from the Start menu (Claude Apps folder) or from the shortcut on your desktop.

  • In Claude Desktop: Select "Open installed app" on the artifact, or go to File > Apps, select the app, and select "Open." On Windows, File is under the menu button (☰).

An app with a menu bar item or system tray icon keeps running after you close its window. To stop it on macOS, quit it from the Dock, or press Cmd+Q while it's the active app. On Windows, select "Exit" in its tray icon's menu.

Permissions

An app has to ask before it uses any of these features. You answer each request with "Allow" or "Don't allow."

Permission

What the app can do

Notifications

Show notifications while you use other apps

Keyboard shortcuts

Respond to key combinations while you use other apps

Float over other windows

Draw content above other windows, and read where the mouse cursor is on your screens

Menu bar item (macOS) or system tray icon (Windows)

Show an item there while the app is open

Full access to this computer

Run programs and read, change, or delete your files without asking each time. Also covers the permissions above, unless you or your organization turned them off.

An "Allow" covers one version of the app. After any update, including your own edits, Claude asks again. A "Don't allow" stays until you change it. If an app loads code from another site, that code can change without a new request.

If an app comes from outside your organization, or Claude can't tell who made it, the request shows a warning.

Full access

Warning: An app with full access can run any program and read, change, or delete your files. Only allow it if you trust everyone who wrote the app. Anthropic doesn't review apps before you install them.

  • Claude generally doesn't allow apps to request full access if someone outside your organization wrote part of the app or Claude can't confirm who made it.

  • On Free, Pro, Max, and Ultra plans, "outside your organization" means any user other than you.

Change or take back a permission

To change or take back a permission:

  • macOS: With the app open, click the app's name in the menu bar and select "Permissions."

  • Windows: Right-click the app's title bar (or press Alt+Space) and select "Permissions."

  • In Claude Desktop: While the app is open, go to File > Apps, select the app, and select "Permissions."

Turning off full access can reload or close the app, so save your work first. It stops the programs the app started, except any that separated themselves from the app. It doesn't undo changes the app already made.

If you lose access to an app, for example because its owner stops sharing it with you, the programs it started stop too. This can take up to about 20 minutes. It can take longer while Claude can't check, such as when it's offline, signed out, or using another organization.

To report an app, select "Report Artifact" in the same menu as "Permissions," if it's available.

Uninstall an app

To uninstall an app:

  1. Go to File > Apps in Claude Desktop.

  2. Select the app.

  3. Select "Uninstall."

On macOS, the app moves to the Trash. On Windows, its shortcuts are removed. If you kept the app in the Dock or pinned it to the taskbar or Start, remove it there too.

Uninstalling removes the permissions you allowed, it doesn't delete the artifact. If the artifact is deleted, taken down, or no longer shared with you, Claude usually offers to uninstall the app when you open it.

Usage limits

Building an app, and any requests an app makes to Claude, count toward your plan's usage limits. Learn more about how usage and length limits work.

Current limitations

Installing artifacts as apps is in beta. At launch:

  • Platforms: Apps aren't available on web or mobile.

  • Templates: Artifacts made from a template, such as Docs, Slides, or Sheets, can't be installed. Neither can legacy artifacts or live artifacts from Claude Cowork.

  • HIPAA: Apps aren't available to organizations with HIPAA-ready configurations.

  • Education: Full access isn't available in Claude for Teachers or to K-12 organizations. Installing apps may also be off or unavailable.

  • Zero data retention (ZDR): In organizations with zero data retention for Claude Code, you can install apps once an owner turns on Artifacts and Install as app. These apps aren't covered by zero data retention.

  • Computer use: On macOS, Claude can see an installed app when it uses your computer, but can't click or type in it.

Did this answer your question?