This article explains what Claude usernames are, how to choose one, and the rules for your username and Claude profile.
Claude profiles and usernames are in beta on Ultra plans. Making your profile public requires a Pro, Max, or Ultra plan and isn't available in all regions. Profiles aren't available in Claude Mobile.
What is a username?
A username is your unique public @name on Claude. It's also part of the link to your Claude profile, such as claude.ai/u/your-username, where you can share artifacts you've made.
Each Claude account can have one username. It's tied to the account you choose it on. Having a username doesn't verify your identity or give you ownership of it. You can't sell or transfer it, and we may change, remove, or reassign it.
Create your profile
Go to claude.ai and sign in to the account you want to keep the username on. Then:
Click your initials or name in the lower left corner.
Select "Create Claude profile."
Check that the email shown is the account you want.
Under Username, enter the username you want.
Add a name, bio, and links, if you'd like.
If your account can have a public profile and you want to make it public right away, turn on Public profile.
Read the terms, then agree to them to continue.
Important: You can't change or transfer your username after you choose it.
Usernames must be 2 to 30 characters long and can include lowercase letters, numbers, and single hyphens. They need at least two letters, must start and end with a letter or number, and can't have more than six digits in a row.
When you choose a username, you agree to the terms shown at that step.
If you don't see the option to create a profile, or you see that your account can't choose a username right now, your plan or an organization you belong to may not support usernames. If you're asked to switch to your personal account, switch and try again.
If the username you want isn't available
If a username isn't available, it may be in use, previously used, reserved, too similar to another username, or against our rules. Choose a different one. Some usernames need a quick check so they go to the right person. If you're asked to verify one, follow the steps shown or contact support.
If you can't get a username you think you should have, such as your own name, your brand, or a fan or parody name, contact support. We'll review your request, but we can't promise any username.
Make your profile public or private
Your profile starts private unless you choose to make it public. If public profiles are available for your account, you can change this. Click your initials or name in the lower left corner, click "Profile," select "Private" or "Public," then turn Public profile on or off.
If you're in a Team or Enterprise organization and don't see "Private" or "Public," click the globe icon first, or switch to your personal account. Without a Pro, Max, or Ultra plan, your profile may not have this option.
When your profile is public, other people can see your username, name, profile photo, bio, links, achievements, your collections, and the artifacts you've added, with their view, reuse, and heart counts. People who aren't signed in can see it too, but the page doesn't show them your name, photo, or heart counts. Profiles can't be viewed in some regions. To hide an achievement, open your achievements, then select "Hide from your profile."
When someone shares a link to your public profile, the preview can show your name, username, view and artifact counts, and up to two of your artifacts. It can show an avatar you chose, but not a photo you uploaded. Other apps may keep that preview after you change your profile or make it private.
Note: If you belong to a Team or Enterprise organization, people in it may see your username, account name, photo, and the artifacts you've shared there, even if your profile is private.
If you see "Your profile is private. Making it public isn't available for your account," your plan or region may not support public profiles. You can still keep your username. If you see "Your photo can't be used on a public profile," choose a different photo and try again.
Edit your profile
Open your profile, click "Edit" or the pencil icon, make your changes, then click "Save." You may need to click the three dots, then "Edit profile." Adding or changing your name, bio, links, or collections requires a paid plan. If your only paid plan is Team or Enterprise, you may only be able to edit your bio and photo.
Name: Optional, up to 50 characters, with no @ sign.
Bio: Up to 280 characters.
Links: One each for X, Threads, GitHub, and your website. To add a check mark to your GitHub link, click "Verify" and sign in to GitHub. The check mark lasts 90 days, and then you can verify again. Changing or removing the link removes the check mark.
Photo: Click your picture to upload a PNG, JPEG, or WebP file up to 10MB, or choose an avatar. This is also your Claude account photo.
We check names, bios, links, photos, and collection names against our rules. If you see a message that something can't be shown on your profile, try something different. If you think it's a mistake, contact support.
Add artifacts to your profile
Adding artifacts is available on Ultra plans.
Adding an artifact doesn't put it on Explore, but we may feature it there. To add one, open it, click "Share," choose "Anyone with the link," add it to your profile, then follow any prompts. It goes through a safety and policy check first. Most checks take a few minutes, but some take longer. We may email you if it isn't added.
You can't add:
Artifacts from Team and Enterprise organizations
Copies of other people's artifacts, unless the original is public or you were invited to edit it
Some older copies, and some artifacts other people edited. If other people can edit it, you may need to remove their access first. You can add up to 100.
If you change what's in an artifact after you add it, click "Update to latest version" in Share to show the change. Until then, people see the earlier version. Artifacts made from a template, like decks and designs, come off your profile until you update them. Updates go through the same check. Until an update passes, people keep seeing the earlier version, but decks and designs stay off your profile.
To remove an artifact, select "Remove from profile" in its three-dot menu on your profile.
If your artifact saves data, like tasks in a tracker, anyone signed in to Claude can see its shared data, which may include data the page doesn't show. They see it as it is now, so check it before you add the artifact and whenever you save more. Visitors can't add, change, or delete it. Editors you invite can, what they add can show on your profile, and they can invite other Editors. People who aren't signed in don't see it. If someone makes their own copy, it starts with no saved data. Live features, like shared cursors or multiplayer, don't work for visitors, and you can't see who's visiting.
To group artifacts:
Open the three-dot menu on an artifact on your profile.
Select "Add to collection."
Pick a collection or "New collection."
You can have up to 20 collections, with up to 100 artifacts across them. Empty collections show only to you.
Important: Adding an artifact makes it public, even if your profile is private. Other people can open and make their own copy of it, and their copies may remain after you remove it or make your profile private. Other people can also add their copies to their own profiles. A copy may say it's based on yours. If you remove an artifact from your profile, its link still works unless you make it private.
Rules for usernames and profiles
Your username, name, bio, links, photo, and collection names must follow our Usage Policy, the terms you agree to when you choose a username, and these rules:
Don't impersonate another person or organization, including Anthropic, or suggest you're affiliated with or endorsed by them if you're not.
Don't use Anthropic or Claude logos, our mascot, or a logo that belongs to someone else (unless you have permission) in your photo.
Don't use hateful, sexual, violent, or harassing language or images.
Don't share other people's personal information.
Don't use a username or profile to infringe someone's trademark or other rights.
Don't choose a username to sell it or to keep it from someone else.
If your profile is a parody or fan profile, say so in both your name and your bio. Your username can't be just the name of the person or brand.
We may change, remove, or reassign your username, change or remove parts of your profile, or turn off your profile, including if you don't follow these rules.
Report a username or profile
To report a username or profile that breaks these rules:
Open the profile.
Click the three dots, then select "Report."
Follow the steps.
If you can't open the profile, or you have a trademark or copyright concern, use this reporting form. Learn more about how to report intellectual property infringement.
If we change your profile
We may email you if we change or remove your username, change your name, bio, or links, remove a collection or your photo, turn off your profile, or lift that restriction.
If we change your username, links to your old username stop working and don't forward to your new one. Use your new profile link instead.
If we remove your username, your profile becomes private, and its name, bio, links, and collections are removed. Any photo you added stays on your account.
If we turn off your profile, you'll see "Anthropic has turned off your profile for now." If we lift the restriction, your profile stays private until you make it public again.
If you think we made a mistake or you've fixed the problem, reply to our email and tell us, or contact support. If your Claude account was suspended, learn more about Safeguards warnings and appeals.
If you made a mistake in your username, contact support. We can't promise a change.
What happens when your plan changes
You can create a profile only on an Ultra plan. You can't create one on the Free plan.
If you already have a profile and change plans, you keep your username, and a public profile stays public. If you move to Pro or Max, you can remove artifacts from your profile page, but you can't add or update them.
On the Free plan, the artifacts you added don't show on your profile, their public links may stop working, and you can't add or update any. If you downgrade to the Free plan, you can remove your name, bio, links, or collections and make your profile private, but you can't add or change them. Making it public again requires a Pro, Max, or Ultra plan.
If you join a Team or Enterprise organization and choose to use only that organization, the artifacts on your profile come off it, their public links stop working, and you can't add them back. You keep your username and profile. If you keep both accounts, nothing changes.
What happens when you delete your account
Deleting your account also removes your profile.
