Skip to main content

Manage Anthropic email updates for your organization members

This article explains how Owners and Primary Owners on Enterprise plans can turn Anthropic email updates on or off for members of their organization.

What this setting does

When the Email updates from Anthropic setting is on, Anthropic will send members of your organization emails that help them get more from Claude, including new features, tips, and occasional offers. Members will still receive account, security, and billing emails, and can manage their preferences or unsubscribe at any time.

This setting doesn’t affect updates sent to Owners and Primary Owners. Members with a custom role are affected, even if the role includes Owner access. The Email updates from Anthropic setting is on by default.

  • The setting applies to email only, and to one organization. If your company has more than one organization, change the setting in each one.

  • Members can unsubscribe at any time using the link in any marketing email. While this setting is off, members cannot restart these emails on their own.

  • Members are not notified when you change this setting.

What members receive when this setting is off

Stops

Continues

Emails that help members get more from Claude, including new features, tips, and occasional offers

Transactional notices, such as account, security, billing, and legal emails and sign-in links

Invitations an admin sends from Claude to try a product or use credits, such as Claude Code invites

Product notifications, such as invitations to join your organization, a colleague sharing a project, comments on an artifact, seat updates, and answers to requests a member made

Emails a member asked for or opted into, such as data exports

Webinar and event invitations

Note: This setting doesn't affect emails to Owners, Primary Owners, and admins about running your organization.

Who can change this setting

Owners and Primary Owners of Enterprise plans can change this setting. Members with a custom role that includes Owner access can change it too.

The setting isn't available for every Enterprise organization. If you're an Owner and don't see it, contact Support.

Turn email updates off or on

To turn email updates off or on:

  1. Go to Anthropic support and updates. In some organizations, this section is called Anthropic updates.

  2. Find Email updates from Anthropic.

To turn email updates off: Turn the switch off, then select “Turn off” in the dialog.

To turn email updates back on: Turn the switch on. There is nothing to confirm. The switch shows as on right away, but the change itself can take longer, as the note below explains.

  • The setting saves automatically. There is no Save button or confirmation message, so the switch position shows the current setting.

  • If the change doesn’t save, you see "Email updates from Anthropic could not be saved. You can try again."

  • Each change is recorded in your organization's audit log and in the Compliance API.

Note: Changes to this setting can take some time to take effect. After you turn it off, members may still receive an email during that time.

Common questions

Why is this setting already off?

If your organization asked Anthropic to stop emailing its members before this setting existed, it may already be off. You can turn it on or leave it off.

Can I turn this off for only some members?

No. The setting applies to the whole organization. Individual members can use the unsubscribe link in any marketing email.

What if someone belongs to more than one organization?

If any organization they belong to as a member has this setting off, they stop receiving these emails.

Can I stop product notifications too?

Not with this setting. Product notifications are separate from Anthropic email updates. To ask about turning off some product notifications, contact our support team.

Did this answer your question?