Skip to main content

Send files to connected apps and save files from them

Claude can send a file to an app you've connected, and it can save a file that the app offers. For example, Claude can upload a presentation it just made to your cloud storage, or pull in a contract so you can review it together. This article explains where file transfers work, how to use them, and how your files are handled.

File transfers with connectors are in beta. They're rolling out gradually on Pro, Max, and Ultra plans, and off on Team and Enterprise plans until an owner turns them on. The Free plan will follow. They work in Claude on the web, Claude Desktop, Claude for iOS, Claude for Android, and Claude Code.


Where file transfers work

File transfers work in:

  • Chats in the new Claude experience on the web, Claude Desktop, and Claude for iOS and Android

  • Claude Code in your terminal, in VS Code, and on the web

File transfers don't work in:

  • Incognito chats

  • Scheduled tasks

  • Claude Code sessions started with Remote Control

Which apps you can use

The app needs to be in the connectors directory, and its developer needs to have added file support. Custom connectors and MCP servers you add yourself don't work with file transfers.


Send a file to an app

To send a file:

  1. Connect the app from the connectors directory.

  2. Drag in or attach a file, or tell Claude which file to send. It can be a file Claude made.

  3. Tell Claude where the file goes. For example, "Put this in my Receipts folder."

  4. If Claude asks for approval, check the file and the app before you allow it.

When Claude asks before sending

Claude asks before it sends the first file to each app, even in Auto mode or if the connector's tool is set to "Always allow." After that, Claude may send files without asking, depending on your permission settings.


Save a file from an app

To save a file, ask Claude for it. For example, "Get the Q3 report from my Finance folder." Saving follows the permission you set for that connector tool.

Files you save in a chat

The file is saved to that chat, where Claude can open it. You can open or download it from the chat.

Files you save in Claude Code on your computer

The file is saved in a connector-downloads folder under ~/.claude/projects, and Claude Code shows the path. To use the file in your project, ask Claude to copy it there.

By default, Claude Code deletes saved files after 30 days, so copy anything you want to keep. Nothing is saved in plan mode.


File limits

Files you send

  • Claude Code on your computer: You can send files up to 500 MB each and up to eight files at a time.

  • Chats and Claude Code on the web: You can send up to 10 files at a time, up to 500 MB in total. Files you attach can be up to 400 MB each.

If several files are too large together, ask Claude to send them one at a time. Claude can send files but not folders. A photo you attach may be sent as a smaller copy.

Files you save

You can save files up to 500 MB each and up to 10 files at a time. Most files have five minutes to download.

Claude Code adds .bin or .txt to some file types, such as .html. To open the file, rename it.

Limits set by the app

An app can set a lower size limit or accept only some file types.

Files Claude Code checks before sending

  • Files named like credentials: Claude Code refuses most of these files, such as .env or .pem, unless you attached them yourself.

  • Files outside your working folders: Claude Code asks before it sends one, even in Auto mode or if the tool is set to Always allow, unless you bypass permissions. To send a file from outside your home or temporary folder, add its folder with /add-dir first.


How your files are handled

Files you attach or save in a chat or cloud session stay with that chat or session. They’re retained and deleted according to our data retention practices for consumer plans or Team and Enterprise plans. Files that Claude Code saves to your computer are stored on your computer.

Remember, photos and videos may include other metadata, such as the location where they were taken. The connected app handles the file under its own terms and privacy policy, or under your organization’s agreement with the app. Deleting your chat or session from Claude doesn’t delete the file from the connected app.

Files pass through Anthropic’s servers, and we keep a temporary encrypted copy of files you send. We may also keep a temporary copy of some images and videos for safety scanning. Deleting your chat or session doesn’t delete the scanning copy, which is typically deleted within two weeks unless we need to keep it longer for safety or legal reasons.

Important: A file from an app can contain text written to mislead Claude. Connect only apps you trust.


Troubleshooting file transfers

Claude can't send or save files

  • Update Claude Code or the Claude app to the latest version, then start a new session or chat. Some chats, including many older ones, can't send or save files.

  • In Claude Code, sign in with your Claude account. File transfers don't work with an API key or through a cloud provider.

  • In Claude Code, check that DISABLE_TELEMETRY, DO_NOT_TRACK, and CLAUDE_CODE_DISABLE_NONESSENTIAL_TRAFFIC aren't set. Each one turns off file transfers in Claude Code.

Claude says the connector is custom or can't be confirmed

Remove the connector and add it again from the connectors directory, or ask an Owner or Primary Owner in your organization to.

A send fails or you stop it

Check the app before you try again. The file may have arrived.

A file doesn't finish uploading from your phone

Until the file has finished uploading, keep Claude open on your screen and don't let the screen turn off.


Manage file transfers on Team and Enterprise plans

Turn on file transfers

Sending and saving files are both off by default. Owners and Primary Owners can turn on one or both:

  1. Navigate to Organization settings > Connectors.

  2. Under File transfers, turn on File uploads to connectors, File downloads from connectors, or both.

  3. Ask users to start a new chat or Claude Code session.

Each setting applies to the whole organization. Connector tools you've blocked stay blocked. In chats, members also need Chat and Cowork unified, in Organization settings > Capabilities.

Compliance records

On Enterprise plans with the Compliance API enabled, sent files are usually recorded in its activity feed. Saved files may not be recorded. Learn more about accessing the Compliance API.

Organizations that can't use file transfers

Some organizations can't use file transfers, including:

  • Organizations that use HIPAA settings, zero data retention, customer-managed encryption keys, Access Transparency, or an IP allowlist

  • Organizations whose default workspace keeps data outside the US

  • Organizations set up for FERPA, and Claude for Teachers accounts

Sending files isn't available to organizations that allow inference hooks.

What happens if a connector can't receive files

Remove the connector and add it again from the connectors directory. Check who has access to it afterward, because removing it can reset that.

Did this answer your question?