Skip to main content

Claude Sonnet 4.6 was removed from the model selector and model list

We removed Claude Sonnet 4.6 from the model selector in Claude and the model list in Claude Code for some plans. We recommend Claude Sonnet 5.5 as a replacement. This article explains what changed and when, where Sonnet 4.6 is still available, and what happened to your existing chats and Claude Code sessions.

Sonnet 4.6 was removed from the model selector in chat and Claude Cowork on the Free, Pro, Max, and Ultra plans, including in Claude Desktop and Claude Mobile. It was also removed from the model list in Claude Code on the Pro, Max, and Ultra plans.

What changed and when

In Claude

As of December 8, 2026, you can no longer select Sonnet 4.6 in the model selector in Claude.

In Claude Code

As of December 17, 2026, you can no longer select Sonnet 4.6 in the model list in Claude Code.

Where Sonnet 4.6 is still available

This change didn't affect Sonnet 4.6 in:

  • Team and Enterprise plans, including Claude Code

  • Claude Platform (API)

What happened to your existing chats in Claude

Your Sonnet 4.6 chats are still in your account, and nothing was deleted. As of December 8, 2026, chats move to Sonnet 5.5 or your default model as you continue them. Not every chat, task, or scheduled task switches automatically, so we recommend choosing Sonnet 5.5 in each one. You can switch to a different model at any time.

To keep a copy of your chats, you can export your data at any time. Learn more about exporting your Claude data.

What happened in Claude Code

As of December 17, 2026, Sonnet 4.6 no longer appears in the Claude Code model list on the Pro, Max, and Ultra plans.

Sessions you started on Sonnet 4.6 may not have switched automatically. Use /model to switch to Sonnet 5.5.

Switch models

In a chat

You can change the model at any point in a chat. The change applies starting with Claude’s next response.

  1. Click the model name next to the send button.

  2. Choose a model, or click “More models” to see additional options.

In Claude Code

You can change the model during a session. The change takes effect immediately.

  1. Type /model in your session.

  2. Choose a model from the menu.

Did this answer your question?