Skip to main content

Block files and email from Claude by sensitivity label

Owners and Primary Owners can choose Microsoft Purview sensitivity labels to block in Claude. Claude then doesn't work with content that has those labels in the Microsoft 365 connector and in Claude for Excel, PowerPoint, Word, and Outlook.

You connect your Microsoft Entra tenant to Claude, then pick labels from a list. You can connect one tenant to each Claude organization.

Sensitivity label blocking is in beta for Enterprise plans. Label blocking isn't available to organizations that have enabled HIPAA, to hybrid deployments, or in government and national clouds. It also isn't available to organizations with FERPA or zero data retention terms.

Important: When enabled, Claude is restricted from reaching files with specific Purview labels, even if the user has access to them normally. Not all files or surfaces are covered, so this setting shouldn't replace your organization's own access controls. See What label blocking doesn't cover.

How label blocking works

Label blocking uses the sensitivity labels on your Microsoft 365 content. It limits what Claude can work with, and doesn't change the permissions people have in Microsoft 365. It applies differently in each product:

  • Microsoft 365 connector: labels are blocked for everyone who uses Anthropic's Microsoft 365 connector with a work or school account from your tenant, including people outside your Claude organization.

    • If another Claude organization connects to the same tenant, the connector blocks the labels that either organization chose.

  • Claude for Excel, PowerPoint, Word, and Outlook: labels are blocked for members who are signed in to the add-in with an account in your Claude organization. Add-ins that use a third-party platform, such as Amazon Bedrock or a gateway, have their own settings. See “Local connector and third-party platforms.”

In the Microsoft 365 connector

When Claude tries to

What happens

Open or download a file with a blocked label, or one whose label can't be determined, such as a password-protected file

Claude gets a notice instead of the content.

Rename, move, copy, or delete a file with a blocked label, or one whose label can't be determined

Refused.

Replace the content of a labeled file

Refused when Microsoft reports any label on the file, because replacing the content could remove the label.

Search SharePoint and OneDrive, or a whole mailbox

Files and emails with a blocked label are left out when Microsoft's search index holds the label.

List a SharePoint or OneDrive folder

Files with a blocked label are listed by name. Claude can't open them.

Open an email with a blocked label, or one of its attachments

Claude gets a notice instead of the content.

List or search a mail folder, or search a shared mailbox

Emails with a blocked label, and emails whose label can't be determined, are left out.

Reply to, forward, move, change, send, or delete an email or draft with a blocked label, or one whose label can't be determined

Refused. If the action covers a thread or several emails, one blocked email refuses the whole action.

Open a Word, Excel, PowerPoint, or PDF attachment with a blocked label

Refused, even when the email itself isn't blocked. Password-protected PDFs and encrypted Office attachments are refused regardless of their label.

The connector checks Word, Excel, and PowerPoint files, PDFs, and MP4 videos. While your list has at least one label, it also refuses OneNote, Loop, and Whiteboard items, regardless of their label.

In Claude for Excel, PowerPoint, Word, and Outlook

Claude doesn't work with an open document, email, or draft that has a blocked label, or whose label it can't check. The pane shows a message instead. If an add-in can't load your organization's list, Claude may read and work with content that has a blocked label until the list loads.

For what each message means, how to check that it works, and what isn’t covered in the add-ins, see Block documents and email by sensitivity label.

Before you start

In Claude

You need to be an Owner or Primary Owner on an Enterprise plan. A custom role with Owner access works too. The Admin role, and a custom role with only the Privacy permission, can't manage labels.

In Microsoft Entra

The Microsoft account you sign in with needs one of these roles:

  • Global Administrator

  • Privileged Role Administrator

  • Compliance Administrator

  • Compliance Data Administrator

  • Security Administrator

  • Azure Information Protection Administrator

The first time, Microsoft may also ask for an admin's approval. A Global Administrator or Privileged Role Administrator can approve while connecting. Otherwise, ask one of them to approve, then connect again. If your organization uses Privileged Identity Management, activate your role before you sign in.

In SharePoint and Purview

The connector can only block a label that Microsoft reports. Ask your Microsoft 365 admin to check these settings:

  • Files: turn on co-authoring for files with sensitivity labels and PDF support, plus video support if you label videos. Otherwise SharePoint may report no label for a file, and Claude can read it.

  • Email: in Purview, include emails in the scope of each label you want to block on email.

  • Multi-Geo tenants: run Set-SPOTenant -EnableAIPIntegration $true in each geo location.

Connect your tenant

  1. Navigate to Organization settings > Data and privacy in your web browser.

  2. Open “Blocked sensitivity labels.”

  3. Click “Connect tenant.”

  4. Sign in with the Microsoft account that has one of the Microsoft Entra roles in “Before you start”. A Global Administrator or Privileged Role Administrator can select “Consent on behalf of your organization,” if Microsoft asks.

  5. Check the name and tenant ID, then click “Connect tenant” to confirm. Do this soon, because your Microsoft sign-in expires after a short time.

Claude uses this sign-in to check the role and read your list of labels. It doesn't read files or email with it.

Choose labels to block

To choose labels to block:

  1. Open “Blocked sensitivity labels.”

  2. Click “Add labels.”

  3. Search for and select each label you want to block, then click the button that adds them.

When you choose labels, keep these rules in mind:

  • Sublabels are separate. Blocking a parent label doesn't block its sublabels, so select them too. Sublabels added later aren't blocked automatically.

  • A new label can take time to appear. If a label is missing, sign in to Microsoft again to refresh the list.

  • Only your own tenant's labels work. Content labeled by another Microsoft Entra tenant has that tenant's labels, so your list doesn't match it.

  • You can block up to 48 labels in each tenant, counted across every Claude organization that's connected to it.

Changes to your label blocklist usually reach the Microsoft 365 connector within 30 minutes. People may need to reload or reopen an add-in. See Set up label blocking.

Once a change takes effect, Claude can't open newly blocked content. Content Claude already read stays in existing chats.

Check that blocking works

Use a OneDrive or SharePoint file with a blocked label that doesn't apply encryption, and an email with a blocked label sent from another account. Allow a few minutes after you label them, and 30 minutes after you change your list.

Ask Claude to open the file and the email with the connector. Claude should respond with a message explaining that it can't show their content, or say that it can't find them.

To check the add-ins, see Check that blocking works.

Remove a label or disconnect

To stop blocking a label, open “Blocked sensitivity labels,” then remove it.

To stop blocking all of your organization's labels, disconnect the tenant. If another Claude organization is connected to your tenant, the labels it blocks stay blocked in the Microsoft 365 connector. The approval you gave Claude in Microsoft Entra stays until you remove it in Microsoft Entra. To remove it, an admin with at least the Cloud Application Administrator role can go to Entra ID > Enterprise apps, set the application type filter to All applications, open M365 Tenant Verification for Claude, go to Properties, and click “Delete.” This removes the approval for every Claude organization connected to your tenant.

If your organization moves off the Enterprise plan or enables HIPAA, label blocking isn't available anymore. You can't add labels, and the ones on your list may not be blocked. You can still remove the labels from your list.

What label blocking doesn't cover

Claude compares your list with the label that Microsoft reports, or the label stored in the document or email attachment. Content that is unlabeled or mislabeled, or whose label Microsoft hasn't recorded yet, may not be blocked.

Names and details can still appear. Claude can still see some information about blocked content:

  • SharePoint and OneDrive folder listings show a blocked file's name, size, modified time, and link.

  • Until Microsoft's search index holds the label, a search can return a blocked file's name, or a blocked email's subject, sender, recipients, and date. Labeled email in Sent Items and Drafts might still appear in a search of the whole mailbox.

  • An email that isn't blocked lists its attachments by name, type, and size, including a blocked attachment.

Some content isn't checked:

  • Other file types: for example text files, images, archives, and email messages saved as files.

  • Files inside a folder: when Claude moves, copies, or deletes a folder, the files inside aren't checked.

  • Other attachments: images, text files, attached emails, and cloud links are covered only by the email's own label.

  • Other Microsoft 365 content: calendar events, Teams messages, meeting transcripts, and SharePoint pages and lists. A blocked meeting invitation can still be read as a calendar event.

  • Files given to Claude directly, outside of the connector: files attached in chat, projects, or Cowork, and local files in Cowork.

  • People outside your tenant: labels aren't blocked for someone who connects with another tenant's account or a personal Microsoft account, even for a file you shared with them.

  • Pasted, typed, or quoted text: for example, text copied from a blocked document, or an unlabeled reply, forward, or draft that quotes a blocked email.

  • Linked or embedded content in documents: only the document's own label is checked.

  • Content Claude creates: new files and emails.

  • Inbox rules: a rule Claude creates applies to email that arrives later, including email with a blocked label. The rule can move or copy that email, mark it as read, or set its category or importance. It can't forward, redirect, or delete email. Label blocking still applies when Claude tries to read the email.

  • The add-ins: see What is not covered.

Labels that encrypt content: add each one you want blocked to your list. Don't rely on the encryption alone to keep the content from Claude.

A newly applied label can take time to register. Microsoft records labels on its own schedule, including labels from auto-labeling policies and library defaults. Until it does, Claude can read the content.

Local connector and third-party platforms

The list in Organization settings doesn't apply to these setups, which have their own settings:

Local MCP servers and desktop extensions that people add themselves in Claude Desktop aren't covered either. To stop them for people signed in to your organization, turn off “Allow local MCP servers” and choose “Block all desktop extensions” in Organization settings > Plugins > Connectors (beta). A policy on the computer can override these settings. See Manage Claude Desktop from Organization settings.

Troubleshooting

A file or email without a blocked label is refused

Claude blocks content when it can't determine the label. For files, check whether the file is encrypted, password-protected, or damaged, and whether the settings under “Before you start” are on. OneNote, Loop, and Whiteboard items are always refused while your list has a label. Claude also can't replace the content of a file when Microsoft reports any label on it.

A labeled file or email wasn't blocked

  • Check that the exact label or sublabel is on your list.

  • If you just applied the label, wait a few minutes and try again. If you just changed the list, wait 30 minutes.

  • Check the settings under “Before you start.” If Microsoft doesn't report a label, the connector can't block it.

Frequently asked questions

Does label blocking work with Microsoft Purview data loss prevention?

Label blocking doesn't evaluate your data loss prevention policies, or policies you set for Microsoft Copilot. It only compares labels with your list.

Can I see which files or emails were blocked?

Claude's audit logs don't include an event for each blocked item. Connecting or disconnecting a tenant, and adding or removing a label, are recorded in your organization's audit logs.

Does label blocking change people's access in Microsoft 365?

No. People can still open the content in Microsoft 365.

Did this answer your question?