Skip to main content

Set an internal help contact for your organization

Available on Team and Enterprise plans, and configurable by Primary Owners and Owners.

An internal help contact is the person or team inside your organization that members contact about access, seats, and features your organization manages. When you set one, members see it in Settings > Account in place of your Primary Owner's name and email.

Note: Setting a help contact doesn't change who your Primary Owner is, or anyone's role or permissions. It's also separate from support contacts, which control who can reach Anthropic's human support team on Enterprise plans. See Designate support contacts for human support.

Set a help contact

  1. Find the Internal help contact section.

  2. Enter an address in Email. This can be a shared inbox, such as your IT help desk.

  3. Optionally, enter the name of the person or team in Name (optional), up to 100 characters.

  4. Click "Save changes."

The contact must be an email address, not a link, and the address can't include accented or non-Latin characters. No confirmation email is sent, so check the address before you save.

To change the contact later, edit the fields and save again.

What members see

Members see Your organization's help contact in Settings > Account, with the email address and the name, if you added one. If no contact is set, they see your Primary Owner's name and email.

  • The Primary Owner doesn't see the contact on their own account page. To check how it looks, ask another member.

  • Members of more than one organization see the contact for the organization they're currently using.

  • The contact doesn't appear in the Claude mobile apps.

Remove a help contact

  1. In the Internal help contact section, click "Remove contact."

Members see your Primary Owner's name and email again.

Did this answer your question?