Skip to main content

Turn on the new version of projects for your Team or Enterprise organization

This article explains how owners turn the new version of projects on or off for their organization, and what happens to existing projects.

Claude projects are in public beta on Team and Enterprise plans. Projects aren't available to some organizations, including those that have enabled HIPAA, use zero data retention (ZDR), including ZDR for Claude Code, use customer-managed encryption keys (CMEK), have some custom data retention settings, or use Claude through a third-party provider, such as Amazon Bedrock.

In a project, users say what needs to be done in one conversation, and Claude starts a thread for each piece, runs the threads in parallel, and reports back with what needs them.

Threads share the project's instructions, cloud threads also start with its memory, and Context keeps the files. Each new project is private to the user who creates it, and new projects aren't shared with other members.

On Enterprise plans, Owners, Primary Owners, and users whose custom role has Owner access can turn on the new version of projects.

On Team plans, Owners and Primary Owners can turn on the new version of projects. In eligible Team organizations, the new version starts turning on by default December 9, 2026, unless an Owner or Primary Owner keeps it off before then.

Who can use it

Every Team seat works with Projects. On Enterprise plans, Premium seats, Standard seats, and usage-based seats other than Lite work.

For threads to run on a user’s own computer, Remote Control must be on in Organization settings > Claude Code. It's off by default on Team and Enterprise plans.

On Enterprise plans, users with custom roles need these capabilities: Projects (beta), Chat, Code execution and file creation, Chat and Cowork unified, Claude Code, and Claude Code cloud sessions.

Before you start

Projects need Chat and Cowork unified in Organization settings > Capabilities, and Claude Code cloud sessions turned on. On Team plans, Chat and Cowork unified turns on by default on December 1, 2026 unless an admin chose “Keep disabled.”

Data exports don't include the new version of projects yet.

Turn it on or keep it off

On Enterprise plans, Projects stays off during beta until an Owner, Primary Owner, or user whose custom role has Owner access turns it on. Admins and custom roles that can manage members can view the setting but can't change it.

When Projects is off, existing projects on the new version are read-only except for some early access users, and scheduled tasks in those projects stop.

To turn Projects on for your organization:

  1. Turn on Project coordinator.

Users then open Projects in the sidebar on the web, in Claude Desktop, or in Claude Mobile, and select “New project.”

On Team plans, Projects starts turning on by default December 9, 2026. To keep Projects off:

  1. Click "Keep disabled" before December 9, 2026.

What happens to classic projects

Classic projects stay where they are, and both classic and new projects show in the same list. Users can still create classic projects by turning off Project coordinator in the New project dialog in chat or Cowork. It's on by default when Projects is on for your organization.

Upgrading is optional, one project at a time. When a user upgrades, the original is archived and can be restored, though work done in the new project doesn't move back.

Most projects can be upgraded by the user who created them, with some exceptions:

  • Shared projects and some projects with scheduled tasks or local folders can't be upgraded.

  • Organizations with custom data retention can't upgrade at launch.

  • Upgrades can't be started in Claude Mobile.

These stay on the classic version, and Claude tells the user why they can't be upgraded. Tasks that ran in Claude Desktop stay on that computer after an upgrade.

Usage

Spend limits and admin model settings apply to projects.

Use is billed by where the project was created (as Cowork from the Chat tab or as Claude Code from the Code tab), and prices don't change on either plan.

Did this answer your question?