Skip to main content

Manage Claude in Academy for your organization

Claude in Academy is an organization setting that controls whether your users can use Claude while they learn in Claude Academy. This article explains what the setting controls, how Owners and Primary Owners can turn it on or off, and how usage and data are handled.

Claude in Academy is available on Team and Enterprise plans. Starting December 10, 2026 it turns on by default for organizations that haven't chosen a setting, even if it shows as off today. If an Owner or Primary Owner has already turned it on or off, that choice stays. It isn't available to organizations with a HIPAA-ready configuration or that run Claude through their own cloud provider. Organizations that use customer-managed encryption keys (CMEK) and K-12 organizations with FERPA protections stay off until an Owner or Primary Owner turns it on.

What the setting controls

When Claude in Academy is on, users with an eligible seat in your organization can use these features while they're signed in to Claude Academy:

  • Ask Claude: Ask a question about what you're learning. Claude answers based on Academy lessons, with links to courses, tutorials, and use cases.

  • Chat with Claude: Get suggestions for what to learn next.

  • Visualize: Turn a passage in a lesson into a diagram.

  • Quiz me: Test yourself on a passage in a lesson.

  • Knowledge checks: Chat with Claude and get feedback on your understanding.

When the setting is off, your users can't use these features. They can still sign in, take courses, and earn completion badges.

The setting doesn't apply when someone signs in to Claude Academy with a personal Claude account.

Turn Claude in Academy on or off

Owners and Primary Owners can change this setting at any time. To turn it on or off:

  1. Find Claude in Academy.

  2. Click the toggle.

  3. To keep it off, click "Keep disabled" before December 10, 2026. To turn it on sooner, click "Enable now.”

The Compliance API records changes to this setting. Learn more about accessing the Compliance API.

Note: If your organization has a HIPAA-ready configuration, the toggle is locked and shows "Your organization's policy doesn't allow changing this setting." Your users can still sign in to Claude Academy and view courses. Learn more about HIPAA-ready Enterprise plans.

Use Claude in Claude Academy

If you're on a Team or Enterprise plan

After an owner turns on the setting, sign in to Claude Academy with your account in that organization.

To ask a question:

  1. Click "Ask Claude," or press ⌘K on Mac or Ctrl+K on Windows.

  2. Type your question.

  3. Press “Enter.”

To get help with a passage:

  1. Select text in a lesson.

  2. Click "Visualize," "Quiz me," or "Ask Claude" in the toolbar that appears.

Claude may consider the page you're on and your course progress when it responds.

If you see "Claude in Academy is off for your organization," ask an owner of your organization to turn it on. If you use Claude with more than one organization, check that you're signed in to the right one.

If you're on an individual plan

On Free, Pro, and Max plans, you can use Claude in Claude Academy without an admin turning it on. Sign in with your Claude account. Your questions count toward your plan’s usage.

Usage and cost

There's no separate charge for Claude in Academy, and it doesn't add or use up seats. A question asked in Claude Academy counts toward that user's normal Claude usage, the same as a chat message. On usage-based Enterprise plans, questions are billed as usage, the same as chat.

On Team and seat-based Enterprise plans, your existing monthly spend limits apply if your organization has usage credits turned on. Learn more about managing usage credits for Team and seat-based Enterprise plans.

Data and privacy

What happens to questions and answers

Questions and answers aren't saved to chat history in Claude Academy or Claude, aren't added to memory, and aren't used to train models. They're kept for a limited time for safety.

What admins can see

Organization reports in Claude Academy, including the CSV download, don't show what your users asked Claude. They show:

  • The courses each user enrolled in and their status

  • The user's email address or Claude account ID

  • The dates they enrolled, finished, and earned a badge

Did this answer your question?