Skip to main content

Get started with the new look in Claude

This article explains how to find your way around the new look for Claude on the web and in Claude Desktop, and how to switch back to the old look. Your chats, projects, artifacts, plan, and models stay the same.

The new look is in beta and rolling out gradually on Free, Pro, Max, and Ultra plans. It's available in recent versions of Chrome, Edge, and Firefox, in Safari 26 or later on Mac, in Claude for Mac, and in Claude for Windows and Claude Desktop for Linux (version 6.0 or later). It isn't available on Team or Enterprise plans, in phone or iPad browsers, or in Claude for Android.

If your account menu shows "Try the new look," select it. Otherwise there's nothing to turn on.

Check if you have the new look

Click your initials or name in the lower left corner. If you see "Back to the old look," you have the new look.

What's in the sidebar

The sidebar includes:

  • New chat: Start a chat. To start a project, doc, deck, or design, hover over "New chat" and click the arrow (or “Create,” if you see it).

  • Pinned: Find your pins at the top. To pin a chat, hover over it, click the three-dot menu "···," and select "Pin." To pin a connector app, hover over Library, click "+," and select "Pin to sidebar."

  • Sections: Group chats, artifacts, projects, and apps under your own headings. Drag an item into a section, or click the three-dot menu "···" on the item and select "Move to section."

  • Recents: See chats from the last day, or your most recent chats. Click "Show all" to see the rest in Library. Hover over Recents and click the filter icon to show the last week or "All chats."

  • Projects: Find all your projects.

  • Library: Find your chats and artifacts, organized by day. To find a chat in a project, open the project.

  • Explore: Find plugins, connectors, and skills, plus scheduled tasks and other features on your plan.

Where features moved

Use this table to find features that moved:

What

Where to find it

Older chats

Library, or go to your recent chats

Artifacts

Library > Type > Artifacts > All types

Templates

The arrow next to New chat, (or Create, if you see it) or New in Library

Share or unshare a chat

Share in the upper right corner, or ··· next to the chat's title

Shared chats

Library > Anyone > Shared by you

Archived chats (if you have any)

Library > filter icon > Status > Archived

Delete several chats

Library > Type > Chats, then filter icon > Select

Plugins, connectors and skills

Explore

Scheduled tasks (paid plans)

Explore > Scheduled

Search

Search at the bottom of the sidebar, or Cmd+K (Ctrl+K on Windows and Linux)

On iPhone and iPad

If you have the new look, the side menu in Claude for iOS may show your pins and sections in the same order. Pinned connector apps don't appear there, and if you unpin an older project, you may need to unpin it on the web too. This requires iOS 26 or later and the latest version of the app, and it's rolling out gradually.

Projects you've added to a section appear with your pins, and apps don't appear in sections. Touch and hold an item to move it up, down, or into a section. Tap "View all" or "Show more" to see older chats.

To turn off this menu, switch back to the old look on your computer.

Switch back to the old look

To switch back to the old look on your computer:

  1. Click your initials or name in the lower left corner.

  2. Select "Back to the old look."

  3. Click "Switch back."

Your chats and pins stay. On some plans, sections are hidden until you return to the new look. Your layout choice and sidebar setup are saved to your account. Your other devices, including your iPhone or iPad, also switch back.

To return to the new look, open the same menu and select "Try the new look" in each browser where you switched back.

Why you might see the old look

You may see the old look the first time Claude loads after you sign in, or when you use a new device. Reload the page, then open a new chat. Shared artifact links also open with the old look.

Limitations of the new look

Some Free accounts don't have the "+" for pinning connector apps, and health and banking apps can't be pinned yet.

Did this answer your question?