Skip to main content

Restrict access to Claude Mobile apps

Owners, Primary Owners, and users in custom roles with Owner access can use the Mobile app restriction setting to choose whether members of their organization can use Claude Mobile apps and Claude in mobile browsers with their work account. This article explains the restriction options, how to apply them to your organization or to specific roles, and what users see when they're blocked.

Starting December 9, 2026, existing restrictions also cover Claude in mobile browsers. Admins don't need to do anything.

This setting is available on Team and Enterprise plans. Restricting by role is only available on Enterprise plans.

Choose an option

The Mobile app restriction setting has three options. These options determine which Claude Mobile apps users can use with their work account, and whether they can use Claude in mobile browsers.

The default setting is No restriction, except for organizations that enable HIPAA for the first time starting December 2, 2026. Both block options also cover Claude in mobile browsers, which includes browsers on phones and tablets. The setting doesn't affect Claude Desktop or Claude in a computer's browser.

Setting option

Claude for iOS

Claude for Android

Claude for Intune

Claude in mobile browsers

No restriction

Works

Works

Works

Works

Block unmanaged apps

Blocked

Blocked

Works

Blocked

Block all mobile apps

Blocked

Blocked

Blocked

Blocked

Claude for Intune is available for iOS on Enterprise plans, and has to be set up first. Without it, Block unmanaged apps leaves users with no mobile app. With Block unmanaged apps, users can still sign in to Claude for Intune through their browser. Learn more about setting up Claude for Intune.

Claude Duet’s mobile apps are treated like Claude for iOS and Android, so both block options also block them.

Restrict your whole organization

To restrict your whole organization:

  1. Go to Organization settings > Capabilities > Claude mobile apps.

  2. Select an option under Mobile app restriction.

  3. If you're adding a restriction or making it stricter, confirm the change.

This applies to every user in your organization, including owners. A blocked owner can change the setting from a computer.

Allow up to 15 minutes for a change to take effect. Some things that are already open can continue longer. See Current limitations.

Restrict specific people on Enterprise plans

To use a custom role to restrict only some people:

  1. Go to Organization settings > Roles, and create or open a custom role.

  2. On the Restrictions tab, select an option. A new role starts with all the capabilities, connectors, and models your organization allows, and access adds up across custom roles, so before you save, turn off anything these people shouldn’t have.

  3. Click "Save."

  4. Assign the role to a group, and add people to that group.

  5. On the Members page, set each person's role to Custom. They'll then have only the access their custom roles give. Learn more about managing custom roles.

If the organization setting and a user's custom roles differ, the most restrictive option applies. A role can add to your organization's restriction but can't loosen it, and one restricting role is enough to block someone. To block everyone except a few people, leave the organization at No restriction. Then assign a custom role with a restriction to a group that contains everyone else, and change each of those people's role to Custom on the Members page.

Anyone who can manage roles can remove a role's restriction, including one that applies to them. These changes are recorded in your audit logs and in the Compliance API.

What blocked users see

When a blocked user opens your organization in a blocked Claude Mobile app, they see Not available in this app in place of the chat. In a mobile browser, they see Not available in a mobile browser in place of Claude. They can log out, or switch to another organization if they have one. Claude Duet may show different wording. Newer app versions may also hide your organization and later remove its saved copy from the phone, including unsent drafts. Nothing is deleted from the user's account.

Users stay signed in and can still use their personal account or other organizations. They aren't notified ahead of time, so tell them before you turn on a restriction.

Older app versions are blocked too, but may show a generic error and don't remove saved data. A phone that's offline keeps its copy.

Current limitations

  • Blocked apps may still show some notifications, such as those sent before the restriction, product updates from Anthropic (not in Claude Duet), and ones from users' other accounts or organizations. Mobile browsers may still show notifications, including short previews of Claude's responses.

  • Voice calls that are already open continue until they end, for up to about an hour.

  • Dictation and read aloud may occasionally work in blocked apps, including Claude Duet.

  • Claude Code and Cowork screens that are already open can keep updating. Most stop within an hour, but on some older app versions an open Claude Code session has no time limit.

  • With Block unmanaged apps, some web content inside Claude for iOS, such as artifacts, may still open.

  • On older Claude for iOS versions, files and images already on screen may still open.

  • Some mobile browsers can't be detected and aren't blocked. A few parts of Claude, such as Claude Design, still open in a mobile browser.

  • A tab that's already open may keep showing what it has for a while.

  • With Block unmanaged apps, links to Claude that open in a browser from Claude for Intune are blocked too.

  • Computers that run Android are treated as mobile devices.

This setting is a policy control for official Claude apps and mobile browsers. It isn't designed to stop a modified app, a custom client, or a browser that hides what it is. For stronger controls, use it with SSO, IP allowlisting (public beta, Enterprise plans), and device management.

HIPAA-ready organizations

Organizations that enable HIPAA for the first time starting December 2, 2026 begin with Block all mobile apps, which also covers mobile browsers that we can detect. Users' phone apps may hide your organization and later remove its saved copy.

Owners, Primary Owners, and users in custom roles with Owner access can change the Mobile app restriction setting. Changing this setting doesn't change which features your BAA covers. Learn more about HIPAA-ready Enterprise plans.

Organizations that enabled HIPAA before December 2, 2026 start with No restriction. Applying the HIPAA configuration later doesn't change the setting.

Audit logs and the Compliance API on Enterprise plans

Changes to the Mobile app restriction setting are recorded as these events in your audit logs and the Compliance API:

Change

Audit log

Compliance API

Organization setting

org_public_mobile_apps_enabled, org_public_mobile_apps_disabled, org_managed_mobile_apps_enabled, org_managed_mobile_apps_disabled

claude_organization_settings_updated

Role restriction

org_role_permission_added, org_role_permission_removed

rbac_role_permission_added, rbac_role_permission_removed

In both places, the action field of the role events shows the restriction. Block unmanaged apps appears as taint_public_mobile_apps_blocked. Block all mobile apps appears as both that value and taint_managed_mobile_apps_blocked. Individual blocked attempts aren't logged.

Frequently asked questions

Can users still use Claude in their phone’s browser?

With No restriction, yes. Both block options also cover mobile browsers, though some can't be detected. Users can still use Claude in a computer's browser.

Did this answer your question?