Skip to main content

Restrict access to Claude Mobile apps

Owners, Primary Owners, and users in custom roles with Owner access can use the Mobile app restriction setting to choose whether members of their organization can use Claude Mobile apps with their work account. This article explains the restriction options, how to apply them to your organization or to specific roles, and what users see when they're blocked.

This setting is available on Team and Enterprise plans. Restricting by role is only available on Enterprise plans.

Choose an option

The Mobile app restriction setting has three options. These options determine which Claude Mobile apps users can use with their work account.

The default setting is No restriction, except for organizations that enable HIPAA for the first time starting December 2, 2026. The setting doesn't affect Claude on the web, including in a phone's browser, or Claude Desktop.

Setting option

Claude for iOS

Claude for Android

Claude for Intune

No restriction

Works

Works

Works

Block unmanaged apps

Blocked

Blocked

Works

Block all mobile apps

Blocked

Blocked

Blocked

Claude for Intune is available for iOS on Enterprise plans, and has to be set up first. Without it, Block unmanaged apps leaves users with no mobile app. Learn more about setting up Claude for Intune. Claude Duet’s mobile apps are treated like Claude for iOS and Android, so both block options also block them.

Restrict your whole organization

To restrict your whole organization:

  1. Go to Organization settings > Capabilities > Claude mobile apps.

  2. Select an option under Mobile app restriction.

  3. If you're adding a restriction or making it stricter, confirm the change.

This applies to every user in your organization, including owners. Allow up to 15 minutes for a change to take effect. Some things that are already open can continue longer. See Current limitations.

Restrict specific people on Enterprise plans

To use a custom role to restrict only some people:

  1. Go to Organization settings > Roles, and create or open a custom role.

  2. On the Restrictions tab, select an option. A new role starts with all the capabilities, connectors, and models your organization allows, and access adds up across custom roles, so before you save, turn off anything these people shouldn’t have.

  3. Click "Save."

  4. Assign the role to a group, and add people to that group.

  5. On the Members page, set each person's role to Custom. They'll then have only the access their custom roles give. Learn more about managing custom roles.

If the organization setting and a user's custom roles differ, the most restrictive option applies. A role can add to your organization's restriction but can't loosen it, and one restricting role is enough to block someone. To block everyone except a few people, leave the organization at No restriction. Then assign a custom role with a restriction to a group that contains everyone else, and change each of those people's role to Custom on the Members page.

Anyone who can manage roles can remove a role's restriction, including one that applies to them. These changes are recorded in your audit logs and in the Compliance API.

What blocked users see

When a blocked user opens your organization in a blocked Claude Mobile app, they see Not available in this app in place of the chat. Claude Duet may show different wording. Newer app versions may also hide your organization and later remove its saved copy from the phone, including unsent drafts. Nothing is deleted from the user's account.

Users stay signed in and can still use their personal account or other organizations. They aren't notified ahead of time, so tell them before you turn on a restriction.

Older app versions are blocked too, but may show a generic error and don't remove saved data. A phone that's offline keeps its copy.

Current limitations

  • Push notifications may still arrive, including short previews of Claude's responses and iOS Live Activities.

  • Voice calls that are already open continue until they end, for up to about an hour.

  • Dictation, read aloud, and new voice calls may still work in Claude Duet's mobile apps. Dictation and read aloud may occasionally work in Claude for iOS and Android.

  • Claude Code and Cowork screens that are already open can keep updating. Most stop within an hour, but on some older app versions an open Claude Code session has no time limit.

  • With Block unmanaged apps, some web content inside Claude for iOS, such as artifacts, may still open.

  • On older Claude for iOS versions, files and images already on screen may still open.

This setting is a policy control for official Claude apps. It isn't designed to stop a modified app or a custom client, and a restriction may briefly not apply during a service disruption. For stronger controls, use it with SSO, IP allowlisting (public beta, Enterprise plans), and device management.

HIPAA-ready organizations

Organizations that enable HIPAA for the first time starting December 2, 2026 begin with Block all mobile apps, so users' phones may hide your organization and later remove its saved copy.

Owners, Primary Owners, and users in custom roles with Owner access can change the Mobile app restriction setting. Changing this setting doesn't change which features your BAA covers. Learn more about HIPAA-ready Enterprise plans.

Organizations that enabled HIPAA before December 2, 2026 start with No restriction. Applying the HIPAA configuration later doesn't change the setting.

Audit logs and the Compliance API on Enterprise plans

Changes to the Mobile app restriction setting are recorded as these events in your audit logs and the Compliance API:

Change

Audit log

Compliance API

Organization setting

org_public_mobile_apps_enabled, org_public_mobile_apps_disabled, org_managed_mobile_apps_enabled, org_managed_mobile_apps_disabled

claude_organization_settings_updated

Role restriction

org_role_permission_added, org_role_permission_removed

rbac_role_permission_added, rbac_role_permission_removed

In both places, the action field of the role events shows the restriction. Block unmanaged apps appears as taint_public_mobile_apps_blocked. Block all mobile apps appears as both that value and taint_managed_mobile_apps_blocked. Individual blocked attempts aren't logged.

Frequently asked questions

Can users still use Claude in their phone’s browser?

Yes. This setting only covers Claude Mobile apps, so users can still sign in to Claude from a phone’s browser.

Did this answer your question?