# Use Intuit QuickBooks in Claude

Intuit QuickBooks in Claude is a plugin that lets you categorize transactions, reconcile accounts, and manage bills in QuickBooks directly from Claude. This article explains how to set it up, what you can do with it, and how to control when Claude asks for your approval.

Intuit QuickBooks in Claude is available in the United States for all plans on web and desktop. Some features depend on your QuickBooks plan. On Team and Enterprise plans, an Owner or Primary Owner needs to add the plugin and connector first.

## How the plugin differs from the QuickBooks connector

The plugin uses a new Intuit QuickBooks connector and adds skills for common bookkeeping tasks. It also lets Claude read and update your general ledger, the main record of your business's transactions.

If you already use the older QuickBooks connector, add the plugin and sign in with your Intuit account. If you use QuickBooks Labs, you'll need to sign in again.

## Set up Intuit QuickBooks in Claude

### Install the plugin

1. Navigate to **[Plugins](https://claude.ai/plugins)**.

2. Search for "QuickBooks."

3. Select "Intuit QuickBooks," then click "Add."

4. If you see "Finish setup," click it.

5. Click "Try in chat."

Learn more about **[using plugins in Claude](https://support.claude.com/en/articles/13837440-use-plugins-in-claude)**.

## Connect your QuickBooks account

You'll connect your account the first time you use the plugin.

1. When Claude asks you to connect QuickBooks, sign in with your Intuit account.

2. Choose the company you want to use with Claude.

3. Select the permissions you want to grant.

If you're new to QuickBooks, ask Claude to help you create an account.

## Bring in your transactions

Once you're connected, ask Claude to help you connect your bank accounts and cards. You can also bring in sales from services like Shopify, PayPal, Stripe, and Square.

## What you can do

- **Catch up on your books:** Categorize a backlog of transactions, match them to invoices and bills, and reconcile your accounts against your bank statements.

- **Set rules for vendors:** Tell Claude how to categorize a vendor, such as "My web hosting bill is always software."

- **Follow up on late invoices:** Find out which customers owe you money and have Claude draft a reminder email.

- **Check your cash:** See whether you have enough to cover payroll and bills.

- **See how your business is doing:** Ask for your profit and loss or cash flow, then ask about anything that looks off.

To get started, try asking:

- "Catch me up on my books for November."

- "Can I cover payroll this month?"

- "Which customers owe me money?"

## Review and approve changes

You control when Claude asks before making changes in QuickBooks. Set this per tool in your connector settings. Changes are logged.

**Important:** If you select "Always allow" or "Allow for all scheduled runs," or use Auto or Skip mode, Claude can make changes without asking you each time. If you approve a rule that adds transactions automatically, future matches are added without asking you. "Always allow" is also offered for actions that send or delete items. On Team and Enterprise plans, Owners and Primary Owners can limit it.

1. Ask Claude to make a change, such as categorizing last month's transactions.

2. Review the change Claude proposes.

3. Select "Allow once," "Always allow," or "Decline." In Cowork, select "Allow for this task," "Allow for all tasks," or "Deny."

**Note:** Claude can make mistakes. Check each change before you approve it, and talk to a qualified accountant about financial or tax decisions.

## Manage your data and disconnect

You choose what to share with Claude, and you can disconnect at any time.

To disconnect QuickBooks:

1. Navigate to **[Plugins](https://claude.ai/plugins)**.

2. Find "Intuit QuickBooks."

3. Click the "..." button.

4. Click "Disconnect."

For details on how Intuit handles your data, see **[Intuit's privacy statement](https://www.intuit.com/privacy/statement/)**.

## Connect Intuit Accountant Suite

Accountants can use the QuickBooks plugin for routine client work, like categorizing transactions and reconciling statements. A separate plugin for Intuit Accountant Suite is available in beta in the United States. To add it, search for "Intuit Accountant Suite" in **[Plugins](https://claude.ai/plugins)**.

## Troubleshooting

### You can't find the plugin

Check that you're in the United States. If you're on a Team or Enterprise plan, an Owner or Primary Owner needs to add the plugin and connector first.

### You can't sign in or connect

Check that you're signing in with the Intuit account that has access to your QuickBooks company. Then disconnect QuickBooks in Claude and connect it again.

### Claude keeps asking you to reconnect

Disconnect QuickBooks, wait a moment, then reconnect once.

### Your numbers look wrong

Compare them with what you see in QuickBooks. If the data is wrong there too, contact Intuit.

## Get help

- **Contact Intuit** about your Intuit sign-in, QuickBooks subscription, or data in QuickBooks. Visit **[QuickBooks support](https://quickbooks.intuit.com/learn-support/en-us)**.

- **Contact us** about your Claude account, your Claude plan, or installing the plugin. Learn more about **[how to get support](https://support.claude.com/en/articles/9015913)**.