Skip to main content

Find your way around Organization settings

This article explains how to find your way around the new menu in Organization settings. Your settings, permissions, and saved links don't change.

Organization settings is getting a new menu on Team and Enterprise plans. You have the new menu if the search box is at the top of the page rather than in the menu.

Sections

The menu groups pages into sections: Organization, Spend, People, Products, and Library (Plugins or Libraries in some organizations). Select a section's name to show its pages. You see only the pages you had before.

  • Spend has Billing and Usage. If your organization has a History page, it's also here and is now named Billing history.

  • Organization has Organization and access, Data and privacy, Capabilities, API, Git providers, and other pages for your whole organization.

  • If your organization has Home, it's above the sections.

At the top of the page

  • To find a setting by name, use Search. On most pages, Cmd+K (Ctrl+K on Windows) opens it.

  • To see notifications and requests, select the bell. If your organization has Home, they're on Home instead.

  • To invite members, select the plus button.

Leave Organization settings

  • To return to Claude, select "Back to app" at the bottom of the menu, if you see it.

  • To change your own settings, open your profile menu and select "Settings."

Did this answer your question?