Skip to main content

Use two-step verification by text message

Two-step verification helps protect your Claude account if someone else gets access to your email. After you sign in with your email, Google, or Apple, we text a six-digit code to your phone, and you enter it to confirm it's you. This article explains how to turn two-step verification on or off, change your number, and get help with codes.

Two-step verification by text message is available on Free, Pro, Max, Ultra, and Team plans. It isn't available to users in an organization on the Enterprise plan or in an organization that requires single sign-on (SSO).

Two-step verification is separate from the phone verification you complete when you create an account. Learn more about that in Verify your phone number.

Turn on two-step verification

You'll need a mobile number from a supported location that can receive text messages. You can't use a landline or a number created with a calling app.

Important: Choose a number you expect to keep. If you can't receive texts at it, you won't be able to sign in, and our Support team can't turn off two-step verification for you.

You can only turn on two-step verification in a web browser.

  1. Go to claude.ai in a web browser and sign in.

  2. Click your profile icon in the bottom-left corner, then navigate to Settings > Account.

  3. In the Two-step verification section, click "Set up" beside Text message codes.

  4. Enter your phone number and click "Text me a code."

  5. Enter the six-digit code we texted you and click "Confirm."

You'll see a message that starts with "Two-step verification is on."

If no code arrives, check the number shown above the code box. To correct it, click "Use a different number" and enter it again.

Sign in with two-step verification

  1. Sign in with your email, Google, or Apple as usual.

  2. On the "Confirm it's you" screen, enter the code we texted you.

  3. Click "Continue."

You'll enter a code each time you sign in this way, including in Claude Desktop, Claude Mobile, and the Claude Console.

If you can't sign in to Claude Mobile or you see "Update the app to sign in to this account," update the app and try again. You'll need Claude for iOS version 1.261023 or later, or Claude for Android version 1.261030 or later.

Troubleshoot sign-in codes

If your code doesn't arrive or doesn't work, try the following:

  • Check your phone: Make sure it can receive text messages. The sign-in screen shows the last two digits of the number we texted.

  • Request a new code: Click "Send a new code." If you don't see that option, click "Use a different email" or "Start again," then sign in again.

  • Follow any message under the code box: For example, "That code didn't match. Check it and try again."

If you no longer have that number or don't recognize the digits, see "If you can't receive texts at your number" below.

Change your phone number

Change your number while you can still receive texts at your current one.

  1. Go to claude.ai in a web browser, then navigate to Settings > Account.

  2. In the Two-step verification section, click "Change" beside Text message codes.

  3. Enter your new number and click "Text me a code."

  4. Enter the six-digit code we texted to your new number and click "Confirm."

From then on, we'll text codes to your new number.

Turn off two-step verification

  1. Go to claude.ai in a web browser, then navigate to Settings > Account.

  2. In the Two-step verification section, click "Turn off" beside Turn off two-step verification.

  3. In the dialog that appears, click "Turn off" to confirm.

You'll see "Two-step verification is off," and you'll stay signed in.

If you're asked to sign in again

You can only set up, change, or turn off two-step verification shortly after you sign in. If you see "For your security, sign in again to change this setting," log out, sign in again, and go straight back to Settings > Account.

Warning: If two-step verification is already on, you'll need a texted code to sign back in. Don't log out or click "Sign in again" if you can't receive texts at your number.

If you can't receive texts at your number

You can't get past the "Confirm it's you" screen without a code. Our Support team can't turn off two-step verification for you or sign you in without one.

  • If you lost your phone or SIM card: If the number is still yours, your mobile carrier can usually move it to a new SIM card so you can receive codes again.

  • If you're still signed in somewhere: Don't log out. Any browser or app where you're already signed in should keep working for now.

If you didn't set up two-step verification

If two-step verification is on and you didn't set it up, or you don't recognize the number, someone else may have access to your account. Report it to our Support team using the message icon at the bottom right of any Help Center page. Learn more about how to get support.

Support can't sign you in without a code in this case either.

Single sign-on (SSO) and Enterprise plans

You can't set up two-step verification by text message if your organization requires SSO for your email domain or if you're in an organization on the Enterprise plan. You'll see a message saying so when you click "Text me a code."

When you sign in through your organization's SSO, you won't be asked for a texted code.

Did this answer your question?