Skip to main content

Set up separate workspaces to offer zero data retention to your customers on Covered Models

If you build a product on Claude and offer zero data retention (ZDR) on Covered Models to your eligible customers, you need to send those customers' traffic through a separate workspace. This article shows how to set up the workspaces in the Claude Console. These steps apply to Legacy ZDR, not Enterprise Frontier Safeguards (EFS). Read the developer docs to learn how to set up EFS.

Offering ZDR on these models to your customers is only available to eligible platforms under terms agreed with Anthropic.

Before you start

  • Accept the Platform Zero Data Retention terms at portal.anthropic.com. If you don't see them, you use Claude through a cloud platform, or you already signed ZDR terms outside the portal, check with your account team first.

  • Confirm which of your customers are eligible. Learn more about checking customer eligibility.

  • Sign in to the Console as an organization Admin or Owner.

  • Accept the terms first and complete the required steps for each model by the dates provided by Anthropic.

Split your traffic into three workspaces

Use a separate workspace for each group. All three can be in the same organization.

Workspace

What goes through it

Eligible customers

Requests you make for customers you confirmed are eligible for ZDR

All other customers

Requests you make for every other customer on Covered Models, with 30-day data retention

Internal

Your own company's usage, such as development, testing, and evals

1. Create the workspaces

To create your workspaces in the Claude Console:

  1. Go to the Workspaces page.

  2. Click "Create workspace."

  3. Enter a name, such as "Eligible customers."

  4. Click "Create workspace" again to finish.

  5. Repeat these steps for each group.

New workspaces don't copy settings from your other workspaces, so check data residency and spend and rate limits before you send traffic.

2. Turn on 30-day retention for customers who aren't eligible

If your organization has Legacy ZDR, new workspaces follow that setting. After you accept the terms, you can use the Covered Models named in those terms in your ZDR workspaces. This applies to all your ZDR workspaces, including the default one, so don't send Covered Model requests for customers who aren't eligible until their workspace has 30-day retention.

To turn on 30-day retention for their workspace:

  1. Select your "All other customers" workspace from the dropdown.

  2. Select "Standard data retention (30-day retention)."

  3. Click "Save."

  4. Accept the terms in the confirmation dialog.

If your organization doesn't have Legacy ZDR, or you signed a separate ZDR addendum for your customers, ask your account team before you send traffic through a new workspace.

Learn more about API and data retention.

3. Route your traffic

To send each request through the right workspace:

  1. Create an API key in each workspace. If you use a key scoped to your organization, send a workspace ID header on each request instead.

  2. In your product, choose the workspace for each Covered Model request based on whether that customer is eligible for ZDR.

  3. Send the customer's user profile ID with every request you make on their behalf, and mark eligible customers on their profiles.

4. Check your setup

Before you send customer traffic:

  1. On the Data retention page, confirm that your "All other customers" workspace has 30-day retention and your "Eligible customers" workspace doesn't.

  2. Send a test Covered Model request through both workspaces. The anthropic-workspace-id response header shows which one handled it.

If you get a 404 or 400 error in your "Eligible customers" workspace, don't turn on 30-day retention to clear it.

If you use a cloud platform

Contact your Anthropic account team before you accept the terms, and wait for them to confirm ZDR is on before you move eligible traffic. How you separate your ZDR traffic depends on which cloud platform you use:

  • Amazon Bedrock or Claude Models on Google Cloud (Google managed): Use a separate AWS account or Google Cloud project for each group, and send the IDs to your Anthropic account team.

  • Claude Platform on AWS or Claude Models on Google Cloud (Anthropic managed): Use workspaces as described in this article, but specify the workspace on each request instead of creating a key for each one.

  • Microsoft Foundry: Ask your Anthropic account team.

Questions

If you have questions, contact your Anthropic account team.

Did this answer your question?