Skip to main content

User profiles for platforms FAQ

This article answers common questions about user profiles for platforms that build products on Claude.

What are user profiles?

A user profile is a way to assign an opaque identifier to each of your end customers. You send that ID with every request you make for them.

User profiles let Anthropic tell each end customer's traffic apart. That way, if there's misuse, a restriction or ban can apply to one user profile instead of your whole organization.

To get started, see the user profiles guide or run /claude-api user-profiles in the latest version of Claude Code.

Do we need to implement user profiles?

User profiles are designed for platforms that offer Claude in a product or service to people outside their company. They're required in some cases, including when Anthropic has told you to use them. If only your own company uses Claude, you don't need them.

Do user profiles apply to gateways and resellers?

Yes. Create a profile for each company that buys API access from you, and set its access_type to passthrough.

What information do we need to share about our customers?

You don't need to share identifying information about your end customers to create or use user profiles. Anthropic gives each profile an opaque ID that doesn't contain any customer details.

Don’t include protected health information (PHI) in a user profile, because the user profiles API isn’t a HIPAA-eligible service.

Do we create one user profile per company or per person?

Create one profile for each end customer. If your customer is a company, create one profile for the company. If your customer is a person, create one for that person. To tell people within a company apart, you can also send an opaque identifier in metadata.user_id.

Should we create profiles for our own employees?

No. Profiles are for your end customers. Your own usage doesn't need a user profile.

Can we use our own customer IDs instead of profile IDs?

Not currently. Requests need the ID that Anthropic returns when you create the profile. Store it and send it on each request. You can add your own ID to the profile as a reference.

Are there limits on profile creation?

Your organization can hold any number of profiles. Creating profiles is rate limited, so contact your account team before you create profiles for a large number of existing customers.

Do user profiles work on cloud platforms?

Yes, you can use them on AWS, Google Cloud, and Microsoft Foundry, but setup and support differ by platform and model. In some cases, you need to link your cloud account to your Claude organization. Before you create your first profile, see Use user profiles on a cloud platform.

Did this answer your question?