Skip to main content

Install and use Claude Duet for Mac

Claude Duet for Mac gives Claude Duet its own window with the same account, chats, and tasks as on your phone and the web. This article explains how to install, sign in to, and update the app, and what it can use on your Mac.

Claude Duet for Mac is available on Pro, Max, Ultra, and Team plans, and on Enterprise plans in the private beta.

What you need

  • A Mac with Apple silicon and macOS 26.5 or later

  • A supported plan. On Team and Enterprise plans, Claude Duet must be on for your organization.

  • A country where Claude Duet is available. Learn more about getting started with Claude Duet.

On other Macs, use Claude Duet at claude.ai/duet.

Install the app

To install Claude Duet for Mac:

  1. Open the file you downloaded.

  2. Drag Claude Duet to Applications.

  3. Open Claude Duet from Applications and sign in.

If the app asks you to move it to Applications, it's running from the download and can't update itself there. To move it:

  1. Click "Quit and show in Finder."

  2. Drag the app to Applications. If your Mac asks for an administrator's password, drag it to your home folder instead.

  3. Open the app again.

Sign in

Sign in with Google, your email address, or your organization's single sign-on. macOS may ask to share your age range first. You must be 18 or older.

To sign in by email, click "Sign in" in the email we send. The page that opens shows a six-digit code. Type it into Claude Duet.

If you have trouble signing in:

  • If Google blocks sign-in with your work account, sign in with your email instead.

  • Sign in with Apple isn't available in the Mac app. If you made your account with Apple, use the email address shown in your Claude account settings.

  • If your Mac uses Reduced Security on macOS 27 and you can't sign in, use claude.ai/duet.

  • If your organization requires a specific browser for single sign-on, sign-in may not finish in the app. Use claude.ai/duet for now.

You buy plans and usage credits on the web, not in the app. The app opens claude.ai for you.

Get updates

The app downloads updates by itself and usually installs them when you quit. To check now, choose Claude Duet > Check for Updates.

If your Mac account isn't an administrator and the app is in Applications:

  1. Click "Install Update" when asked.

  2. Enter an administrator's password.

  3. Click "Install and Relaunch" if asked.

If you see Can't update on this Mac, follow the message in the alert. If your organization manages updates, ask your admin.

Choose what the app can use

macOS asks you before the app sends notifications or uses your microphone, camera, photos, location, calendars, or reminders. Change these in System Settings > Privacy & Security and System Settings > Notifications.

To share a file, attach it, drop it in, or open it with the app.

To attach a picture of another app's window, click "+" and choose "Take Window Screenshot." The picture uploads when you pick the window, and Claude sees it when you send it.

Show your status in the menu bar, in Settings > General, is off by default. To use it, first turn on Show Claude Duet in the menu bar. When it's on, a short status like "In a call" appears only in your menu bar. To do this, the app checks:

  • When you last typed, clicked, or scrolled

  • The app in front

  • Other apps' microphone use and calls

  • Screen mirroring, screen lock, sleep, the screen saver, and user switching

  • Connected displays, power, and time zone

Use calls, Calendar, Reminders, apps, and folders

Calls

Choose "Talk with Claude" or press Control-Command-T to start a voice call.

The call keeps listening while you use other apps, for up to an hour, and after you minimize or close the window or hide the app. The call ends sooner if nobody speaks. Claude may act on requests it hears without waiting for you to click "Send." On Enterprise plans and in some organizations, requests it hears while you're in other apps wait for "Send." Locking your Mac or putting it to sleep ends the call.

Note: What's said on a call, including by people nearby, can be saved in the chat, so let them know before you start.

Calendar and Reminders

Calendar and Reminders are available on Pro, Max, and Ultra plans in the United States. Claude can read, add, change, and delete events and reminders on your Mac after you allow it.

Choose whether it asks first in Settings > This Mac. With Always, Claude still asks before deleting, changing more than five items at once, changing an event with invitees, or changing a whole repeating series. It can also ask when the chat isn't on screen, such as for a message from your phone.

Apps and folders

Claude can see, click, and type in apps you allow. You approve each app, not each step, and Claude can see your whole screen when it has full control. This is in beta and off by default. On Team and Enterprise plans, an Owner must turn on computer use for your organization first. Then, to use it on your Mac, turn it on in Settings > This Mac and allow Accessibility and Screen Recording in System Settings.

Claude takes screenshots as it works, even if your Mac is locked, and saves them with your conversation. It can do anything the apps you allow can do, including changing or deleting files anywhere on your computer. What Claude sees on screen can contain instructions meant to mislead it. This is called prompt injection. Claude can make mistakes, no safeguards are perfect, and some actions can't be undone.

Claude can also search and read files in folders you add in Settings > This Mac, even while your Mac is locked. It's designed to ask first unless "Always allow" is on. Adding a folder doesn't let Claude change the files in it. You can add your home folder, except its Library and hidden files. You can't add system or source code folders. Files Claude uses are processed on Anthropic's servers, and what it finds stays with your conversation even if you remove the folder. On Team and Enterprise plans, your organization's computer use setting covers folders too.

To use apps and folders from your phone, turn on "Use this Mac from your other devices" in Settings > This Mac and allow computer use there. You can use one Mac at a time. It must be awake with Claude Duet open, and unlocked to use apps. To keep your Mac available, confirm it's you on the Mac every 18 hours. On Team and Enterprise plans, your organization must also have Remote Control (a Claude Code setting that's off by default) and Computer access turned on.

The first time you use your Mac from your phone, Claude asks to limit the chat to your trusted devices. This can't be undone. Sign in again if prompted. To keep using that chat, verify each device every 18 hours with your face, fingerprint, or passkey, or by signing in again. Some features, such as routines, work differently in that chat.

What's not in the Mac app yet

You can't look up people in your Mac's contacts yet.

Remove the app

To remove Claude Duet from your Mac:

  1. Log out of each account.

  2. Quit the app.

  3. Move the app from Applications to the Trash.

Your chats stay in your Claude account.

Manage the app for your organization

The Mac app follows your organization's Claude Duet setting. The Mobile app restriction setting doesn't apply to it.

Apps and folders follow your organization's Computer use setting for Claude Desktop, which is off by default. An Owner or Primary Owner can turn it on in Organization settings > Capabilities > Claude Desktop > Computer use. Members with a custom role also need the Computer use permission. If it's already on for Claude Desktop, it's on for Claude Duet too. Each member still chooses whether to use it.

Your App access list also applies to Claude Duet, except when a member shares their screen on a call. Computer use and folders aren't available to organizations with the HIPAA-ready configuration, zero data retention (ZDR) for Claude Code, customer-managed encryption keys (CMEK), a custom data retention period, or FERPA or K-12 settings. If you limit Claude Desktop's folders in Organization settings, folders aren't available in Claude Duet. If your organization blocks unattended use, computer use and folders aren't available.

Claude Duet chats, including screenshots and text from files, aren't in the Compliance API yet. Don't rely on Cowork monitoring for a record of these chats. Turning off Cowork or auto mode for your organization doesn't affect Claude Duet. Using hooks to restrict computer use or folders isn't supported. Rules for other tools, such as Read, don't apply to either feature.

Computer use and folders follow the computer use, folder, and organization limits in Claude Desktop's configuration profile, but not its tool policies. To apply other settings, deploy a second profile for the preference domain com.anthropic.aibo.macOS, with the same key names.

You can use the following keys:

  • forceLoginOrgUUID: Only users in the listed organizations can sign in.

  • disableMultiAccount: true allows one account at a time and removes the others from the Mac.

  • disableAutoUpdates: true turns automatic updates off. It also turns off Check for Updates, so deploy new versions yourself.

  • computerUseEnabled: false turns computer use off. It doesn't turn off folders.

To block all Claude accounts, set inferenceProvider or bootstrapUrl, together with deploymentMode set to 3p or disableDeploymentModeChooser set to true.

bootstrapUrl doesn't count when bootstrapEnabled is false, and deploymentMode set to 1p lifts the block.

Values count only when the profile enforces them. Sign-in limits apply the next time the app opens. Claude Duet doesn't read Claude Desktop's other keys, such as its proxy settings.

Did this answer your question?