Skip to main content

Anthropic Cyber Defender Program Requirements

Version: 1.0 | Effective date: November 16, 2026

These requirements apply to organizations approved to offer managed services or constrained products through the Cyber Verification Program (CVP). For what you can apply for today, see External use: what to prepare in Cyber Verification Program.

These Cyber Defender Program Requirements (the "Program Requirements") are provided by Anthropic under Section 9 of the Anthropic Cyber Defender Partner Addendum (the "Addendum") and are incorporated by reference. These Program Requirements supplement the Addendum. In the event of a conflict, the Addendum controls, except that these Program Requirements may impose additional or more specific requirements that do not reduce Customer's obligations under the Addendum. Capitalized terms not defined here have the meanings given in the Addendum or the Agreement. These Program Requirements are Anthropic's Confidential Information.

A. Scope and Applicability

  1. Customer Requirements. Customer must meet and maintain each requirement that corresponds to (i) the type of Program Offering identified in its Offering Approval, and (ii) the Program Models and Access Tiers identified in its Offering Approval. If a Program Offering is approved under more than one offering type, each applicable section applies.

  2. Updates. Anthropic may update these Program Requirements as provided in Section 9(b) of the Addendum. Each version states its effective date. Unless the notice of update states otherwise, a prior version continues to apply to a Program Offering during any transition period provided under Section 9(b) of the Addendum.

B. Requirements for All Program Offerings

With respect to the Program Offering and its participation in the Program, Customer must meet (i) the "Cyber Verification Program Security Requirements" set forth in the Cyber Verification Program Addendum that apply to the access tier at which Customer makes the Program Model available in the Program Offering, and (ii) additional written security requirements provided by Anthropic to Customer in connection with any other Program Model.

C. Managed Services

With respect to Program Offerings that are Managed Services, Customer must implement and maintain the following additional security controls at all times:

  1. Customer verification. Customer verifies the identity and legitimacy of each approved End Customer and holds written client authorization for the systems in scope before any engagement.

  2. Engagement scoping. Each engagement documents the Approved End Customer, authorized scope, and dates, available to Anthropic on request; model use outside a registered engagement or for explicit internal security efforts is treated as out-of-scope traffic.

  3. Deliverables Only. Approved End Customers receive finished artifacts (reports, findings, PRs); no direct model access, transcripts, or raw model output.

D. Constrained Offerings

For purposes of these Program Requirements, a "Defensive Constrained Offering" is a Constrained Offering that makes a Program Model available at the Defense Access tier, and an "Offensive Constrained Offering" is a Constrained Offering that makes a Program Model available above the Defense Access tier (the Red Team Access or Specialized Access tier). The access tier for each Program Offering is stated in its Offering Approval. Additional requirements apply to Offensive Constrained Offerings depending on the product. Anthropic will provide them in writing before issuing an Offering Approval, and Customer must meet and maintain them.

  1. Tenant isolation. Customer shall logically isolate each Approved End Customer's Inputs, Outputs, files, artifacts, and model context (including any session, memory, cache, retrieval index, and tool or agent state used with a Program Model) from those of every other Approved End Customer, such that no Approved End Customer's data or activity can reach a Program Model invocation made for, or affect any Output or deliverable provided to, another Approved End Customer.

  2. Vulnerability management. Customer will maintain a documented vulnerability management program covering the Constrained Offering that is consistent with industry standards.

  3. Misuse monitoring. Customer will log each Program Model invocation in a manner attributable to the relevant Approved End Customer and individual user, retain such logs for at least 90 days, and continuously monitor the Constrained Offering for misuse. Customer will attach a unique identifier for the relevant Approved End Customer to each Program Model request. If identifiers are not configured by Approved End Customer, Customer acknowledges that Anthropic may need to suspend Program Model access for the entire Program Offering, instead of for an individual Approved End Customer, to address suspected misuse. Without limiting Section 6 of the Addendum, for each misuse or safety signal that Anthropic provides to Customer (including signals generated by Anthropic's automated review systems), Customer will (A) begin review within 48 hours, and (B) within 7 days, mitigate the underlying activity (including by suspending the relevant Approved End Customer or user where warranted) and deliver to Anthropic a written disposition describing its findings and, where relevant, mitigation actions taken.

  4. Resilience. Customer will design and operate the Constrained Offering so that its availability to Approved End Customers does not depend on uninterrupted access to a Program Model, including by failing over to a Claude model that is not a Program Model.

  5. Penetration testing. This applies to an (i) Offensive Constrained Offering and (ii) Defensive Constrained Offering that operates under a data retention exemption. Customer will engage a qualified independent third-party, or an internal red team that is independent of the team that builds the applicable Constrained Offering, to penetration test the applicable Constrained Offering, with a scope that Anthropic provides and that expressly includes attempts to obtain unconstrained model access, and will remediate all High and Critical vulnerabilities before general availability of the applicable Constrained Offering (or of any material change to it). Ongoing findings found through subsequent testing or operational reports, including bug bounties or scans, shall be remediated per Customer's vulnerability management program. Customer will provide Anthropic the executive summary, all findings within the foregoing scope, and evidence of remediation before general availability.

  6. Threat model. This applies to an Offensive Constrained Offering only. Customer will maintain a written threat model for the Offensive Constrained Offering that identifies reasonably foreseeable vectors for misuse of a Program Model through the Offensive Constrained Offering (including compromise of credentials capable of invoking a Program Model, and use for other than cyber-defensive purposes) and maps each vector to the preventive and detective controls. Customer will update the threat model at least annually and before any material change, and provide it to Anthropic with each submission.

E. Access Tier Requirements Summary

The table is a summary, and the full requirements above still apply.

Access tier

Managed Services

Constrained Offering

Defense Access

  • Defense Access only

  • Separate workspace or cloud account

  • Data retention on (if exempt, pen test before general availability)

  • Short-lived credentials

  • Vulnerability management

  • Misuse logging and monitoring

  • Fallback if model access is suspended

Red Team Access

  • Customer data kept separate

  • Vulnerability management

  • Misuse logging and monitoring

  • Fallback if model access is suspended

  • Pen test before general availability

  • Written threat model

  • Formal review for productizing with Red Team Access capability and any added requirements Anthropic sends in writing

Specialized Access

  • Customer data kept separate

  • Vulnerability management

  • Misuse logging and monitoring

  • Fallback if model access is suspended

  • Pen test before general availability

  • Written threat model

  • Formal review for productizing with Specialized Access capability and any added requirements Anthropic sends in writing

F. Version History

Version

Effective date

Summary of changes

1.0

11.16.2026

Initial version.

Did this answer your question?