Skip to main content

Make your own home screen widgets with Claude for Android

You can ask Claude to make a widget in a chat, then add it to the home screen of your Android phone or tablet. This article explains how to make, change, and delete a widget, what it can access, and where its data is saved.

Widgets are in beta on the Pro, Max, and Ultra plans.

These widgets are separate from the Claude widget that starts a new chat. Learn more about using the Claude widget on Android.

Before you begin

  • You need the latest version of the Claude app on Android 12 or later, and Android System WebView 140 or later.

  • Claude makes the best widgets with the newest Opus or Sonnet model.

Make a widget

Ask Claude for a widget in a chat. For example, "Make me a home screen widget that tracks my water." You can also start from a template in Settings > Widgets in the Claude app.

You can't make a widget in an incognito chat.

Add a widget to your home screen

Add it from the chat

  1. On the widget's card in the chat, tap "Allow" if it asks.

  2. Pick a size.

  3. Tap "Add to home screen."

  4. Confirm when your home screen asks.

Add it from your home screen

  1. Touch and hold your home screen, then tap "Widgets."

  2. Find Claude, then add Widget in the size you want.

  3. Choose your widget from the list.

Widgets work in your default home app, and aren't made for the lock screen.

Change the size

Touch and hold the widget, then drag its edges. Widget text grows with your font size where it has room. If the text is too small, ask Claude for larger text, or use a larger size.

Open the widget's page

To open the widget's page, tap the widget outside its buttons, or tap it in Artifacts.

Change or fix a widget

To change or fix a widget, ask Claude in the chat where you made it, or use the Tell Claude what to change box on the widget's page. If a widget can't load or a new version can't be installed, you may see "Fix with Claude."

Changes to widgets usually install by themselves. If the widget shows "Update," the old version runs until you update it. You'll see the option to update your widget when:

  • It has a scheduled task

  • You asked for the change on another device, and the widget uses a connected app or Claude, or sends your text to a website

If a new version needs more access, it asks before updating.

Sharing

You can't share a widget. Another person can ask Claude for their own.

What a widget can access

Allow access

A widget that uses a connected app (a connector), Claude, or an outside website waits until you tap "Allow" in the Claude app. After that, it can use them even while the app is closed. Each widget can use one connected app, and a scheduled task can combine content from more.

A widget that gets an app's content from a scheduled task doesn't ask. A scheduled task can use most apps you've connected to Claude, including ones you connect later.

To stop new content, delete the task. Deleting a widget removes its content from the widget, but copies may still be in other places, for example, the chat where you made the widget.

For some sites that ask for a credit, the widget's page names the source of the data. You're responsible for following the terms of the services your widget uses, including any limits on automated access.

  • Changes: A widget normally changes things in a connected app only after you tap it. To delete or take a similar action, it usually shows "Tap again," and a second tap runs it. In some cases, the app shows the details and asks first, for example before it sends an email or a message, or when the widget also uses Claude.

  • Safety checks: Claude can check what a widget sends out, including between your taps. These checks count toward your usage limits.

  • Links: The app usually shows the address and asks before it opens a link. A link to a site you allowed can open right away.

  • Your home screen app: This app shows the widget, so it can read what the widget shows and press its buttons.

Take back access

To take back access to Claude or a connected app:

  1. Open the widget's page.

  2. Tap the menu at the top, then tap "Permissions."

  3. Turn off the switch.

The widget pauses until you tap "Allow" again. If it uses a connected app or a scheduled task's data, the Claude app asks first, because the widget's saved data is deleted.

You can also delete the widget, or disconnect its app in Settings. A widget that uses the app then loses its saved data. So does a widget whose scheduled task was set up to read that app, but the task keeps running. Data that a task took from your other connected apps can stay until you delete the widget. To take back a website's access, delete the widget.

Type or share text

Some widgets take text, up to 500 characters at a time. You can type it in a sheet that the Claude app shows, or choose "Send to widget" in another app's share or text menu. What you type or share can go to Claude, a connected app, or a site you allowed, and the sheet says where. Be mindful of the content you enter, and avoid sharing sensitive information like passwords or verification codes.

Apps and sites a widget can't use

A widget can't use:

  • Most apps for finance, health, or fitness. This kind of information can still reach a widget through a connector you add yourself, a website, an email, or text that you type or share.

  • Zapier, Square, and Amazon Selling Partner.

  • Claude Docs (Google Sheets works), Claude Data, and the connector that starts Claude Code sessions.

  • Sites that need a key.

  • Your location. Tell Claude the city instead.

A timer or reminder on a widget doesn't ring or send a notification.

How often a widget updates

A widget usually loads new data every 15 to 60 minutes, even while the screen is off. It loads less often when the phone isn't being used. With Battery Saver on, it updates only when you tap a button on it or open Claude.

Open the Claude app while you're online at least once a week. Otherwise, the widget can stop getting new content from connected apps, Claude, or a scheduled task, and say "Update in Claude." A scheduled task keeps running until you delete it.

Usage and limits

Making or changing a widget counts toward your plan's usage limits. So does each answer a widget gets from Claude. Each widget can ask Claude 30 times a day on each device. After that, it says "Daily limit reached."

Past your plan's limit, new widgets, changes, answers, task runs, and safety checks use your usage credits if they're on, even while the app is closed. If you turned on auto-reload, it can buy more credits. To stop this, open the widget's page in the Claude app and delete the widget, or turn off usage credits. Deleting the widget usually stops its scheduled task too. If it doesn't, delete the task under Scheduled. Learn more about managing usage credits.

Without credits, a widget that asks Claude says "Usage limit reached," and that can stay for 30 minutes or more after you add credits.

Widgets with a scheduled task

For content such as a morning digest, Claude sets up a scheduled task in the chat, and each run counts toward your usage limits. Claude is told not to send email or messages from a widget's task. It can save a Gmail draft, or show the text on the widget.

The task keeps running if you remove the widget from the home screen, sign out, or uninstall the app. To stop it, delete the task under Scheduled. Deleting the widget in the app usually does that too. Learn more about scheduled tasks.

Your widget's data

Counts, lists, and other things you enter are saved on the device where you entered them. They don't sync to another device, and they aren't in your backups. A widget can send them to a site you allowed, a connected app, or Claude.

You lose them when you:

  • Sign out of Claude, or your session ends (for example, it expires or you use Log out of all devices)

  • Uninstall Claude, or clear its storage

  • Move to a new phone

  • Switch to another account or organization, if the widget uses a connected app or a scheduled task

  • Delete the widget or its artifact

  • Disconnect or turn off an app the widget uses

  • Take back the widget's access under Permissions, if it uses a connected app or a scheduled task's data

  • Ask Claude to change which services or actions the widget uses

If you get signed out and sign back in to the same account within 30 days, your widgets usually come back by themselves, without what you entered. Otherwise, open each widget in Artifacts, tap "Allow" if it asks, and choose it again on your home screen.

Sensitive information

Claude is told not to show passwords or bank, card, or government ID numbers in a widget. Text from a connected app can still show one.

If a widget shows a notice

  • "Couldn't update": Tap it. If it stays, open the widget's page and tap "Fix with Claude" or "Ask Claude" if one shows.

  • "Couldn't load widget": Tap it, or ask Claude to fix it.

  • "Update the Claude app" or "Update Android System WebView": Update it in Google Play.

  • "This widget isn't available for this account": Your plan doesn't include widgets. If the widget has a scheduled task, delete the task under Scheduled.

Report a widget

Open the widget's page, tap the menu at the top, then tap "Report content."

Remove or delete a widget

To remove a widget, drag it to Remove on your home screen. This doesn't delete the widget or stop its scheduled task.

To delete a widget, open its page, tap the menu at the top, then tap "Delete widget." This also deletes its artifact, its copies on your other devices, and usually its scheduled task with the past runs and their chats. It can't be undone. If you delete the artifact somewhere else, delete its task under Scheduled too.

Requests the widget already sent to Claude, including safety checks, are kept according to our data retention practices, even after you delete it. Learn more in How long do you store my data?

Did this answer your question?