Skip to main content

Make your own Home Screen widgets with Claude for iOS

You can ask Claude to make a widget in a chat, then add it to the Home Screen on your iPhone or iPad. This article explains how to make, change, and delete a widget, what it can access, and where its data is saved.

Widgets are in beta on the Pro, Max, and Ultra plans.

These widgets are separate from the Claude widget that starts a new chat, dictation, or a photo. Learn more about using the Claude widget on iOS.

Before you begin

  • You need the latest version of the Claude app on an iPhone or iPad with iOS 26.4 or iPadOS 26.4 or later. On older versions, Widgets isn't in the Add Widget list.

  • The extra large size needs an iPhone with iOS 27.

  • Claude makes the best widgets with the newest Opus or Sonnet model.

Make a widget

Ask Claude for a widget in a chat. For example, "Make me a water tracker widget." You can also start from a template in Settings > Widgets in the Claude app.

You can't make a widget in an incognito chat.

Add a widget to your Home Screen

On iPhone or iPad:

  1. Open the Claude app once so your device gets the widget.

  2. Touch and hold the Home Screen, then tap "Edit."

  3. Tap "Add Widget."

  4. Choose Claude, then swipe to Widgets in the size you want.

  5. Tap "Add Widget." A sheet opens.

  6. Tap "Choose," then tap your widget.

  7. Tap outside the sheet to close it.

A small widget can also show in StandBy, CarPlay, and on an iPad Lock Screen.

Show another widget

Touch and hold the widget, tap "Edit Widget," and choose another.

Change the size

Touch and hold the widget, then tap a size.

If your device's text size is above the default, widget text gets larger where it has room. At accessibility text sizes, a large widget shows less content in larger text.

If you can't find or use Widgets

  • Claude isn't in the Add Widget list: iOS hides the widgets of apps that require Face ID or Touch ID. Touch and hold the Claude icon, then tap "Don't Require Face ID."

  • Claude is in the Add Widget list, but Widgets isn't: Update to iOS 26.4 or iPadOS 26.4 or later, and update the Claude app.

  • You see "This widget isn't available for this account": Your plan doesn't include widgets.

Change or fix a widget

To change or fix a widget, ask Claude in the chat where you made the widget. For example, "Set the goal to 10." You can also open the widget in Artifacts and type the change in the box at the bottom. This starts a new chat. If the widget fails to load, you may see "Fix with Claude." If colors are hard to tell apart, ask Claude to add words or symbols.

A new version usually installs by itself. If it needs more access, or changes a widget that gets its content from a scheduled task or a chat, the widget shows "Update." Tap it, then tap "Allow" or "Update" in the Claude app.

Sharing

You can't share a widget, in the app or on the web. If you copy its link, the link opens only for you. Another person can ask Claude for their own widget.

What a widget can access

Allow access

A widget that uses a connected app (a connector), your location, Claude, or an outside website waits until you tap "Allow" in the Claude app. After that, it can use them even while the app is closed. Each widget can use one connected app, and a scheduled task can combine content from more. You're responsible for following the terms of the services your widget uses, including any limits on automated access.

A widget that gets an app's content from a scheduled task or a chat doesn't ask. A scheduled task can use most apps you've connected to Claude, including ones you connect later.

To stop new content, delete the task. Deleting a widget removes its content from the widget, but copies may still be in other places, for example, the chat where you made the widget.

If the sheet where you tap "Allow" says "Can read and make changes," tapping a button in the widget can change things in the connected app, such as archiving an email. For some sites that ask for a credit, the widget's page names the source of the data.

Claude can check a widget's actions for safety. These checks count toward your usage limits.

Take back access

  • For a connected app or Claude: Open the widget in Artifacts, tap "···," then "Permissions," and turn off the switch. For a connected app, tap "Pause widget and delete data." On the web, open the menu on its title, then "Details," then "Permissions." The widget stops at once on the device you use, and on others the next time it tries to use the app or Claude, or when you open the Claude app. It then says "Update in Claude." If you take back access to a connected app, the widget also loses its saved data.

  • For websites or your location: Delete the widget. Turning off location for Claude in your iOS Settings stops new location readings.

If you disconnect an app

If you disconnect an app or turn off its connector, a widget that uses the app or connector loses its saved data. A widget that gets the app's content from a scheduled task loses its data if Claude also listed that app in the widget. The task keeps running, and its last content comes back when you connect again and open the Claude app.

Apps and sites a widget can't use

A widget can't use:

  • Claude Docs, including documents and sheets (Google Sheets works)

  • Claude Data

  • Most apps for finance, health, or fitness, such as QuickBooks, TurboTax, Credit Karma, Stripe, and Strava. This kind of information can still reach a widget through a connector you add yourself, a website, or an email.

  • Zapier, Square, and Amazon Selling Partner

  • Connectors that start Claude Code sessions

A widget that needs one of these apps says so, for example, "Can't use Stripe."

Some widgets can't use sites that need a key.

If the card says it "Can't reach" a connector you added yourself, give it a short, plain name and try again.

Use your location

Add the widget like any other, then tap "Allow." iOS asks for location access once for Claude widgets. The request may appear on a widget that doesn't use your location. If the Claude app has no location access yet, iOS asks for that too.

If the widget shows "Tap to use location," "Turn on location," or "Allow location for widgets," tap it. A widget that uses your location can send it to Claude and to the sites you allowed, even while the app is closed. By default, the location is rounded to about one kilometer.

To give a widget your exact location, turn on Exact location on its page. To update a widget as you move, turn on Update when you move. iOS then asks to always allow location. Turning it on applies to all your location widgets, and will allow the widget to access your location in the background. You can change this permission at any time in iOS Settings.

How often a widget updates

iOS decides when a widget loads new data. For a widget you look at often, expect new data every 15 to 60 minutes. This may take longer at certain times of day, for example at night.

Open the Claude app at least once a week if the widget uses a connected app, Claude, or your location, or gets its content from a scheduled task or a chat. After about seven days without the app, the widget can stop getting new content and say "Update in Claude." It stops reading your location after seven days. A scheduled task keeps running until you delete it.

Usage and limits

Making or changing a widget counts toward your plan's usage limits. So does each answer a widget gets from Claude. Each widget can ask Claude 30 times a day on each device. After that, it can say "Daily limit reached."

Past your plan's limit, new widgets, changes, answers, and safety checks use your usage credits if they're on, even while the app is closed. If you turned on auto-reload, it can buy more credits. To stop this, delete the widget and check Scheduled for its task, or turn off usage credits in Settings > Usage. Without credits, a widget that asks Claude says "Usage limit reached." Learn more about managing usage credits.

Widgets with a scheduled task

For content such as a morning digest, Claude sets up a scheduled task. Each run counts toward your usage limits, and past them it uses usage credits if you have them on.

The task keeps running if you remove the widget from the Home Screen, sign out, or delete the app. To stop it, ask Claude, delete the task under Scheduled, or delete the widget. Deleting the widget doesn't stop a task in a project or a task you made yourself. Learn more about scheduled tasks.

Report a widget

Open the widget in Artifacts, or tap it on the Home Screen outside its buttons. Then tap "···" and "Report content."

If you change to a plan without widgets

The next time you open the Claude app, the widget says "This widget isn't available for this account." If your new plan has no scheduled tasks, the widget's task is saved but won't run. If it has them, delete the task under Scheduled.

Your widget's data

Counts, streaks, lists, and other things you enter are saved on the device where you entered them. They don't sync to another device, and they aren't in your device's backups. A widget can send them to a site you allowed, a connected app, or Claude.

You lose them when you:

  • Sign out of Claude, or your session ends (for example, it expires or you use Log out of all devices)

  • Switch to another account or organization, if the widget uses a connected app or your location, or gets its content from a scheduled task or a chat (other widgets keep them until you switch back)

  • Delete the Claude app

  • Move to a new device

  • Delete the widget or its artifact

  • Disconnect or turn off an app the widget uses

  • Disconnect or turn off an app the widget's scheduled task uses, if Claude listed that app in the widget

  • Take back the widget's access to an app

  • Ask Claude for a change that adds a site or more access, or that removes a connected app, your location, Claude, or content from a scheduled task or a chat

After you sign in again, reinstall the app, or move to a new device, your widgets come back when you open the Claude app. What you entered is gone. You may need to add the widgets to the Home Screen and tap "Allow" again.

Hide private values on a locked device

Claude tries to mark values such as money, health, and messages as private, and it can miss some. iOS hides them only if you turn off Lock Screen Widgets in Settings > Face ID & Passcode.

Claude is told not to show passwords or bank, card, or government ID numbers in a widget. Text from a connected app can still show one.

Remove or delete a widget

To remove a widget from your Home Screen, touch and hold it, tap "Remove Widget," then tap "Remove." This doesn't delete the widget or stop its scheduled task.

To delete a widget:

  1. Open the widget in Artifacts.

  2. Tap the three-dot menu "···."

  3. Tap "Delete."

If the alert names a scheduled task, that task and its past runs are deleted too. Chats from those runs can be deleted too.

Requests that the widget already sent to Claude, including safety checks, are kept according to our data retention practices, even after you delete it. Learn more in How long do you store my data?

Did this answer your question?