Skip to main content

Make your own Home Screen widgets with Claude for iOS

You can ask Claude to make a widget in a chat, then add it to the Home Screen on your iPhone or iPad. This article explains how to make, change, and delete a widget, what it can access, and where its data is saved.

Widgets are in beta on the Pro, Max, and Ultra plans.

These widgets are separate from the Claude widget that starts a new chat, dictation, or a photo. Learn more about using the Claude widget on iOS.

Before you begin

  • You need the latest version of the Claude app on an iPhone or iPad with iOS 26.4 or iPadOS 26.4 or later. On older versions, Widgets isn't in the Add Widget list.

  • The extra large size needs an iPad, or an iPhone with iOS 27. For an older widget, ask Claude to add the iPad size.

  • Claude makes the best widgets with the newest Opus or Sonnet model.

Make a widget

Ask Claude for a widget in a chat. For example, "Make me a water tracker widget." You can also start from a template in Settings > Widgets in the Claude app.

You can't make a widget in an incognito chat.

Add a widget to your Home Screen

On iPhone or iPad:

  1. Open the Claude app once so your device gets the widget.

  2. Touch and hold the Home Screen, then tap "Edit."

  3. Tap "Add Widget."

  4. Choose Claude, then swipe to Widgets in the size you want.

  5. Tap "Add Widget." A sheet opens.

  6. Tap "Choose," then tap your widget.

  7. Tap outside the sheet to close it.

A small widget can also show in StandBy, CarPlay, and on an iPad Lock Screen.

Show another widget

Touch and hold the widget, tap "Edit Widget," and choose another.

Change the size

Touch and hold the widget, then tap a size.

If your device's text size is above the default, widget text gets larger where it has room. At accessibility text sizes, a large widget shows less content in larger text.

If you can't find or use Widgets

  • Claude isn't in the Add Widget list: iOS hides the widgets of apps that require Face ID or Touch ID. Touch and hold the Claude icon, then tap "Don't Require Face ID."

  • Claude is in the Add Widget list, but Widgets isn't: Update to iOS 26.4 or iPadOS 26.4 or later, and update the Claude app.

  • You see "This widget isn't available for this account": Your plan doesn't include widgets.

Add a widget to your Lock Screen

To add a widget to your Lock Screen:

  1. Touch and hold the Lock Screen.

  2. Tap "Customize."

  3. Tap the area above or below the clock.

  4. Choose "Claude."

  5. Add "Widgets."

Tap the widget you just added to choose which one it shows.

Use a widget from Control Center

A control runs your widget's main action, such as logging a glass of water. To add one:

  1. Open Control Center.

  2. Tap "+."

  3. Tap "Add a Control."

  4. Under Claude, choose "Widget action."

  5. Choose your widget.

You can also use this control as a Lock Screen button or with the Action button.

Not every widget has a Lock Screen version or a control. If yours doesn't, ask Claude to add one.

Change or fix a widget

To change or fix a widget, ask Claude in the chat where you made the widget. For example, "Set the goal to 10." You can also open the widget in Artifacts and type the change in the box at the bottom. This starts a new chat. If the widget fails to load, you may see "Fix with Claude." If colors are hard to tell apart, ask Claude to add words or symbols.

A new version usually installs by itself. If it needs more access, or changes a widget that gets its content from a scheduled task or a chat, the widget shows "Update." Tap it, then tap "Allow" or "Update" in the Claude app.

Sharing

You can't share a widget, in the app or on the web. If you copy its link, the link opens only for you. Another person can ask Claude for their own widget.

What a widget can access

Allow access

A widget that uses a connected app (a connector), your location, Claude, or an outside website waits until you tap "Allow" in the Claude app. After that, it can use them even while the app is closed. Each widget can use one connected app, and a scheduled task can combine content from more. You're responsible for following the terms of the services your widget uses, including any limits on automated access.

A widget that gets an app's content from a scheduled task or a chat doesn't ask. A scheduled task can use most apps you've connected to Claude, including ones you connect later.

To stop new content, delete the task. Deleting a widget removes its content from the widget, but copies may still be in other places, for example, the chat where you made the widget.

If the sheet where you tap "Allow" says "Can read and make changes," tapping a button in the widget can change things in the connected app, such as archiving an email. For some sites that ask for a credit, the widget's page names the source of the data.

Claude can check a widget's actions for safety. These checks count toward your usage limits.

Take back access

  • For a connected app or Claude: Open the widget in Artifacts, tap "···," then "Permissions," and turn off the switch. For a connected app, tap "Pause widget and delete data." On the web, open the menu on its title, then "Details," then "Permissions." The widget stops at once on the device you use, and on others the next time it tries to use the app or Claude, or when you open the Claude app. It then says "Update in Claude." If you take back access to a connected app, the widget also loses its saved data.

  • For websites or your location: Delete the widget. Turning off location for Claude in your iOS Settings stops new location readings.

If you disconnect an app

If you disconnect an app or turn off its connector, a widget that uses the app or connector loses its saved data. A widget that gets the app's content from a scheduled task loses its data if Claude also listed that app in the widget. The task keeps running, and its last content comes back when you connect again and open the Claude app.

Apps and sites a widget can't use

A widget can't use:

  • Claude Docs, including documents and sheets (Google Sheets works)

  • Claude Data

  • Most apps for finance, health, or fitness, such as QuickBooks, TurboTax, Credit Karma, Stripe, and Strava. This kind of information can still reach a widget through a connector you add yourself, a website, or an email.

  • Some other connectors that the directory lists under finance or health

  • Connectors that start Claude Code sessions

A widget that needs one of these apps says so, for example, "Can't use Stripe."

Some widgets can't use sites that need a key.

If the card says it "Can't reach" a connector you added yourself, give it a short, plain name and try again.

Use your location

Add the widget like any other, then tap "Allow." iOS asks for location access once for Claude widgets. The request may appear on a widget that doesn't use your location. If the Claude app has no location access yet, iOS asks for that too.

If the widget shows "Tap to use location," "Turn on location," or "Allow location for widgets," tap it. A widget that uses your location can send it to Claude and to the sites you allowed, even while the app is closed. By default, the location is rounded to about one kilometer.

To give a widget your exact location, turn on Exact location on its page. To update a widget as you move, turn on Update when you move. iOS then asks to always allow location. Turning it on applies only to that widget (or to all your location widgets in app versions before 1.261218), and will allow the widget to access your location in the background. You can change this permission at any time in iOS Settings.

How often a widget updates

iOS decides when a widget loads new data. For a widget you look at often, expect new data every 15 to 60 minutes. This may take longer at certain times of day, for example at night.

Open the Claude app at least once a week if the widget uses a connected app, Claude, or your location, or gets its content from a scheduled task or a chat. After about seven days without the app, the widget can stop getting new content and say "Update in Claude." It stops reading your location after seven days. A scheduled task may keep running until you delete it.

Usage and limits

Making or changing a widget counts toward your plan's usage limits. So does each answer a widget gets from Claude. Each widget can ask Claude 30 times a day on each device. After that, it can say "Daily limit reached."

Past your plan's limit, new widgets, changes, answers, and safety checks use your usage credits if they're on, even while the app is closed. If you turned on auto-reload, it can buy more credits. To stop this, delete the widget and check Scheduled for its task, or turn off usage credits in Settings > Usage. Without credits, a widget that asks Claude says "Usage limit reached." Learn more about managing usage credits.

Widgets with a scheduled task

For content such as a morning digest, Claude sets up a scheduled task. Each run counts toward your usage limits, and past them it uses usage credits if you have them on.

The task may keep running if you remove the widget from the Home Screen, sign out, or delete the app. To stop it, ask Claude, delete the task under Scheduled, or delete the widget. Deleting the widget doesn't stop a task in a project or a task you made yourself. Learn more about scheduled tasks.

Report a widget

Open the widget in Artifacts, or tap it on the Home Screen outside its buttons. Then tap "···" and "Report content."

If you change to a plan without widgets

The next time you open the Claude app, the widget says "This widget isn't available for this account." If your new plan has no scheduled tasks, the widget's task is saved but won't run. If it has them, delete the task under Scheduled.

Your widget's data

Counts, streaks, lists, and other things you enter are saved on the device where you entered them. They don't sync to another device, and they aren't in your device's backups. A widget can send them to a site you allowed, a connected app, or Claude.

You lose them when you:

  • Sign out of Claude, or your session ends (for example, it expires or you use Log out of all devices)

  • Switch to another account or organization, if the widget uses a connected app or your location, or gets its content from a scheduled task or a chat (other widgets keep them until you switch back)

  • Delete the Claude app

  • Move to a new device

  • Delete the widget or its artifact

  • Disconnect or turn off an app the widget uses

  • Disconnect or turn off an app the widget's scheduled task uses, if Claude listed that app in the widget

  • Take back the widget's access to an app

  • Ask Claude for a change that adds a site or more access, or that removes a connected app, your location, Claude, or content from a scheduled task or a chat

After you sign in again, reinstall the app, or move to a new device, your widgets come back when you open the Claude app. What you entered is gone. You may need to add the widgets to the Home Screen and tap "Allow" again.

Hide private values on a locked device

Claude tries to mark values such as money, health, and messages as private, and it can miss some. iOS hides them only if you turn off Lock Screen Widgets in Settings > Face ID & Passcode.

Claude is told not to show passwords or bank, card, or government ID numbers in a widget. Text from a connected app can still show one.

Remove or delete a widget

To remove a widget from your Home Screen, touch and hold it, tap "Remove Widget," then tap "Remove." This doesn't delete the widget and may not stop its scheduled task.

To delete a widget:

  1. Open the widget in Artifacts.

  2. Tap the three-dot menu "···."

  3. Tap "Delete."

If the alert names a scheduled task, that task and its past runs are deleted too. Chats from those runs can be deleted too. If you delete the artifact somewhere else, delete its task under Scheduled too.

Requests that the widget already sent to Claude, including safety checks, are kept according to our data retention practices, even after you delete it. Learn more in How long do you store my data?

Did this answer your question?