You can save a website login so Claude can sign in for you when it uses its browser. This article explains how saving works, what you can save, and how to remove a login.
Saved logins are in beta and are rolling out gradually on Pro, Max, and Ultra plans in the US.
Saved logins are for the sites you want Claude to use. They don't replace your password manager, and you can't view or export a saved password.
Where you can use saved logins
Saved logins work in:
Claude on the web
Claude for Mac (macOS 15 or later)
Claude for iOS
Claude Duet, except in the Android and Windows apps
Claude can use your saved logins in the cloud browser, and in the built-in browser in Claude for Mac. They don't work in Claude for Android, Claude for Windows, or Claude in Chrome yet.
Save a login
You can save a login by doing the following:
Ask Claude to do something that needs a sign-in.
When the sign-in card appears, open the form and type your details.
Check "Save for next time" and select "Continue."
Choose "Ask every time" or "Always allow."
Select "Save and sign in" or "Always allow and sign in."
To skip saving, leave the box unchecked or select "Sign in without saving." You can save one login per site. If the site rejects the password, Claude may remove the login you just saved.
Choose how Claude uses a saved login
You choose for each login, and you can change it later.
| Ask every time (default) | Always allow |
Signing in | You approve each sign-in with your passkey | Claude can sign in without asking |
How it's stored | Encrypted and locked with your passkey | Encrypted with a key Anthropic holds |
If you lose your passkey | You must enter the password again | Claude can keep using the stored login |
Scheduled tasks | Requires your approval to sign in each time | You approve each task the first time |
When you save a login with either permission mode, Anthropic can see the site and your username. After Claude signs in to a site, it can stay signed in without asking again. See How long Claude stays signed in below.
Ask every time
This mode requires using a passkey, which you confirm with your face, fingerprint, screen lock, or phone. Claude helps you set one up the first time you save. Use Apple Passwords, 1Password, or Google Password Manager. A Google passkey works only in Chrome. Choose one that works on all your devices. We recommend 1Password, or Apple Passwords if you only use Apple devices.
When Claude needs to use a stored login saved with this permission mode, check the site and username on the card, then select "Allow once" and confirm it's you with your passkey. You can also select "Enter manually" or "Deny."
Always allow
To save a login in this mode, confirm it’s you by signing in to Claude again. “Always allow” applies to that site only.
Claude may still ask you to approve a sign-in. For example, it may ask if your message doesn’t name the site, on a new device, if you haven't signed in to Claude recently, or when a site splits sign-in across multiple pages.
Important: With "Always allow," Claude can sign in and act on your behalf on that site without confirming with you first. Only use it for sites where you're comfortable with this level of autonomy. Learn more in Use Claude Cowork safely.
Scheduled tasks
A scheduled task that uses the cloud browser can use a login set to "Always allow." The first time a task needs the login, Claude asks you to approve it for that task. You can approve it on the web, in Claude for Mac, or in Claude for iOS. Later runs usually don't need to ask. Claude asks again if you edit the task or the login, log out of all devices, or haven't used Claude in about 45 days.
Important: Once you approve using a saved login for a task, Claude can sign in and act as you on that site while you're away. To stop this, switch the login to "Ask every time," remove the login, or delete the task.
Claude Duet
Claude Duet uses the same saved logins as Claude. With "Always allow," Claude Duet can sign in without asking after you send it a message, including in tasks it starts for you. It may still ask you to approve a sign-in.
What you can save
You can save a website username and password. Saved logins may not be available on all sites. If Claude can't save a login for a site, you won't see the option to save it.
What Claude can see
Your password goes to the site's sign-in page, not into your chat. We hide password fields from Claude, but Claude may see your password if the site shows it on the page. A saved login is only filled in on the exact site you saved it for.
When Claude uses the cloud browser, your password is entered in a browser that runs on Anthropic's servers. This is true for both choices. After sign-in, Claude can see and use what's on the site.
We don't use saved passwords to train our models. Learn more in Is my data used for model training?
How your login information is encrypted
All saved passwords are encrypted at rest and in transit. At rest, we use AES-256-GCM. Each login has its own key, which Anthropic holds. Usernames are also encrypted with a key Anthropic holds.
Ask every time adds a second lock. The password is also encrypted with AES-256-GCM, using a key that your passkey unlocks and Anthropic doesn't hold.
When logins expire
Saved passwords expire 90 days after you last saved them, regardless of permission mode. Passwords can't be used once they expire, and we delete them from our database.
Sites and associated usernames don't automatically expire. They stay in your list until you remove the login.
After a password expires, you can enter it again the next time Claude tries to sign in. You may need to turn "Always allow" on again.
How long Claude stays signed in
Saving a login and signing in to a site are separate actions. After Claude signs in to a site, the browser it used can stay signed in until the site ends the session or someone signs out. The behavior depends in part on the browser Claude uses:
Cloud browser (Claude and Claude Duet): for up to seven days after it’s last used. In Claude Duet, this applies across your chats and tasks.
Built-in browser in Claude for Mac: in future sessions on that computer.
To end a session, ask Claude to sign out, or take control of the browser and sign out yourself. Deleting a Claude chat clears only that chat’s cloud browser. It doesn’t clear Claude Duet’s browser or the built-in browser, and it doesn’t remove the saved login.
Manage or remove a login
Go to Settings > Capabilities > Saved logins.
Select the login.
Switch between "Ask every time" and "Always allow," select "Update password," or select "Remove."
Switching needs your passkey, and you may need to enter the password again. If you switch back to "Ask every time," finish the step that locks the login with your passkey. Until then, Anthropic still holds the key to decrypt the password.
Note: Removing a login deletes the password, site, and username from your saved logins. This can't be undone. It doesn't sign Claude out of sites where it's already signed in. Claude and Claude Duet share the same saved logins. Selecting "Delete data" in Claude Duet doesn’t remove them, but it turns off "Always allow" for all of them, so Claude asks before using them again.
Backups
We back up the database that holds saved logins so we can recover this data in the event of an outage. Removed, replaced, or expired passwords can remain in these encrypted backups for up to about three weeks.
To learn more about how we handle your data, see our Privacy Policy.
Emails about your logins
We email you when a passkey is set up for your logins, a login is set to "Always allow," a login is removed, or you select "Start over" after losing your passkey, which deletes the logins it locked. We also email you about once a month for each device that uses a login, and up to once a day when a scheduled task signs in.
If you don't recognize the activity:
Go to Settings > Account and select "Log out of all devices." Claude then asks before using any login set to "Always allow."
Remove the login.
Change your password on that site.
Troubleshooting
I don't see the option to save
The site may be one that can't be saved, or saved logins may not have reached your account yet. Some browsers and older apps can't use passkeys for this, so try updating or using Claude on the web.
Saved logins are only available while you're in the US. If you travel, you won't see or be able to manage them until you’re back. Scheduled tasks you already approved keep signing in while you’re away. To stop one, delete the task or log out of all devices.
I lost my passkey
Check your other devices first, or select "Use your phone" and scan the code. If it's gone, select "Start over" on the sign-in card or in your saved logins. This deletes the logins locked with that passkey and can't be undone. Claude may stay signed in to sites where it’s already signed in. Your accounts on those sites aren't affected. If you also lost the device, go to Settings > Account and log it out, because it may still be able to use your saved logins.
I changed my password on a site where I saved the login
Select "Update password" in your saved logins. This changes the saved copy only, not the password on the site. It also restarts the 90 days before your saved password expires.
