Skip to main content

Use your Claude account to sign in to other apps

You can use your Claude account to sign up for and sign in to other apps, so you have one less login to manage. This article explains how to sign in, what apps can see, and how to remove their access.

Signing in to other apps with Claude is in beta, and not every app offers it. On Enterprise plans, you can't sign up for an app while you connect it to Claude.

What apps can see

Before anything is shared, an approval page lists what the app is asking for. The list can include:

  • Confirm your identity: An ID that only this app gets, plus when and how you last logged in to Claude.

  • Share your email address: Your email address, and whether it's verified.

  • Share your name: The full name on your Claude account.

  • Let (app) keep this access without you signing in again: The app can check your current name and email address later, until you unlink it or the access expires.

Approving a sign-in doesn't share your chats, projects, files, or memory. The app can't use Claude for you, use your plan, or bill you through Claude. If you also connect the app to Claude, Claude can send it information from your chats.

Important: Anthropic doesn't manage these apps. Check the app's name and web address before you approve. The app's own terms and privacy policy apply to what you share.

Sign up for an app while you connect it to Claude

Some apps show No account needed in the list of apps you can connect, or when Claude suggests them in a chat. You can create an account with the app as you connect it. This works on the web and in Claude Desktop, and it isn't available in Claude Mobile.

  1. Click "Connect" or "Connect to Claude."

  2. When you're asked how to sign in, select "Continue with Claude."

  3. If the app's own page opens, click "Continue with Claude" there.

  4. Log in to Claude if you're asked.

  5. Review what the app is asking for.

  6. Click "Authorize."

  7. Finish any sign-up steps the app has.

  8. On the app's permission page, allow Claude to access your account with the app.

You approve twice. The first approval tells the app who you are, and the second lets Claude work in your account with the app.

Sign in on an app's site

To sign in with your Claude account:

  1. Click "Sign in with Claude" or "Continue with Claude" on the app's site.

  2. Log in to Claude if you're asked.

  3. Check the email address at the bottom of the approval page. To use another account, click "Switch account."

  4. Review what the app is asking for.

  5. Click "Authorize."

You return to the app, which may ask you to finish its own sign-up steps.

If you already have an account with the app

  • You created it with Claude: Select "Continue with Claude" to sign back in.

  • It uses the same email as your Claude account: The app may open that account, or ask you to log in to it once. Each app decides.

  • It uses a different email: Select "Use a different login." Continuing with Claude may create a second account.

If you end up with two accounts, contact the app's team. Anthropic can't merge them.

Remove an app's access

To unlink an app that has ongoing access to your details:

  1. Navigate to Settings > Account. In the Claude Console, navigate to Settings > Profile.

  2. Find External apps you signed in to with Claude.

  3. Open the menu next to the app and select "Unlink."

  4. Click "Unlink" to confirm.

Unlinking an app is different from disconnecting it or deleting your account with it:

Action

What it does

What it doesn't do

Unlink the app

Stops the app from checking your Claude details again

Delete your account or data with the app, or log you out of it

Disconnect the app from Claude

Stops Claude from using the app

Unlink the app, or delete your account with it

Delete your account with the app

Depends on the app. Contact its team.

Affect your Claude account

Before you delete your Claude account

Warning: If you signed up for an app with Claude, you may have no other way to log in to it. Before you delete your Claude account, add another login in each app, such as a password.

Don't rely on us to tell apps when you delete your Claude account. Your accounts with them stay open. If you create a new Claude account, it gets a new ID, so an app may treat you as a new user.


Troubleshooting

I don't see "No account needed" or "Continue with Claude"

Only some apps offer it. You won't see it if:

  • The app is already in your connectors list, even if you didn't finish connecting it. Remove it and connect again.

  • You're using Claude Mobile.

  • You're in an Enterprise organization.

  • The app asks for a setup detail first, such as a region.

You may still be able to use "Sign in with Claude" on the app's login page, if it has the button.

I'm asked to log in to Claude again

You may be asked to log in before the approval page, even if you're already logged in to Claude. Check that the address is auth.claude.com, then log in with Google or your email address.

I'm asked to approve every time

This is expected. You approve each time you sign in.

I see an error

Message

What to do

"Can't sign in to (app)"

The app limits who can sign in. Switch accounts or contact the app's team.

"(App) is in testing"

Only the app's test users can sign in. Contact the app's team.

"This link has expired or was already used"

Go back to the app and start again.

"Invalid OAuth request"

Start again from the app. If it keeps happening, contact the app's team.

"Sign in again to continue"

Log in to Claude again.

"Your organization requires single sign-on (SSO)"

Log in through your organization's SSO.

"Authorization failed", or "Couldn't verify your browser"

Start again from the app once. If it keeps happening, contact our support team.

I approved the sign-in, but the app says it failed

Try again, or use one of the app's other login options. If it keeps happening, contact the app's team.


Frequently asked questions

Do I need a Claude account?

Yes. You can create one when you're asked to log in.

Can I use my Claude plan in the app?

No. Signing in with Claude only confirms who you are. The app bills you separately for anything it charges.

Is this the same as linked billing?

No. Linked billing lets an administrator pay for an app's Claude usage from a Claude Console organization. Learn more about using your Claude Platform account in a third-party app.

Does the app get my Google password or login link?

No. The app never sees the credentials you use to log in to Claude.

Does logging out of Claude log me out of the app?

No. Log out in the app.

What if I don't recognize or trust an app?

Click "Decline." If you already approved it and it's in your list of external apps, unlink it.


Get help

For help with your account, data, or bill with an app, contact the app's team. For help with the Claude login or approval page, contact our support team.

Did this answer your question?