This article explains how signing in to other apps with Claude works on Team and Enterprise plans, including what those apps receive and what owners can control.
Signing in to other apps with Claude is in beta. On Enterprise plans, users can't sign up for an app while they connect it to Claude.
What apps receive
When a user signs in to an app with their Claude account, the app gets an ID, when and how the user last logged in to Claude, and, if it asks, their name and email address. It doesn't get chats, projects, files, or memory, and it can't use or bill your plan. The link belongs to the user, not your organization.
Who can sign in
Team plans
Users can sign in on an app's site.
Enterprise plans
Users can't sign up for an app while they connect it to Claude.
Frequently asked questions
Can owners turn this off or allow only some apps?
No. Owners can't turn it off or limit which apps users sign in to.
Can owners see which apps users signed in to?
No. Owners don't see a list of these apps.
Does this bypass single sign-on (SSO)?
No. If you require SSO, users still log in to Claude through it. To require SSO in the other app, use that app's admin settings.
What happens when I remove a user from my organization?
Removing a user doesn't unlink the apps they signed in to or close their accounts with those apps. Remove them from each app as part of off-boarding.
Learn more about using your Claude account to sign in to other apps.
