Skip to main content

Let people sign in to your app with Claude

You can let people sign up for and sign in to your app with their Claude account. This article gives developers an overview of how it works and how to set it up.

Signing in with Claude is in beta.

How it works

Claude acts as an OpenID Connect provider. Your app gets an ID that's unique to your app, and it can ask for the person's name and email address. It doesn't get access to their Claude data, plan, or billing.

Set it up

You need the Admin role in a Claude Console organization. Organizations managed through a cloud provider can't create an app.

  1. Create an OAuth app in the Claude Console.

  2. Under What the app can do, select "Sign in with Claude for individuals."

  3. Accept the terms when you're prompted.

  4. Add your redirect URIs and set up client authentication.

  5. Add a sign-in button to your app's login page.

  6. Test the app with up to 10 test users.

  7. Verify your app's domain.

  8. Publish the app for review.

Anthropic reviews the app before everyone can use it, and we don't have a set review time. You can skip domain verification and review if your organization has invoiced billing or the app is limited to your own organization.

For the full steps, see the Claude Platform Docs.

Let people sign up from your connector

If you manage a Verified connector, people can create an account with you while they connect it to Claude. To link the connector and test sign-up, open your OAuth app in the Console and navigate to Settings > Connectors.

Plan for account changes

  • Don't rely on us to notify you when someone unlinks your app or deletes their Claude account.

  • People who sign up with Claude don't have a password with you, so give them a way to recover their account.

  • You decide how to match and merge accounts. Only treat an email address as verified if Claude marks it as verified.

To bill customers' Claude usage to their own organization, learn more about offering linked billing in your platform.

Did this answer your question?