Skip to main content

Use live translation

Live translation helps you talk in person with someone who speaks another language. You share one phone, and Claude shows each translation on the screen and says it aloud. This article explains how to start a live translation, what you can do during one, and what happens to the conversation afterward.

Live translation is in beta on Pro, Max, and Ultra plans, in Claude for iOS (iPhone only) and Claude for Android.

Start a live translation

  1. Open Claude on your phone and start a chat.

  2. Ask Claude to translate. For example, "Help me talk with someone who speaks French."

  3. Check the two languages on the card that appears. To change one, tap it.

  4. Let the other person know that AI is translating and that the conversation will be saved as text in your chats. Then put the phone between you.

  5. Tap "Start."

You'll each see a short notice, in your own language, that Claude is an AI translating the conversation. Then take turns speaking. You don't need to tap anything between turns.

Your language starts as the one you've set for voice mode. Learn more about voice mode.

Note: Live translation counts toward your regular usage limits.

During the conversation

The other person's language is at the top of the screen, and yours is below. Live translation uses your phone's speaker and microphone, even if you have headphones connected.

  • Hear a translation again: Touch and hold it, then tap "Read aloud."

  • Mute: Tap the microphone button.

  • Finish: Tap the close button. Leaving the app or locking your phone also ends the conversation.

Important: Claude can make mistakes when it translates. Don't rely on live translation for medical, legal, or emergency situations.

After the conversation

The conversation appears in your chats, named for the two languages, such as "English and French." You can share, read, rename, or delete it, but you can't send new messages in it.

If you had the conversation on someone else's phone and want a copy, ask them to share it with you.

Supported languages

Live translation supports the same languages as voice mode. For the full list, see Use voice mode.

Data privacy

After converting what you both say to text, we delete the audio, even if you've chosen to share your voice recordings. The conversation is saved as text in your chat history.

Live translation chats aren't used for training.

Learn more about our privacy practices by visiting our Privacy Policy and Privacy Center.

Did this answer your question?