# Holiday 2026 usage promotion

From December 21, 2026 at 11am PT to January 3, 2027 at 4pm PT, your usage goes twice as far on Pro, Max, Ultra, Team and seat-based Enterprise plans. It's a limited-time thank-you. The 2x applies by itself. Plans that started before December 21 at 10am PT also get one limit reset to use.

## Who gets it?

People on Pro, Max or Ultra whose personal Claude account was created before December 21, 2026 at 10am PT, even if they subscribe during the offer. People with a seat on a Team or seat-based Enterprise plan whose organization was created before then, even if they join during the offer. It can take a few minutes to show. App Store and Google Play subscribers are included. Free plans, usage-based Enterprise plans, HIPAA-enabled Enterprise organizations, and Enterprise plans for government agencies, public schools and public universities aren't included. We may close the offer to new subscribers early. We may leave out accounts flagged for possible abuse. If you think we got it wrong, **[contact Support](https://support.claude.com/en/articles/9015913-how-to-get-support)**. If you switch between Pro, Max and Ultra, you keep the offer. If you move to a Team plan after that time, you may lose it.

## How does it work?

During the offer, what you use counts half as much toward your five-hour and weekly limits. Your limits don't reset automatically when it starts, but you can use your reset if you have one. What you've already used stays on your usage bar, and it fills half as fast from there. If you're at a limit, it resets as usual. The reset is only for plans that started, and seats added, before December 21 at 10am PT. If you move to or from a Team plan, or your plan ends and you buy it again, you may lose it. Use your reset by December 24 at 11:59pm PT. Find it in **Settings > Usage** on web, desktop or mobile. If you have usage credits turned on, you may not be offered your reset when you reach a limit. You can use it in **Settings > Usage**. It clears your five-hour and weekly usage, Fable's included, and your usual reset times don't change. It expires if you don't use it. HIPAA-enabled organizations don't get the reset. If you move to a smaller plan, you can't use it. Verified Ultra accounts have no five-hour limit, so the offer applies to their weekly limit.

## Where does it apply?

Everywhere your plan's limits apply, including Claude on web, desktop and mobile, and Claude Code. It doesn't apply to the API, usage credits or other credits. It also doesn't apply when you use Claude or Claude Code through Amazon Bedrock, Claude Platform on AWS, Google Cloud or Microsoft Foundry.

## What about Fable?

On Max, Ultra and premium seats on Team and seat-based Enterprise plans, Fable use counts half too. On Pro and standard seats, Fable still runs on usage credits, which this offer doesn't cover.

---

## Extra guest passes

Max subscribers get 1 extra guest pass and Ultra subscribers get 2, if they've subscribed for at least 31 days, pay on the web and aren't billed in the EU, UK, Switzerland, Norway, Iceland, Liechtenstein, South Korea, Brazil, Israel, India or Indonesia. They arrive over the first few days. If you move from Pro to Max or Ultra during the offer, you get that plan's extra passes too. If you cancel and buy again, the 31 days start over. Each gives a friend who's new to paid Claude 7 days of Pro. After that it renews at Pro's regular price where they live, unless they cancel. If your friend goes on to pay for a plan, you get $10 in usage credits, which expire one year after you get them. The **[Guest Pass Terms](https://www.anthropic.com/legal/guest-pass-terms)** apply.

### What happens when it ends?

Your usage counts at its usual rate again from January 3 at 4pm PT.

### Terms

This offer, including the reset, has no cash value, can't be transferred, and may be removed for fraud, abuse or violation of our terms. We may end or change it early. If we do, we'll tell you in the app.

---

## Claude Code holiday stickers

Claude Code's holiday letter offers a free sticker pack with Pro, Max, Ultra or Team, including trials and new subscribers. Brilliant, a separate company, takes orders and ships the stickers. You enter your address on its site, under its terms. Order by January 3, 2027.

### Terms

While supplies last, one per person. 18+. Ships only where Brilliant ships. Void where prohibited. We can end it at any time. No cash value. Recipients follow their own employer's gift rules.