Skip to main content

Get started with Claude 3D Builds

Claude 3D Builds is a type of artifact for designing physical objects with Claude. Describe what you want to make, and Claude creates a 3D model that you can change, test, and export for 3D printing. This article explains how to create a design, edit and test it, and get it ready to print or build.

3D Builds is available in beta on Pro, Max, and Ultra plans. It works best on the web or in Claude Desktop, and also works in Claude for iOS and Android. On iPhone, iPad, and Safari, you need iOS or Safari 26.2 or later.

Claude needs Cloud code execution and file creation (called Create and edit files in the updated Settings layout) to make a design. Turn it on in Settings > Capabilities.

Create a design

From a chat

Ask Claude to use 3D Builds, and describe what you want to make. For example:

  • "Use 3D Builds to design a headphone hook that clips onto a 25 mm desk. I'll print it in PLA."

  • "Use 3D Builds to design a low bookshelf that fits under my window, 48 inches wide and 28 inches tall. I have a saw and a drill. Include a shopping list and assembly steps."

From the sidebar

On the web or in Claude Desktop, hover over Your library or Artifacts, click "+," and choose "3D Builds." It may be under "More."

Then describe what you want to make.

What to include in your request

Tell Claude what the object is for, any sizes it has to fit, and how you plan to make it. You can also attach a photo or sketch. Claude may ask a few questions, such as which printer or tools you have.

A first design usually takes several minutes. Complex designs take longer.

Change a design

Ask for a change in the chat, or use the tools in the artifact:

To do this

Use this

Show Claude what to change

Click "Change," click or circle the spot, and describe the change.

Set an exact size

Open Parts, choose a part, and type a new value.

Draw a shape yourself

Click "Edit by hand."

Check a distance

Click "Measure."

See inside the design

Click "Section" or "Explode."

Go back to an earlier version

Click the version number at the top (such as v3), choose a version, and click "Restore this version."

Test a design

You can check how a design might behave before you make it:

  • Try it is a view where you can interact with the design in a scene with simulated physics. New designs include it.

  • Stress tests estimate whether a part might bend or break under a load. To add one, ask in the chat.

Important: Simulations and stress tests are estimates, and a design that passes can still fail. Stress tests check one part at a time, and don't account for joints, tipping, or sudden impacts. They also may not fully account for a print's infill (how solid the inside of the print is). Have a qualified person review anything that could hurt someone if it fails.

Make a design

Every design has a Build it view, which shows the parts you need and can include files for making them. If you don't see assembly steps, ask for them in the chat.

If you edit a design by hand, the steps in Build it may go out of date. Click "Update" to have Claude update them.

3D print a design

  1. Open Build it. If you don't see the print bed, click "Parts," then "View bed."

  2. Choose your printer.

  3. Click "Download 3MF."

  4. Open the file in your printer's slicer, the software that prepares a model for printing.

  5. Check the settings, and turn on supports if the design needs them.

Make a design without a 3D printer

Not 3D printing? Claude can also help you build with other materials including printable templates.

Export a design

To export a design, click "Share," then "Export," and choose a format:

Format

Use it for

STL

Most 3D programs (shape only)

3MF

3D printing with colors and print settings

STEP

Opening the design in other computer-aided design (CAD) programs

STEP files include a design's shapes, but not its feature history. Meshes, such as scans and sculpted figures, can't be exported as STEP.

Import a file

To work on an existing design, drag a STEP, STL, 3MF, or OBJ file onto an open design. You can also attach one of these files, or a DXF or SVG file, in a chat and say, "Open this in a 3D Builds artifact."

STEP files can be up to 400 MB, though large files are slow. 3D Builds can't open other CAD formats, so export a STEP file from your CAD program first.

Share a design

Click "Share" to share a design the way you share any artifact. Learn more about sharing artifacts.

People with view-only access or a public link can't export your design directly, but if they have 3D Builds, they may be able to duplicate it, then change or export their copy.

Usage

3D Builds counts toward your plan's usage limits, and a design uses more than a typical chat. Learn more about how usage and length limits work.

Current limitations

  • Weapons: Claude is designed to decline requests for weapons or weapon parts, including replicas, props, and scale models.

  • Copyrighted characters: Claude is designed to decline requests to recreate them, and may suggest an original idea instead.

  • Deleted parts: A STEP export can keep a little data from a part you deleted. If that part is confidential, share an STL or 3MF file instead.

  • Large designs: Large designs can be slow or fail to open, especially on phones.

  • Language: Buttons and menus are in English, but you can chat with Claude in other languages.

Did this answer your question?