# Introduction to prompt design

Claude is trained to be a helpful, honest, and harmless assistant. It is used to “speaking” conversationally and you can instruct it in English. Think of Claude as a newly-hired contractor. It doesn’t have any context about you, your task, or your organization. Give it very specific instructions about exactly what you’d like it to do.

For more information on effective prompt design, refer to our **[Claude API Docs](https://platform.claude.com/docs/en/build-with-claude/prompt-engineering/claude-prompting-best-practices)**.