# My prompt isn’t giving me a helpful answer.

Claude works best when you give it clear and specific instructions. When crafting your prompt, keep the following principles in mind:

- Explain your ask simply and clearly.

- Make sure that your prompt contains as much context as possible. Pretend you are giving these instructions to someone with no background knowledge about what you are asking.

- Break down complex requests into substeps.

- Give Claude feedback: you provide Claude with follow-up instructions, clarifications, or ask it to rewrite an answer.