Skip to main content

How do I view and sign your Data Processing Addendum (DPA)?

This article is about our commercial products (e.g. Claude for Work, Claude API). For our consumer products (e.g. Claude Free, Claude Pro), see here.

Anthropic’s DPA with Standard Contractual Clauses (SCCs) is automatically incorporated into our Commercial Terms of Service, and can be viewed here. When you accept Anthropic’s Commercial Terms of Service, you also accept our DPA.

Important note for third-party platform users: If you access Claude via a third-party platform or service provider, your use of Claude in those cases is governed by the third-party platform's terms of service.

Did this answer your question?