Anthropic supports a variety of ways to allow people to control their content and personal information. As a site owner, you can control what shows up in Claude outputs that use web search. As a user or member of the public, you can report problematic content that another user shares publicly or that you receive in a Claude output. For each type of concern, follow the reporting instructions below.
Please note, we reserve the right to suspend users who frequently provide manifestly illegal content and suspend the processing of notices for users who frequently submit notices which are manifestly unfounded. We will provide a warning before suspension.
How to report safety issues
We welcome reports concerning safety issues so that we can enhance the safety and harmlessness of our models. We would also like to hear from you if you identify our safety mechanisms causing any user experience issues. Please report such issues to [email protected] with enough detail for us to replicate the issue.
Help us improve AI safety by reporting universal jailbreaks
This form allows you to submit universal jailbreaks for ASL-3 uses of concern (meaning elicit information related to biological threats) that you've identified. Universal jailbreaks are techniques that allow users to consistently bypass safety measures across multiple harmful queries. Thank you very much for helping us to keep Anthropic safe.
How to block or remove content
Block or remove websites from Claude web search
Remove content from your site | Applicable: all content types
Removing content from your site is the best way to ensure that it won't appear in Claude outputs when Claude searches the web. |
Password-protect your files | Applicable: all content types
If you have confidential or private content on your site, you need to password protect it to ensure only authorized users can access it. This will also prevent that content from appearing in Claude outputs that rely on web search, or if it already appears, it will eventually remove that content from our search results. |
| Applicable: all content types
The |
Disallow crawling with robots.txt | Applicable: images and video
Our search partners only index images and videos that their bots are allowed to crawl. To prevent them from accessing your media files, use robots.txt rules to block the files. |
Disallow Anthropic’s Bots | Applicable: all content types
Follow the instructions here. |
Block access to a URL already appearing in Claude outputs
| Applicable: all content types
Submit a request to [email protected], including information necessary to prove you own the URL, which can be: an ICANN registration, WHOIS lookup result, domain registration payment receipt, SSL certificate, or use of a domain-specific email address. |
Block or remove content from shared Claude content
Report content in-product
| Applicable: all content within a shared Claude conversation
Use the “report” button on the shared content. |
Report content through our standalone reporting form | Applicable: all content within a shared Claude conversation
Please report it through this form. |
