Skip to main content

What is Amazon Bedrock?

Amazon Bedrock is a fully managed service that offers a choice of high-performing

foundation models (FMs) from leading AI companies like Anthropic through a single API,

along with a broad set of capabilities you need to build generative AI applications with

security, privacy, and responsible AI. Using Amazon Bedrock, you can easily experiment

with and evaluate Anthropic’s Claude models for your use case, privately customize

them with your data using techniques such as fine-tuning and Retrieval Augmented

Generation (RAG), and build agents that execute tasks using your enterprise systems

and data sources. Since Amazon Bedrock is serverless, you don't have to manage any infrastructure, and you can securely integrate and deploy generative AI capabilities into your applications using the AWS services you are already familiar with.

You can learn more about Anthropic’s Claude models in Amazon Bedrock here.

Did this answer your question?