Skip to main content

I use Claude in Amazon Bedrock. Who do I contact for customer support inquiries?

Contact AWS Support for Claude in Amazon Bedrock support inquiries or reach out to your AWS account manager. For community-based support, visit AWS re:Post.

If you use Claude via AWS AI Factories, contact AWS Support or your AWS account team for service issues, and your Anthropic account team about your Anthropic agreement.

How can I get a refund for my usage through Amazon Bedrock?

If you're using Claude through AWS Bedrock, your usage is non-refundable. If you are a customer with a private offer and direct contract with Anthropic for your Bedrock usage, you can reach out to your Anthropic relationship manager for additional assistance.


Note: For Japanese Customers using Bedrock, Anthropic will register for Japanese Consumption Tax once it becomes a Japanese Consumption Taxpayer by exceeding the legal thresholds (at the earliest as of FY2026).

Did this answer your question?