Skip to main content

Our Approach to User Safety

User safety is core to Anthropic’s mission of creating reliable, interpretable, and steerable AI systems. As we launch new ways for people to interact with Claude, we also expect to see new types of potential harm materialize, whether through the generation of misinformation, objectionable content, hate speech or other misuses. We are actively investing in and experimenting with additional safety features to supplement our existing model safety efforts and are working to provide helpful tools to a wide audience while also doing our best to mitigate harm. Launching new products in open beta allows us to experiment, iterate and hear your feedback. Here are some of the safety features we’ve introduced:

  • Detection models that flag potentially harmful content based on our Usage Policy.

  • Safety filters on prompts, which may block responses from the model when our detection models flag content as harmful.

  • Enhanced safety filters, which allow us to increase the sensitivity of our detection models. We may temporarily apply enhanced safety filters to users who repeatedly violate our policies, and remove these controls after a period of no or few violations.

These features are not failsafe, and we may make mistakes through false positives or false negatives. Your feedback on these measures and how we explain them to users will play a key role in helping us improve these safety systems, and we encourage you to reach out to us at [email protected] with any feedback you may have. To learn more, read about our core views on AI safety.

Checks on images

Claude also uses automated checks on images. If a check flags an image in a response, Claude stops that response and tells you. A flagged image may be a violation of our Usage Policy. These checks can also make mistakes, so a flag doesn't always mean you did anything wrong. You can edit your message and try again, or use "Send feedback" so we can improve them. If you're blocked again, an earlier image may be the cause. Try starting a new chat without it.

These checks apply to Claude Opus 5.6 and Claude Sonnet 5.6 on individual and Team plans. To learn more, see Why Claude switched models in your conversation with Opus models and Why Claude switched models in your conversation with Sonnet models.

Did this answer your question?