Skip to main content

Our Approach to User Safety

User safety is core to Anthropic’s mission of creating reliable, interpretable, and steerable AI systems. As we launch new ways for people to interact with Claude, we also expect to see new types of potential harm materialize, whether through the generation of misinformation, objectionable content, hate speech or other misuses. We are actively investing in and experimenting with additional safety features to supplement our existing model safety efforts and are working to provide helpful tools to a wide audience while also doing our best to mitigate harm. Launching new products in open beta allows us to experiment, iterate and hear your feedback. Here are some of the safety features we’ve introduced:

  • Detection models that flag potentially harmful content based on our Usage Policy.

  • Safety filters on prompts, which may block responses from the model when our detection models flag content as harmful.

  • Enhanced safety filters, which allow us to increase the sensitivity of our detection models. We may temporarily apply enhanced safety filters to users who repeatedly violate our policies, and remove these controls after a period of no or few violations.

These features are not failsafe, and we may make mistakes through false positives or false negatives. Your feedback on these measures and how we explain them to users will play a key role in helping us improve these safety systems, and we encourage you to reach out to us at [email protected] with any feedback you may have. To learn more, read about our core views on AI safety.

Did this answer your question?