You access Claude via:Chat (claude.ai);Claude for iOS;Claude for Android;Claude Desktop; andClaude Console / APIRelated ArticlesI have a paid Claude subscription (Pro, Max, Team, or Enterprise plans). Why do I have to pay separately to use the Claude API and Console?Log in to your Claude accountOpen Claude Desktop with a linkOpen the Claude mobile app with a linkUse Claude Cowork on web, desktop, and mobile