# Get started with Claude

## What is Claude?

Claude is a large language model (LLM) built by Anthropic. It's trained to be a helpful, honest, and harmless assistant with a conversational tone.

## How to access Claude

You can access Claude through several platforms:

- **Web**: Visit **[claude.ai](https://claude.ai/)** to chat with Claude in a web browser.

- **Desktop**: **[Download Claude Desktop](https://claude.ai/download)** for Mac or Windows.

- **Mobile**: Download Claude for iOS or Android to chat on your mobile device.

## Supported locations

You must be in one of our **[supported locations](https://support.claude.com/en/articles/8461763-where-can-i-access-claude)** to access Claude.

## Is there an age requirement to use Claude?

You must be at least 18 years old to use our services.

## How to talk to Claude

### What is a prompt?

You use **prompts** to communicate with Claude. The best approach is to speak to Claude like you would a coworker or friend - naturally and conversationally. Your prompts can range from simple questions to complex requests:

- **Simple questions**: "How do I hang a picture frame in my room?"

- **Complex requests**: Multi-step projects, analysis, creative writing, coding, or technical tasks.

### Use the Claude chat interface

Type your prompt into the chat interface and click the submit button to start a conversation with Claude. You can click the "+" button in the lower left or type "/" to view additional options and commands:

![](https://downloads.intercomcdn.com/i/o/lupk8zyo/1916208578/2cf2ea52f1f884084b57983a8805/image.png?expires=1795235400&amp;signature=2ad2005f785642066a9ba702822f048850ba19eaeaf8e151d0e10436a5304088&amp;req=dSkmEMt%2BlYRYUfMW1HO4zV2J7CrIt4KF9crMELaMZPw%2Fr1IqNU0ikwvU4O7a%0AuP7hxAbd0WVVQTiZhhY%3D%0A)

---

## Understanding Claude's capabilities

### Which model am I talking to?

The model you're currently chatting with is displayed either below your text input (on web and desktop) or at the top of your screen (on mobile). You can click on the model you're using to open the model selector and switch to another available model.

You can also choose how much effort Claude puts into each response and whether it uses extended thinking. Learn more about **[changing the model, effort, and thinking settings](https://support.claude.com/en/articles/8664678)**.

### Can I chat with Claude in different languages?

Claude has extensive training in English and performs well in many other common languages. It also has some ability to communicate in less common languages and has extensive knowledge of programming languages.

For instructions to select a language in your settings, see **[How to use Claude in your preferred language](https://support.claude.com/en/articles/10769299-how-to-use-claude-in-your-preferred-language).**

### Are there any usage limits or limits on chat length?

While using the free Claude plan, there is a session-based usage limit that will reset every five hours. Also, the number of messages you can send will vary based on demand, and we may impose other types of usage limits to ensure fair access to all users. Claude will notify you when you’ve reached your limit, or if your prompt exceeds the available context window.

For more information about usage and length limits, refer to **[How do usage and length limits work?](https://support.claude.com/en/articles/11647753-how-do-usage-and-length-limits-work)**

### How do I increase my usage limits?

We also have several paid subscriptions that offer additional usage. For more information, refer to our **[Plans & Pricing page](https://claude.com/pricing)**.

### Can I import my conversation history from another AI provider?

No, it's not possible to import conversation history from another AI provider into Claude at this time. However, Free, Pro, Max, and Ultra users can use the memory import feature to transfer memory from other AI providers into Claude. For more information, see **[Import and export your memory from Claude](https://support.claude.com/en/articles/12123587-import-and-export-your-memory-from-claude)**.

---

## Tips for getting started

1. **Start simple**: Begin with straightforward questions to get familiar with how Claude responds.

2. **Be specific**: The more specific your request, the better Claude can assist you.

3. **Iterate**: Don't hesitate to refine your prompts or ask follow-up questions.

4. **Explore**: Try different types of tasks - from having Claude answer basic questions to using it as a collaboration partner for more involved projects.

---

## Next steps

Once you've started using Claude, you can:

- **[Customize your appearance settings](https://support.claude.com/en/articles/8887527-customizing-your-appearance-settings)**

- **[Explore Claude’s personalization features](https://support.claude.com/en/articles/10185728-understanding-claude-s-personalization-features)**

- Learn more about designing effective prompts in our **[prompt engineering documentation](https://platform.claude.com/docs/en/build-with-claude/prompt-engineering/overview)**.

- For additional features and more usage, consider **[upgrading to a paid plan](https://claude.com/pricing)**.