Skip to main content

How up-to-date is Claude's training data?

While we're constantly updating Claude's data, each model has a knowledge cutoff:

  • Claude Opus 5.6 was trained on data up until October 2026.

  • Claude Sonnet 5.6 was trained on data up until October 2026.

  • Claude Fable 5.2 was trained on data up until June 2026.

  • Claude Haiku 5.5 was trained on data up until June 2026.

  • Claude Sonnet 5.5 was trained on data up until June 2026.

  • Claude Opus 5.5 was trained on data up until June 2026.

  • Claude Fable 5.1 was trained on data up until June 2026.

  • Claude Opus 5 was trained on data up until May 2026.

  • Claude Sonnet 5 was trained on data up until January 2026.

  • Claude Fable 5 was trained on data up until January 2026.

  • Claude Opus 4.8 was trained on data up until January 2026.

  • Claude Opus 4.7 was trained on data up until January 2026.

  • Claude Sonnet 4.6 was trained on data up until August 2025.

  • Claude Opus 4.6 was trained on data up until August 2025.

  • Claude Haiku 4.5 was trained on data up until July 2025.

  • Claude Opus 3 was trained on data up until August 2023.

These models may not be aware of events or information that occurred after their respective cutoff dates. If you ask about more recent events, the model may not have accurate information.

You can refer to Models overview in our Claude Docs for more detailed information about our models.

Did this answer your question?