# How up-to-date is Claude's training data?

While we're constantly updating Claude's data, each model has a knowledge cutoff:

- Claude Fable 5.2 was trained on data up until June 2026.

- Claude Haiku 5.5 was trained on data up until June 2026.

- Claude Sonnet 5.5 was trained on data up until June 2026.

- Claude Opus 5.5 was trained on data up until June 2026.

- Claude Fable 5.1 was trained on data up until June 2026.

- Claude Opus 5 was trained on data up until May 2026.

- Claude Sonnet 5 was trained on data up until January 2026.

- Claude Fable 5 was trained on data up until January 2026.

- Claude Opus 4.8 was trained on data up until January 2026.

- Claude Opus 4.7 was trained on data up until January 2026.

- Claude Sonnet 4.6 was trained on data up until August 2025.

- Claude Opus 4.6 was trained on data up until August 2025.

- Claude Haiku 4.5 was trained on data up until July 2025.

- Claude Opus 3 was trained on data up until August 2023.

These models may not be aware of events or information that occurred after their respective cutoff dates. If you ask about more recent events, the model may not have accurate information.

You can refer to **[Models overview](https://docs.claude.com/en/docs/about-claude/models/overview)** in our Claude Docs for more detailed information about our models.