# Business Associate Agreements \(BAA\) for Commercial Customers

*This article is about our commercial products such as Claude for Work and the Anthropic API. For our consumer products such as Claude Free, Pro, Max, Ultra and when accounts from those plans use Claude Code, see **[here](https://privacy.claude.com/en/collections/10663362-consumers)**.*

*For Claude Enterprise features to be covered under a Business Associate Agreement (BAA), the Primary Owner of the organization must activate HIPAA compliance in the HIPAA-ready Claude Enterprise organization settings under “Data and privacy” and accept Anthropic's BAA. Standard Claude Enterprise plans do not include BAA coverage without action from a Primary Owner. For Claude Code (local mode) and Claude Cowork (local mode) to be covered, the Primary Owner must also apply the HIPAA configuration to both products. See **[Use Claude Code (local mode) and Claude Cowork (local mode) on a HIPAA-ready Enterprise plan](https://support.claude.com/en/articles/17318731)**.*

Anthropic provides a BAA covering our HIPAA-ready services, such as use of our first-party API, Claude in Microsoft Foundry, or Enterprise plans. Claude Enterprise Primary Owners can accept the BAA directly when activating HIPAA compliance in the organization settings under “Data and privacy.”

**Important:** To use the 1P API with PHI, your organization’s Primary Owner will need to sign a BAA and then reach out to your Anthropic contact or our **[Sales team](https://claude.com/contact-sales)** to get this turned on.

For clarity, the BAA only covers the single organization that accepted it, and excludes features such as Claude Console, Cowork in the cloud, or features currently in beta such as Claude in Office, Claude Design, Claude Slides, and Claude Docs. As part of the BAA, customers of Anthropic’s HIPAA-ready services are subject to certain configuration requirements and limitations on what features/integrations are available.

Not all API features are covered. See the **[Implementation Guide](https://trust.anthropic.com/resources?s=l1wrssd9hsbi4gak0tp5a6&name=%5Banthropic%5D-hipaa-ready-offering-implementation-guide)** for the full list of eligible and non-eligible features.

**Important: [Covered Models](https://support.claude.com/en/articles/15425695-covered-models)** require 30-day data retention and aren't available with zero data retention (ZDR) enabled unless Anthropic has expressly authorized it for your organization. With the **[HIPAA configuration applied to Claude Code (local mode) and Claude Cowork (local mode)](https://support.claude.com/en/articles/17318731)** on a HIPAA-ready Enterprise plan, members can use Covered Models in both products under the BAA. Claude Code can't use Covered Models while your organization has ZDR for Claude Code, unless Anthropic has expressly authorized it for your organization.

Below is a breakdown of what’s covered under the BAA, by feature and product surface. This article covers:

- Claude Enterprise features

- Claude Code and Claude Cowork features

- API features

- Messages API features

- Product BAA coverage by surface

See **[Manage local session data](https://code.claude.com/docs/en/hipaa-setup#manage-local-session-data)** for what Claude Code stores on a member's computer and how to delete it. For Cowork, see **[Manage Cowork data on each computer](https://claude.com/docs/cowork/hipaa-setup#manage-cowork-data-on-each-computer)**.

## What’s covered under Anthropic’s BAA

### Claude Enterprise features

| **Claude Enterprise Feature**      | **Availability**                                                                                                                                                                                                                                                                                                                                                                                                                                  |
| ---------------------------------- | ------------------------------------------------------------------------------------------------------------------------------------------------------------------------------------------------------------------------------------------------------------------------------------------------------------------------------------------------------------------------------------------------------------------------------------------------- |
| Chat                               | ✅ *Covered as Eligible Services under Anthropic BAA\**                                                                                                                                                                                                                                                                                                                                                                                            |
| Projects (in chat)                 | ✅ *Covered as Eligible Services under Anthropic BAA\**<br>⚠️ *Applies to projects in chat only. Does not include projects in other products, which are not covered, even if accessible in your organization.*                                                                                                                                                                                                                                     |
| Artifacts (in chat)                | ✅ *Covered as Eligible Services under Anthropic BAA\**<br>⚠️ *Applies to artifacts in chat only. Does not include published artifact pages or artifacts in Cowork (local mode) or Code (local mode), which are not covered, even if accessible in your organization.*                                                                                                                                                                             |
| File creation & code execution     | ✅ *Covered as Eligible Services under Anthropic BAA\**<br>⚠️ *Excluding network access and use of external websites*                                                                                                                                                                                                                                                                                                                              |
| Voice                              | ✅ *Covered as Eligible Services under Anthropic BAA\**                                                                                                                                                                                                                                                                                                                                                                                            |
| Web Search                         | ✅ *Covered as Eligible Services under Anthropic BAA\**                                                                                                                                                                                                                                                                                                                                                                                            |
| Research                           | ✅ *Covered as Eligible Services under Anthropic BAA\**                                                                                                                                                                                                                                                                                                                                                                                            |
| Skills                             | ⚠️ *Available to use but not covered under Anthropic's BAA. Administrators who enable this feature are responsible for ensuring their workforce uses it in compliance with applicable legal obligations. Off by default in organizations that have enabled HIPAA. An Owner can turn on **Skills** in **Organization settings > Plugins & skills**, in the "Policy" tab. The "Skills and plugins" table in this article lists each kind of skill.* |
| MCPs / Connectors                  | ⚠️ *Available to use but sending data to 3rd parties via this feature isn’t covered under Anthropic’s BAA. Administrators who enable these features are responsible for ensuring their workforce uses them in compliance with applicable legal obligations.*                                                                                                                                                                                      |
| Enterprise Search / “Ask Your Org” | ⚠️ *Available to use but sending data to 3rd parties via this feature isn’t covered under Anthropic’s BAA. Administrators who enable this feature are responsible for ensuring their workforce uses it in compliance with applicable legal obligations.*                                                                                                                                                                                          |
| Claude in Chrome                   | ⚠️ *Available to use but sending data to 3rd parties via this feature isn’t covered under Anthropic’s BAA. Administrators who enable this feature are responsible for ensuring their workforce uses it in compliance with applicable legal obligations. Off by default in organizations that have enabled HIPAA. An Owner can turn on Claude in Chrome in **Organization settings > Claude in Chrome**.*                                          |
| Cowork in Claude Desktop           | ✅ *Covered as Eligible Services under Anthropic BAA\*, with the HIPAA configuration applied to Claude Code (local mode) and Cowork (local mode)*<br>⚠️ *Without that configuration, available to use but not covered under Anthropic's BAA*                                                                                                                                                                                                       |
| Cowork in the cloud                | ⚠️ *Available to use but not covered under Anthropic's BAA*<br>❌ *Not available with the HIPAA configuration applied to Claude Code (local mode) and Cowork (local mode)*                                                                                                                                                                                                                                                                         |
| Dispatch                           | ⚠️ *Available to use but not covered under Anthropic's BAA*<br>❌ *Not available with the HIPAA configuration applied to Claude Code (local mode) and Cowork (local mode)*                                                                                                                                                                                                                                                                         |
| Claude for Microsoft 365           | ⚠️ *Available to use but some features are in beta and not covered under Anthropic’s BAA. Administrators who enable this feature are responsible for ensuring their workforce uses it in compliance with applicable legal obligations.*                                                                                                                                                                                                           |
| Claude Design [beta]               | ❌ *Not available yet for HIPAA-ready organizations*                                                                                                                                                                                                                                                                                                                                                                                               |
| Claude Slides [beta]               | ❌ *Not available yet for HIPAA-ready organizations*                                                                                                                                                                                                                                                                                                                                                                                               |
| Claude Docs [beta]                 | ❌ *Not available yet for HIPAA-ready organizations*                                                                                                                                                                                                                                                                                                                                                                                               |

*Covered under versions of the BAA accepted after 12/2/25

### Claude Code and Claude Cowork features

Use these tables to check whether you can use a Claude Code or Cowork feature to process protected health information (PHI).

The tables apply to a Claude Enterprise organization that has the HIPAA configuration applied. The HIPAA configuration is an organization setting that brings Claude Code (local mode) and Cowork (local mode) under your Business Associate Agreement (BAA) with Anthropic. "Local mode" means a session that runs on a member's own computer, in one of these places:

- Claude Code in the terminal

- Claude Code in the Code tab of Claude Desktop

- Cowork in Claude Desktop

**Note:**

- If your organization hasn't applied the configuration, see **Coverage without the HIPAA configuration**.

- If you want to apply the configuration, see **[Use Claude Code (local mode) and Cowork (local mode) on a HIPAA-ready Enterprise plan](https://support.claude.com/en/articles/17318731)**.

- If you need the contractual list of Eligible Services, see the **[Implementation Guide for HIPAA Entities](https://trust.anthropic.com/resources?s=l1wrssd9hsbi4gak0tp5a6&name=%5Banthropic%5D-hipaa-ready-offering-implementation-guide)** on the Anthropic Trust Center.

Each table has two columns for every feature. "Availability" says whether members can use the feature. "Coverage under your BAA" says whether your BAA covers it. Check both, because a feature can be available and still not be covered.

**Important:** Process PHI only with a feature marked ✅ **Covered**.

**Availability and coverage values**

Some cells in the "Availability" column add a condition, or name the settings page where an Owner of your organization turns the feature on. Every cell starts with one of these values:

- **Available:** Members can use the feature without any action from an Owner. A feature inside Cowork or the Code tab becomes available after an Owner turns on Cowork or the Code tab.

- **Off until an Owner turns it on:** The feature is off by default. An Owner can turn it on in **Organization settings**.

- **Not available:** The feature is off, and no setting turns it on.

Every cell in the "Coverage under your BAA" column starts with one of these values:

- ✅ **Covered:** Your BAA covers the feature, so members can use it to process PHI. Covered means only that your BAA applies. Whether to allow a feature, such as bypass permissions mode, is your organization's decision.

- ⚠️ **Not covered:** Members can use the feature, right away or after an Owner turns it on, but your BAA doesn't cover it. Keep PHI out of it.

- ❌ **Not available:** The feature isn't available while the HIPAA configuration is applied, so the question of coverage doesn't come up.

Some features that aren't covered are available without any action from an Owner, such as the VS Code and JetBrains extensions and local MCP servers. If you're an Owner, tell members to keep PHI out of every feature marked both **Available** and **Not covered** in the tables below.

**Where members run Claude Code and Cowork**

The table lists the three places that count as local mode, and the other ways members can run Claude Code.

| **Feature**                                                                                                           | **Availability**                                                                     | **Coverage under your BAA**                                                                                                                                    |
| --------------------------------------------------------------------------------------------------------------------- | ------------------------------------------------------------------------------------ | -------------------------------------------------------------------------------------------------------------------------------------------------------------- |
| Claude Code in the terminal                                                                                           | *Available to members whose seat includes Claude Code*                               | *✅ Covered, when members sign in with their Claude Enterprise account and Claude Code connects directly to Anthropic, not through a cloud provider or gateway* |
| Claude Code in the Code tab of Claude Desktop                                                                         | *Off until an Owner turns on **Desktop** in **Organization settings > Claude Code*** | *✅ Covered*                                                                                                                                                    |
| Cowork in Claude Desktop                                                                                              | *Off until an Owner turns it on in **Organization settings > Cowork***               | *✅ Covered*                                                                                                                                                    |
| Claude Code extensions for VS Code and JetBrains                                                                      | *Available. These sessions get the HIPAA configuration*                              | *⚠️ Not covered. The extensions run on a member's computer, but Claude Code (local mode) includes only the terminal and the Code tab*                          |
| Claude Code through Amazon Bedrock, Google Cloud's Agent Platform, or Microsoft Foundry                               | *Available. These sessions run without the HIPAA configuration*                      | *⚠️ Not covered. Claude Code (local mode) is covered only when Claude Code connects directly to Anthropic, not through a cloud provider or gateway*            |
| Claude Code through an LLM gateway or a custom base URL                                                               | *Available. These sessions run without the HIPAA configuration*                      | *⚠️ Not covered*                                                                                                                                               |
| Claude Code with a Claude Console API key, when the Claude Console organization has zero data retention (ZDR) enabled | *Available. These sessions run without the HIPAA configuration*                      | *✅ Covered through ZDR, not through the HIPAA configuration*                                                                                                   |
| Claude Code with a Claude Console API key, when the Claude Console organization doesn't have ZDR enabled              | *Available. These sessions run without the HIPAA configuration*                      | *⚠️ Not covered*                                                                                                                                               |

**Cloud and remote features**

The table lists the features that run a session in the cloud or control a session remotely. None of them are available while the HIPAA configuration is applied.

| **Feature**                                                                                                                     | **Availability** | **Coverage under your BAA** |
| ------------------------------------------------------------------------------------------------------------------------------- | ---------------- | --------------------------- |
| Claude Code cloud sessions, whether started from Claude Code on the web, Claude Desktop, or `claude --cloud`                    | *Not available*  | *❌ Not available*           |
| Claude Code in the Claude mobile app                                                                                            | *Not available*  | *❌ Not available*           |
| Cowork in the cloud, which members start on the web or in the Claude mobile app                                                 | *Not available*  | *❌ Not available*           |
| Claude Code Remote Control, which continues a local session from a phone or browser                                             | *Not available*  | *❌ Not available*           |
| Computer access, which lets sessions and scheduled tasks that run in the cloud use a linked computer's files, apps, and browser | *Not available*  | *❌ Not available*           |
| Dispatch, the Cowork agent that runs tasks in the background                                                                    | *Not available*  | *❌ Not available*           |
| Scheduled tasks that run in the cloud                                                                                           | *Not available*  | *❌ Not available*           |
| Claude Code Review, which reviews GitHub pull requests                                                                          | *Not available*  | *❌ Not available*           |
| Claude Security, the managed service that monitors repositories                                                                 | *Not available*  | *❌ Not available*           |
| Self-hosted environments, which run cloud sessions on your own infrastructure                                                   | *Not available*  | *❌ Not available*           |
| Session sharing links                                                                                                           | *Not available*  | *❌ Not available*           |

**Tools, models, and memory in a session**

The table lists what Claude and members can use inside a Claude Code (local mode) or Cowork (local mode) session.

| **Feature**                                                                                                                                                                                                 | **Availability**                                                                                                                                                                    | **Coverage under your BAA** |
| ----------------------------------------------------------------------------------------------------------------------------------------------------------------------------------------------------------- | ----------------------------------------------------------------------------------------------------------------------------------------------------------------------------------- | --------------------------- |
| Web search                                                                                                                                                                                                  | *Available in Claude Code. In Cowork, off until an Owner turns on **Web search** in **Organization settings > Capabilities***                                                       | *✅ Covered*                 |
| Web fetch, where Claude retrieves a URL                                                                                                                                                                     | *Not available*                                                                                                                                                                     | *❌ Not available*           |
| Computer use, where Claude controls the screen                                                                                                                                                              | *Not available*                                                                                                                                                                     | *❌ Not available*           |
| Built-in browser in Cowork and the Code tab                                                                                                                                                                 | *Not available. The Code tab's Preview pane still opens local development servers*                                                                                                  | *❌ Not available*           |
| Screenshot capture into Cowork                                                                                                                                                                              | *Not available*                                                                                                                                                                     | *❌ Not available*           |
| Developer mode in Claude Desktop                                                                                                                                                                            | *Not available*                                                                                                                                                                     | *❌ Not available*           |
| **[Covered Models](https://support.claude.com/en/articles/15455031-covered-models-under-a-business-associate-agreement-baa)**, such as Claude Fable 5. These are the models that need 30-day data retention | *Available. Not available in Claude Code while your organization has zero data retention (ZDR) for Claude Code, unless Anthropic has expressly authorized it for your organization* | *✅ Covered*                 |
| Voice dictation, transcription, voice mode, and read-aloud                                                                                                                                                  | *Available*                                                                                                                                                                         | *✅ Covered*                 |
| Fast mode in Claude Code, in research preview                                                                                                                                                               | *Off until an Owner turns it on in **Organization settings > Claude Code**. Applying the configuration doesn't change this setting*                                                 | *⚠️ Not covered*            |
| Dynamic workflows, which run many subagents from a script                                                                                                                                                   | *Off until an Owner turns it on in **Organization settings > Claude Code***                                                                                                         | *✅ Covered*                 |
| Scheduled tasks in Cowork and the Code tab, which run on the member's computer                                                                                                                              | *Available*                                                                                                                                                                         | *✅ Covered*                 |
| Auto memory in Claude Code, and project memory in Cowork                                                                                                                                                    | *Available. Memory stays on the member's computer until someone deletes it, and it isn't synced to the member's account*                                                            | *✅ Covered*                 |

**Permission modes**

The table lists the modes that let Claude act with fewer approvals from the member.

| **Feature**                                              | **Availability**                                                                                        | **Coverage under your BAA** |
| -------------------------------------------------------- | ------------------------------------------------------------------------------------------------------- | --------------------------- |
| "Automatically approve" mode in Cowork                   | *Off until an Owner turns it on in **Organization settings > Capabilities***                            | *✅ Covered*                 |
| Bypass permissions mode in the terminal and the Code tab | *Available, unless[**managed settings**](https://code.claude.com/docs/en/managed-settings) turn it off* | *✅ Covered*                 |
| "Skip all approvals" mode in Cowork                      | *Not available*                                                                                         | *❌ Not available*           |

**Connectors, MCP servers, and desktop extensions**

The table lists the features that connect Claude to other tools. Your BAA doesn't cover any of them, even after an Owner turns them on.

| **Feature**                                                                       | **Availability**                                                                                                                        | **Coverage under your BAA** |
| --------------------------------------------------------------------------------- | --------------------------------------------------------------------------------------------------------------------------------------- | --------------------------- |
| Connectors, including Google Drive, Gmail, Google Calendar, and custom connectors | *Off until an Owner turns each one on in **Organization settings > Connectors***                                                        | *⚠️ Not covered*            |
| The built-in GitHub integration                                                   | *Off until an Owner turns it on in **Organization settings > Connectors***                                                              | *⚠️ Not covered*            |
| Local MCP servers, which a member configures on their own computer                | *Available, unless **[managed settings](https://code.claude.com/docs/en/managed-settings)** or the Claude Desktop policy turn them off* | *⚠️ Not covered*            |
| Desktop extensions                                                                | *Off until an Owner adds each one to the **Desktop extension allowlist** in **Organization settings > Connectors***                     | *⚠️ Not covered*            |
| Claude in Chrome                                                                  | *Off until an Owner turns it on in **Organization settings > Claude in Chrome***                                                        | *⚠️ Not covered*            |
| Claude's suggestions of connectors to add                                         | *Not available*                                                                                                                         | *❌ Not available*           |
| Claude's suggestions of skills and plugins                                        | *Off until an Owner turns on **Skills***                                                                                                | *⚠️ Not covered*            |

**Skills and plugins**

The table lists each kind of skill and plugin. Several rows depend on one setting named **Skills**, which an Owner turns on or off in **Organization settings > Plugins & skills**, in the "Policy" tab.

Skill and plugin security scanning isn't available while the HIPAA configuration is applied. Review each skill and plugin before you provide it to members.

| **Feature**                                                                                 | **Availability**                                                                                                                                                                               | **Coverage under your BAA** |
| ------------------------------------------------------------------------------------------- | ---------------------------------------------------------------------------------------------------------------------------------------------------------------------------------------------- | --------------------------- |
| Skills that ship with Claude Code                                                           | *Off until an Owner turns on **Skills***                                                                                                                                                       | *⚠️ Not covered*            |
| Skills in a member's Claude account, uploaded by the member or provided by the organization | *Off until an Owner turns on **Skills***                                                                                                                                                       | *⚠️ Not covered*            |
| Organization plugin marketplace                                                             | *Off until an Owner turns on **Skills***                                                                                                                                                       | *⚠️ Not covered*            |
| Skills and plugins stored on the member's computer                                          | *Available in the terminal and the Code tab, unless **[managed settings](https://code.claude.com/docs/en/managed-settings)** turn them off. In Cowork, off until an Owner turns on **Skills*** | *⚠️ Not covered*            |
| Creating skills in Claude and Cowork                                                        | *Off until an Owner turns on **Skills** and **User-created skills** in the "Policy" tab*                                                                                                       | *⚠️ Not covered*            |
| Skill sharing with one member or the whole organization                                     | *Off until an Owner turns on skill sharing in the "Policy" tab*                                                                                                                                | *⚠️ Not covered*            |
| Skill sharing with a group                                                                  | *Off until an Owner turns on **Share with groups** in the "Policy" tab*                                                                                                                        | *⚠️ Not covered*            |
| Record a skill in Cowork, where Claude watches the screen                                   | *Not available*                                                                                                                                                                                | *❌ Not available*           |

**Other Claude products**

The table lists Claude products other than Claude Code and Cowork. Your BAA doesn't cover any of them.

| **Feature**                      | **Availability**                                          | **Coverage under your BAA** |
| -------------------------------- | --------------------------------------------------------- | --------------------------- |
| Claude Tag, which works in Slack | *Not available*                                           | *❌ Not available*           |
| Claude Design (claude.ai/design) | *Off until an Owner turns it on in Organization settings* | *⚠️ Not covered*            |
| Claude Science, in beta          | *Off until an Owner turns it on in Organization settings* | *⚠️ Not covered*            |

**Export, sharing, and feedback**

The table lists features that send session content out of Claude Code or Cowork. None of them are available while the HIPAA configuration is applied. OpenTelemetry export stays available (see **Monitoring and audit**).

| **Feature**                                                             | **Availability** | **Coverage under your BAA** |
| ----------------------------------------------------------------------- | ---------------- | --------------------------- |
| Publishing and sharing artifacts, including public links                | *Not available*  | *❌ Not available*           |
| Session transcript export from Claude Desktop                           | *Not available*  | *❌ Not available*           |
| Uploading files from a Claude Code session to a member's Claude account | *Not available*  | *❌ Not available*           |
| Feedback, bug reports, ratings, and surveys                             | *Not available*  | *❌ Not available*           |
| Crash and error reports to third-party tools                            | *Not available*  | *❌ Not available*           |

**Monitoring and audit**

The table lists the ways your organization can review sessions and usage.

| **Feature**                                                                     | **Availability**                                                                                                                                                                                      | **Coverage under your BAA**                                                 |
| ------------------------------------------------------------------------------- | ----------------------------------------------------------------------------------------------------------------------------------------------------------------------------------------------------- | --------------------------------------------------------------------------- |
| Claude Code (local mode) and Cowork (local mode) sessions in the Compliance API | *Available when the Compliance API is turned on for your organization. Sessions are readable for up to 30 days. Claude Code sessions aren't captured while your organization has ZDR for Claude Code* | *✅ Covered*                                                                 |
| OpenTelemetry export to your own monitoring tools                               | *Available. By default, Cowork events include session content. **[Content capture](https://claude.com/docs/cowork/monitoring#content-capture)** shows how to leave it out*                            | *⚠️ Not covered. The data you export is your organization's responsibility* |
| Claude Code usage analytics                                                     | *Not available*                                                                                                                                                                                       | *❌ Not available*                                                           |
| Usage reports in the terminal: /usage, /stats, and /insights                    | *Available*                                                                                                                                                                                           | *✅ Covered*                                                                 |

**Coverage without the HIPAA configuration**

The table shows what your BAA covers in an organization that has enabled HIPAA but hasn't applied the HIPAA configuration. Members can still use Claude Code and Cowork in that organization where an Owner has them turned on.

| **Product**                                                                                 | **Coverage under your BAA**                                           |
| ------------------------------------------------------------------------------------------- | --------------------------------------------------------------------- |
| Claude Code in the terminal and in the Code tab of Claude Desktop, with ZDR for Claude Code | *✅ Covered through ZDR. ZDR is available for qualified accounts only* |
| Claude Code, without ZDR for Claude Code                                                    | *⚠️ Not covered*                                                      |
| Cowork                                                                                      | *⚠️ Not covered*                                                      |

### API features (on a HIPAA ready API org)

| **API Feature (on a HIPAA Ready API Org)** | **Availability**                                                                                                                                                                                                                                             |
| ------------------------------------------ | ------------------------------------------------------------------------------------------------------------------------------------------------------------------------------------------------------------------------------------------------------------ |
| Messages API                               | *See table below*                                                                                                                                                                                                                                            |
| Token Counting API                         | ✅ *Covered as Eligible Services under Anthropic BAA\**                                                                                                                                                                                                       |
| Models API                                 | ✅ *Covered as Eligible Services under Anthropic BAA\**                                                                                                                                                                                                       |
| Org Management API                         | ✅ *Covered as Eligible Services under Anthropic BAA\**                                                                                                                                                                                                       |
| Compliance API                             | ✅ *Covered as Eligible Services under Anthropic BAA\**                                                                                                                                                                                                       |
| Computer Use                               | ✅ *Covered as Eligible Services under Anthropic BAA\**                                                                                                                                                                                                       |
| Batch API                                  | ❌ *Not covered under Anthropic BAA and not accessible for HIPAA-Ready API users*                                                                                                                                                                             |
| Files API [beta]                           | ❌ *Not covered under Anthropic BAA and not accessible for HIPAA-Ready API users*                                                                                                                                                                             |
| Skills API [beta]                          | ❌ *Not covered under Anthropic BAA and not accessible for HIPAA-Ready API users*                                                                                                                                                                             |
| Code Execution                             | ❌ *Not covered under Anthropic BAA and not accessible for HIPAA-Ready API users*                                                                                                                                                                             |
| Web Fetch                                  | ❌ *Not covered under Anthropic BAA and not accessible for HIPAA-Ready API users*                                                                                                                                                                             |
| External MCP                               | ⚠️ *Available to use but sending data to 3rd parties via this feature isn’t covered under Anthropic’s BAA. Administrators who enable these features are responsible for ensuring their workforce uses them in compliance with applicable legal obligations.* |

Data retention periods within a HIPAA-Enabled API Organization are described in Anthropic’s **[public documentation](https://platform.claude.com/docs/en/manage-claude/api-and-data-retention)**.

### Messages API features

The Messages API is covered as an Eligible Service under your BAA. The following Messages API features are covered under your BAA. Messages API features not listed below are not covered under your BAA.

| **Messages API Feature** | **Availability**                                       |
| ------------------------ | ------------------------------------------------------ |
| Prompt Caching           | ✅ *Covered as Eligible Services under Anthropic BAA\** |
| Structured Outputs       | ✅ *Covered as Eligible Services under Anthropic BAA\** |
| Memory                   | ✅ *Covered as Eligible Services under Anthropic BAA\** |
| Web Search               | ✅ *Covered as Eligible Services under Anthropic BAA\** |
| Bash tool                | ✅ *Covered as Eligible Services under Anthropic BAA\** |
| Text Editor tool         | ✅ *Covered as Eligible Services under Anthropic BAA\** |

*Covered under versions of the BAA accepted after 4/1/26

## Product BAA coverage by surface

In this table, "the HIPAA configuration" is the configuration that the Primary Owner applies to Claude Code (local mode) and Cowork (local mode). Applying it is a separate step from enabling HIPAA. See **[Use Claude Code (local mode) and Cowork (local mode) on a HIPAA-ready Enterprise plan](https://support.claude.com/en/articles/17318731)**.

| **CLAUDE ENTERPRISE**<br>(limited to features listed below)                                                  |                                                                                                                                                                                                                                                                                                                                |
| ------------------------------------------------------------------------------------------------------------ | ------------------------------------------------------------------------------------------------------------------------------------------------------------------------------------------------------------------------------------------------------------------------------------------------------------------------------ |
| **Core chat features**                                                                                       | **BAA coverage status**                                                                                                                                                                                                                                                                                                        |
| Chat                                                                                                         | ✅ Eligible under BAA                                                                                                                                                                                                                                                                                                           |
| Projects (in chat)                                                                                           | ✅ Eligible under BAA<br>⚠️ Applies to projects in chat only. Does not include projects in other products, which are not covered, even if accessible in your organization.                                                                                                                                                      |
| Artifacts (in chat)                                                                                          | ✅ Eligible under BAA<br>⚠️ Applies to artifacts in chat only. Does not include published artifact pages or artifacts in Cowork (local mode) or Code (local mode), which are not covered, even if accessible in your organization.                                                                                              |
| File creation & code execution                                                                               | ✅ Eligible (excl. network / ext. sites)                                                                                                                                                                                                                                                                                        |
| Voice                                                                                                        | ✅ Eligible under BAA                                                                                                                                                                                                                                                                                                           |
| Web search                                                                                                   | ✅ Eligible under BAA                                                                                                                                                                                                                                                                                                           |
| Research                                                                                                     | ✅ Eligible under BAA                                                                                                                                                                                                                                                                                                           |
| **Integrations (3rd-party data flows)**                                                                      | **BAA coverage status**                                                                                                                                                                                                                                                                                                        |
| MCPs / Connectors                                                                                            | ⚠️ 3P data flows not covered by Anthropic BAA                                                                                                                                                                                                                                                                                  |
| Enterprise Search ("Ask Your Org")                                                                           | ⚠️ 3P data flows not covered by Anthropic BAA                                                                                                                                                                                                                                                                                  |
| Claude in Chrome                                                                                             | ⚠️ 3P data flows not covered by Anthropic BAA                                                                                                                                                                                                                                                                                  |
| Skills                                                                                                       | ⚠️ Available but not covered under BAA                                                                                                                                                                                                                                                                                         |
| **Claude Code**                                                                                              | **BAA coverage status**                                                                                                                                                                                                                                                                                                        |
| Claude Code with a Claude Console API key                                                                    | ✅ Eligible only with ZDR enabled                                                                                                                                                                                                                                                                                               |
| Claude Code in the terminal (via Claude Enterprise sign-in)                                                  | ✅ Eligible with the HIPAA configuration applied<br>✅ Eligible with ZDR enabled (for qualified accounts)                                                                                                                                                                                                                        |
| Claude Code in the Code tab of Claude Desktop                                                                | ✅ Eligible with the HIPAA configuration applied<br>✅ Eligible with ZDR enabled (for qualified accounts)                                                                                                                                                                                                                        |
| Claude Code cloud sessions, whether started from Claude Code on the web, Claude Desktop, or `claude --cloud` | ❌ Not covered under BAA                                                                                                                                                                                                                                                                                                        |
| Claude Code Review (beta)                                                                                    | ❌ Not covered under BAA                                                                                                                                                                                                                                                                                                        |
| Claude Code Security (beta)                                                                                  | ❌ Not covered under BAA                                                                                                                                                                                                                                                                                                        |
| Claude Code Computer Use (beta)                                                                              | ❌ Not covered under BAA                                                                                                                                                                                                                                                                                                        |
| Claude Code Remote Control (beta)                                                                            | ❌ Not covered under BAA                                                                                                                                                                                                                                                                                                        |
| Claude Code in the Claude mobile app                                                                         | ❌ Not covered under BAA                                                                                                                                                                                                                                                                                                        |
| Claude Code extensions for VS Code and JetBrains                                                             | ⚠️ Available but not covered under BAA                                                                                                                                                                                                                                                                                         |
| Claude Code through an LLM gateway or a custom base URL                                                      | ⚠️ Available but not covered under BAA                                                                                                                                                                                                                                                                                         |
| Claude Code through Amazon Bedrock, Google Cloud's Agent Platform, or Microsoft Foundry                      | ⚠️ Available but not covered under BAA                                                                                                                                                                                                                                                                                         |
| **Cowork**                                                                                                   | **BAA coverage status**                                                                                                                                                                                                                                                                                                        |
| Cowork in Claude Desktop                                                                                     | ✅ Eligible with the HIPAA configuration applied                                                                                                                                                                                                                                                                                |
| Cowork in the cloud                                                                                          | ❌ Not covered under BAA                                                                                                                                                                                                                                                                                                        |
| **Other beta features**                                                                                      | **BAA coverage status**                                                                                                                                                                                                                                                                                                        |
| Claude Design (beta)                                                                                         | ❌ Not covered under BAA                                                                                                                                                                                                                                                                                                        |
| Claude Slides (beta)                                                                                         | ❌ Not covered under BAA                                                                                                                                                                                                                                                                                                        |
| Claude Docs (beta)                                                                                           | ❌ Not covered under BAA                                                                                                                                                                                                                                                                                                        |
| **CLAUDE PLATFORM (1P API)**                                                                                 |                                                                                                                                                                                                                                                                                                                                |
| **Native 1P API features**                                                                                   | **BAA coverage status**                                                                                                                                                                                                                                                                                                        |
| Messages API (prompt caching, structured outputs, memory, web search, bash tool, text editor tool)           | ✅ Eligible under BAA                                                                                                                                                                                                                                                                                                           |
| Token Counting, Models, Org Management, Compliance APIs                                                      | ✅ Eligible under BAA                                                                                                                                                                                                                                                                                                           |
| Computer Use                                                                                                 | ✅ Eligible under BAA                                                                                                                                                                                                                                                                                                           |
| Batch API, Files API, Skills API, Code Execution, Web Fetch                                                  | ❌ Not covered under BAA                                                                                                                                                                                                                                                                                                        |
| External MCP                                                                                                 | ⚠️ 3P data flows not covered by Anthropic BAA                                                                                                                                                                                                                                                                                  |
| **ZDR-Eligible (covered under BAA with ZDR)**                                                                | **BAA coverage status**                                                                                                                                                                                                                                                                                                        |
| Claude Code with a Claude Console API key                                                                    | ✅ Eligible only with ZDR enabled (for qualified accounts)                                                                                                                                                                                                                                                                      |
| **CLAUDE IN MICROSOFT FOUNDRY**                                                                              |                                                                                                                                                                                                                                                                                                                                |
| **API features (with the HIPAA configuration enabled)**                                                      | **BAA coverage status**                                                                                                                                                                                                                                                                                                        |
| Claude API through Microsoft Foundry (Anthropic-hosted or Microsoft-hosted)                                  | **✅** Eligible under BAA. Some features, such as the Compliance API, are not available in Foundry. For a list of unavailable features, see **[Claude in Microsoft Foundry](https://platform.claude.com/docs/en/build-with-claude/claude-in-microsoft-foundry#claude-features-not-supported-for-claude-in-microsoft-foundry)**. |

Please see our **[Trust Portal](https://trust.anthropic.com/resources?s=rgirr4qe8u7ek8c2igx3&name=claude-for-enterprise-hipaa-ready-offering-implementation-guide)** for more information about our compliance commitments.