Skip to main content

How can I access the Claude API?

Organizations interested in building with the Claude API can create a Claude Console account. The Claude Console is where you can create API keys, add users to your team, set up billing, and experiment with Claude on the Workbench. Please note that access to the API is subject to our Commercial Terms of Service.

If you are an alignment researcher and are interested in accessing the API for AI alignment research purposes, read more about accessing the Claude API here: What is the External Researcher Access Program?

Did this answer your question?