Skip to main content
API docs
Release notes
How to get support
English
Français
Deutsch
Bahasa Indonesia
Italiano
日本語
한국어
Português
Pусский
简体中文
Español
繁體中文
English
Search
⌘
K
All Collections
Claude API and Console
Pricing and billing
How can I learn more about Claude API pricing?
How can I learn more about Claude API pricing?
March 16, 2026
Copy for LLM
For our most up-to-date prices, please consult our
pricing page
.
Did this answer your question?
Disappointed Reaction
Neutral Reaction
Smiley Reaction
Related Articles
How can I access the Claude API?
How do I pay for my Claude API usage?
Can I use the Claude API for individual use?
Where can I learn more about Anthropic's Privacy practices?
Claude Team plan for scientists