Skip to main content

I’m encountering 429 errors, and I’m worried my rate limit is too low. What should I do?

Updated over a month ago

Your Claude API organization's rate limit depends on your usage tier, which will increase automatically from Tier 1 to Tier 4 as you reach certain thresholds while using the API. Your usage tier also determines your monthly spend limit, which increases as you progress through the tiers. You can see your organization’s tier at Settings > Limits.

Refer to the Rate limits page in our Claude docs for more information.

If you're interested in custom rate limits, please contact our Sales team.

Did this answer your question?