Skip to main content

I created a Claude Console organization - how do I start using the Claude API?

To use the Claude API and Workbench, add usage credits to your organization's balance. You’ll need to fill out some additional information about your organization and use case. Then, you’ll enter your payment details and fund your account.

Once you’ve purchased usage credits for your account, you’re ready to use the API in your commercial application. You can find more information on prepaid billing and credits here.

If you need custom rate limits, monthly invoicing, or hands-on support, contact us for further information.

Did this answer your question?