# I’ve been using other large language models \(LLMs\) to power my product. How should I alter my prompts when switching to Claude?

You can use the prompt improver in the Claude Console to automatically adapt prompts that were originally written for other AI models.