Skip to main content

Where can I go for Claude API support and assistance?

For our API users, we currently maintain three main resources:

If you need to contact our Support team, you can do so by clicking on the message icon in the bottom right of our Help Center, or by clicking your initials in the lower left corner of your Claude Console account, then "Get help."

Did this answer your question?