Skip to main content

Delete or rename a conversation

This article is about our consumer products (e.g. Claude Free, Claude Pro). For our commercial products (e.g. Claude for Work, Claude API), see here.

You can delete or rename your conversations with Claude at any time. This article shows you how to delete conversations on the web and in the Claude mobile apps, and explains what happens to your data when you do.

Delete or rename a conversation on the web

To delete or rename an individual conversation:

  1. Open the web version of Claude (claude.ai).

  2. Find the conversation in the left sidebar, or go to your recent chats (claude.ai/recents) to see your full chat history.

  3. Hover over the conversation and click the "⋮" button on the right side.

  4. Select "Rename" or "Delete."

  5. If deleting, click "Delete" again in the confirmation prompt.

To delete multiple conversations at once:

  1. Go to your recent chats. In your library, select the "Chats" tab, or set Type to "Chats" (on Recents if you see tabs), so that "Select all" doesn't pick artifacts too.

  2. Hover over the conversation you want to delete and click the "⋮" button on the right side.

  3. Click "Select." If you don't see it, click the filter icon first. If your library has a Chats tab, hover over a chat, click "···," then "Select." If your library has tabs but no Chats tab, hover over a chat in Recents and select its checkbox.

  4. Click the checkbox on the left side of additional conversations you want to delete, or click "Select all" at the top.

  5. Click "Delete," then click "Delete" again in the confirmation prompt.

Delete or rename a conversation on Claude for iOS

These steps apply to Claude for iOS, listed on the App Store as Claude by Anthropic.

To delete or rename an individual conversation:

  1. Open your chat list. If you don't see the conversation in the side menu, tap “View all” or “Show more.”

  2. Touch and hold the conversation.

  3. Tap "Rename" or "Delete."

  4. If deleting, tap "Delete" again in the confirmation prompt.

You can also delete the conversation you have open: tap the "⋯" button in the top right corner, tap "Delete," then confirm.

Delete or rename a conversation on Claude for Android

These steps apply to the Claude for Android, listed on Google Play as Claude by Anthropic.

To delete or rename the conversation you have open:

  1. Tap the "⋮" menu in the top right.

  2. Tap "Rename" or "Delete."

  3. If deleting, tap "Delete" again in the confirmation prompt.

To delete multiple conversations at once:

  1. Open the side menu and tap “Chats,” “All chats,” or “View all.” If you don't see one, tap “Search.” Touch and hold a conversation to select it.

  2. Tap any other conversations you want to delete.

  3. Tap the trash icon, then tap "Delete" in the confirmation prompt.

What happens when you delete a conversation

When you delete a conversation, it's removed from your conversation history immediately and deleted from our back-end systems within 30 days. Other data associated with your account, like your projects and account information, is kept until you delete it or delete your account. Claude Duet has its own way to delete data. Learn more about deleting your Claude Duet data.

Delete all of your Claude data

To delete all data associated with your Claude account, delete your account. Account deletion is permanent, and you won't be able to recover your account or conversation data.

Did this answer your question?