Skip to main content

Upload files to Claude

This article explains how to upload documents and images to Claude, including supported file types, size limits, and how to get started.

Supported file types

Documents

Claude can work with the following document types:

  • PDF

  • DOCX

  • CSV

  • TXT

  • HTML

  • ODT

  • RTF

  • EPUB

  • JSON

  • XLSX*

Note: You must enable code execution and file creation in your account to upload XLSX files.

Images

Claude supports the following image formats:

  • JPEG

  • PNG

  • GIF

  • WebP


How to upload files

You can upload files to Claude in several ways:

  1. Click the "+" button in the lower left corner of the chat box

  2. Select "Add files or photos" from the menu.

  3. Choose files from your device for upload.

  4. Click "Open" to attach the files, or drag and drop the files directly into the chat window.

  5. You can also copy images and paste them from your clipboard into Claude.

On Claude for iOS, tap “+” and choose “Camera,” “Photos,” or “Files” (“Add files” in some versions).

On Claude for Android, tap “+” and choose “Camera,” “Photos,” or “Files.”

Files can be uploaded to individual chats or uploaded to a project's Files section for persistent reference across conversations.


File limits

Chat uploads

  • File size: 500MB per file

  • Number of files: Up to 20 files per chat

  • Image dimensions: Up to 8000x8000 pixels

  • Number of pages: PDFs are limited to 1000 pages

Project files

  • File size: 30MB per file

  • Number of files: Unlimited, but total content must fit within Claude's context window

  • Content type: Text extraction only (except for multimodal PDFs)

Note: Additional token limits may apply based on the length of extracted content.


PDF processing

Claude analyzes both text and visual elements (like images, charts, and graphics) in PDFs of 100 pages or fewer. For PDFs from 101 to 1000 pages, Claude processes text only and doesn't analyze visual elements. You can't upload PDFs over 1000 pages. If you try, you'll see an "Uploaded file is too large" error.


Tips for best results

For images: Use images that are 1000x1000 pixels or larger. Avoid small or low-resolution images where possible.

For PDFs: When referring to specific pages, use the PDF page numbers as shown in your PDF viewer, not the page numbers printed on the document itself.

For large documents: If you're working with larger files, consider dividing them into smaller sections to stay within limits.

For non-PDF documents: Claude extracts text only from these files. If they contain embedded images, Claude won't be able to read or interpret them.

Did this answer your question?