Skip to main content

Upload files to Claude

This article explains how to upload documents and images to Claude, including supported file types, size limits, and how to get started.

Supported file types

Documents

Claude can work with the following document types:

  • PDF

  • DOCX

  • CSV

  • TXT

  • HTML

  • ODT

  • RTF

  • EPUB

  • JSON

  • XLSX*

Note: You must enable code execution and file creation in your account to upload XLSX files.

Images

Claude supports the following image formats:

  • JPEG

  • PNG

  • GIF

  • WebP


How to upload files

You can upload files to Claude in several ways:

  1. Click the "+" button in the lower left corner of the chat box

  2. Select "Add files or photos" from the menu.

  3. Choose files from your device for upload.

  4. Click "Open" to attach the files, or drag and drop the files directly into the chat window.

  5. You can also copy images and paste them from your clipboard into Claude.

On Claude for iOS, tap “+” and choose “Camera,” “Photos,” or “Files” (“Add files” in some versions).

On Claude for Android, tap “+” and choose “Camera,” “Photos,” or “Files.”

Files can be uploaded to individual chats or uploaded to a project's Files section for persistent reference across conversations.


File limits

Chat uploads

  • File size: 500MB per file. If your Enterprise organization checks file uploads, your limit may be 30MB or lower.

  • Number of files: Up to 20 files per chat

  • Image dimensions: Up to 8000x8000 pixels

  • Number of pages: PDFs are limited to 1000 pages

Project files

These limits apply to classic projects. The new version of projects has different limits.

  • File size: 30MB per file

  • Number of files: Up to 2000 files stored in their original format, such as PDFs and images. Pasted text, files converted to text, and files synced from Google Drive or GitHub don't count.

  • Total file size: Up to 10GB of stored files per project, including copies that Claude creates, such as thumbnails.

  • Total content: Each project also has a content limit, shown in its capacity bar, which you may reach first. It's the same whichever model you select. On paid plans, a project can usually hold more than Claude's context window, because Claude automatically searches larger projects.

  • Content type: Text extraction only (except for multimodal PDFs)

Note: Additional token limits may apply based on the length of extracted content.


PDF processing

Claude analyzes both text and visual elements (like images, charts, and graphics) in PDFs of 100 pages or fewer. For PDFs from 101 to 1000 pages, Claude processes text only and doesn't analyze visual elements. You can't upload PDFs over 1000 pages. If you try, you'll see an "Uploaded file is too large" error.


Tips for best results

For images: Use images that are 1000x1000 pixels or larger. Avoid small or low-resolution images where possible.

For PDFs: When referring to specific pages, use the PDF page numbers as shown in your PDF viewer, not the page numbers printed on the document itself.

For large documents: If you're working with larger files, consider dividing them into smaller sections to stay within limits.

For non-PDF documents: Claude extracts text only from these files. If they contain embedded images, Claude won't be able to read or interpret them.

Did this answer your question?