Skip to main content

Claude is producing links that don’t work and falsely claiming that it has sent emails or produced external documents. What’s going on?

In an attempt to be a helpful assistant, Claude can sometimes hallucinate its capabilities. Even if it claims otherwise, Claude does not have access to other tools or software that are not explicitly integrated, including email, word processors, or file transfers.

More information on hallucinations can be found here.

Did this answer your question?