Skip to main content

Our approach to rate limits for the Claude API

Your rate limit depends on your usage tier, and is currently measured in three key metrics:

  1. Requests per minute (RPM)

  2. Input tokens per minute (ITPM)

  3. Output tokens per minute (OTPM)

If you exceed any of these rate limits, you will get a 429 error describing which rate limit was exceeded, along with a retry-after header indicating how long to wait.

Rate limits are set at the organization level and are defined by usage tiers. Each tier has different spend and rate limits, with automatic tier advancement based on usage thresholds up to Tier 4.

You can view your organization's current tier and limits in the Claude Console.

More information on usage tiers and rate limits can be found in our Claude docs.

Did this answer your question?