# Verify your phone number

When you first create a Claude account, you’ll be asked to enter your phone number from a **[supported location](https://support.claude.com/en/articles/8461763-where-can-i-access-claude)** to receive a verification code via text message. Once you receive the text message with the code, type it into the box and click "Verify code." This will complete the verification and account creation process and allow you to start chatting with Claude.

## Why do I need to verify my phone number?

Verifying your phone number helps us prevent spam and abuse. Your phone number is only used for account verification and not for any other purposes.

## What happens during phone verification?

We’ll send a six-digit verification code to your phone number via text message. Enter this code on the verification screen to confirm you have access to that phone number.

## Limitations

We only accept phone numbers from our supported locations at this time. Additionally, you cannot use VoIP numbers, Google Voice, phone numbers created using apps, landlines, or other numbers that can’t receive texts to verify your account.

## Frequently asked questions

### What if I don't have a phone number from a supported location?

Only users physically located in one of our supported locations can create and use Claude accounts. We also require a phone number from a supported location to create an account, and there isn’t a way to skip this step.

### I don't have a phone that can receive text messages. How can I create an account?

You must have a phone number that can receive a verification code via text message to create and use a Claude account. We require phone verification for all new users, and there isn’t a way to skip this step.

### I didn't receive my phone verification code. What should I do?

The code may take a few minutes to arrive via text, but if it has been more than five minutes, click "Try again" to reset the modal and reenter your phone number, ensuring that you’re entering the correct one.

### I’m still not receiving the code, or I’m seeing "Error sending code. Double check your phone number."

If you aren’t receiving a verification code via text after reentering your phone number, or you’re seeing an error message ("Error sending code. Double check your phone number."), you’ll need to try using a different phone number to verify your account.

### I received the text message with the verification code, but the code isn’t working.

The texted verification codes are temporary, so ensure you’re entering the most recent code you received. You can use "Try again" to restart the verification and receive a new code, so you should request one and enter it as soon as you receive it

### Why am I seeing a message stating that my phone number was used too many times?

If you see an error stating that your phone number is already in use, this means there are already three other Claude accounts in our system that were verified using that number. We only allow a maximum of three Claude accounts to be verified with the same phone number. If you know which email addresses are associated with these verified accounts, you should log in to one of those accounts and contact our Support team to ask for help unlinking your phone number from it. Once we unlink the number, you’ll be able to use it to verify a different account.

Alternatively, you can enter a different phone number that hasn’t been used for verification yet.

### Can I change the phone number associated with my account?

There isn’t a way to change your phone number associated with your Claude account once it has been verified. Please ensure you verify your account using a phone number you'll have access to long-term.