This article is about paid Pro plans for individual consumers. If you're part of an organization looking to use Claude with your team, refer to Team and Enterprise Plans.
The Pro plan is a paid plan for our Claude chat experience. It is currently available in certain supported locations.
Key benefits
The benefits of the Pro plan are:
More usage per session than the Free plan.
Priority access to Claude during high-traffic periods.
Early access to new features that help you get the most out of Claude.
Create a Claude profile (beta), choose a username, and add artifacts you've made to your profile. Public profiles aren't available in all regions. Learn more about creating a Claude profile and choosing a username.
Learn how to sign up for the Pro plan.
Note: The Pro plan does not include API usage through the Claude Console. If you're interested in both enhanced Claude features and the Claude API, you'll need to set up Console access to pay for API usage separately.
How much does the Pro plan cost?
The Pro plan is available for $20 per month (US), with pricing in your local currency where supported. Monthly pricing varies by region, and some regions include applicable taxes in the displayed price while others add tax at checkout.
You can choose to save with an annual subscription plan. Annual subscriptions are billed once yearly at a discounted rate.
Visit claude.ai/upgrade or check your mobile app store for current pricing in your region.
Price and plans are subject to change at Anthropic's discretion.
How can I get a free or discounted Pro plan?
We don’t offer standard discounted pricing for individual plans (Pro, Max, and Ultra), but anyone in a supported location can access the free version of Claude by navigating to claude.ai and signing up using an email address.
We occasionally run limited-time promotions, but we don't have any standing discounts available upon request. These promotional offers are typically announced through our official channels when available. If you're interested in potential future promotions, we recommend following our official social media accounts or signing up for our newsletter to be notified of any special offers. Our Support team cannot issue one-off discounts or coupons.
Eligible nonprofit organizations can get discounted pricing on Team and Enterprise plans. Learn more about Claude for Nonprofits.
Does the Pro plan have any usage limits?
Yes. The Pro plan offers more usage per session than the Free plan. The number of messages you can send will vary based on message length, including the length of files you attach, the length of your current conversation, and the model or feature you use.
Pro plans have a five-hour limit and a weekly usage limit that applies across all models. Weekly limits reset at a fixed time each week that is assigned to your account. Your reset day and time stay the same regardless of when you start using Claude or when your subscription begins, and you receive your full weekly allowance each cycle. You can see your next reset time in Settings > Usage.
Additional usage limits may apply to manage capacity and ensure fair access to all users. For example, we may limit your usage in other ways, such as weekly and monthly caps or model and feature usage, at our discretion. We don't guarantee uninterrupted service.
For more information about usage and length limits, refer to Understanding usage and length limits. For guidance on using your Pro capacity efficiently, we also have Usage limit best practices.
Note: If you have a limit reset, you can use it to reset your five-hour session limit or weekly usage limits back to full. Learn more about limit resets.
How do I increase my Pro plan usage limits?
Our Max and Ultra plans offer more usage for individuals than Pro plans. For additional information, see What is the Max plan? and What is the Ultra plan?
Pro subscribers can also enable usage credits to continue working with Claude beyond the plan’s included usage limits. For more information and instructions for enabling this feature, see Manage usage credits for paid Claude plans.
