# How do I sign up for the Pro plan?

This article applies to individual consumers signing up for paid Pro plans. If you're part of an organization looking to use Claude with your team, refer to **[Team and Enterprise plans](https://support.claude.com/en/collections/9387370)**.

## Instructions for new users

1. Navigate to Claude (**[claude.ai](https://claude.ai)**) in a web browser.

2. Enter your email address and click “Continue with email” or click “Continue with Google” if applicable.

3. Follow the Google prompts, or use the emailed login link to access your new Claude account.

4. Click on your initials or name in the lower left corner and select “Settings” from the menu.

5. Navigate to **[Settings > Billing](https://claude.ai/settings/billing)** and click the “Upgrade plan” button.

6. After landing on **[the upgrade page](https://claude.ai/upgrade)**, click “Get Pro plan.”

7. Choose between monthly and annual billing periods.

8. Enter your payment information and click “Subscribe.”

## Instructions for existing free users

1. Log in to your free Claude account.

2. Click on your initials or name in the lower left corner and select “Settings” from the menu.

3. Navigate to **[Settings > Billing](https://claude.ai/settings/billing)** and click the “Upgrade plan” button.

4. After landing on **[the upgrade page](https://claude.ai/upgrade)**, click “Get Pro plan.”

5. Choose between monthly and annual billing periods.

6. Enter your payment information and click “Subscribe.”

## How does subscription renewal work for Pro plans?

After subscribing for a Pro plan, your subscription will be set to automatically renew at the end of each billing period (monthly or annual) by default. This ensures uninterrupted access to Pro features. However, you have the flexibility to **[cancel your paid plan](https://support.claude.com/en/articles/8325617-how-do-i-cancel-my-paid-claude-subscription)** at any time if you choose not to continue.

## I am outside of your supported locations; can I subscribe to the Pro plan?

No. Paid plans are only available for users physically located in one of our **[supported locations](https://support.claude.com/en/articles/8461763-where-can-i-access-claude)**, and we require a phone number from a supported location to create an account.

## Is there still a free version of Claude?

Yes. You can still access the free version of Claude without subscribing for a paid plan. Note that like Pro, the free version of Claude is only available to customers physically located in one of our **[supported regions](https://support.claude.com/en/articles/8461763-where-can-i-access-claude)**.