# Cancel your Pro, Max, or Ultra subscription

You may cancel your Pro, Max, or Ultra plan subscription at any time by following the cancellation instructions for the platform you signed up on. Your cancellation will take effect at the end of your current billing period and you can continue using your paid plan until then.

**Note:**

- To avoid being charged for your next billing period, cancel your subscription at least 24 hours before your next billing date.

- Cancelling doesn't refund any usage credits you've purchased. Your balance stays on your account, but usage credits can only be used with an active paid plan. Learn more about **[usage credit expiration and refunds](https://support.claude.com/en/articles/12429409-manage-usage-credits-for-paid-claude-plans#h_3499c80e6a)**.

- Monthly API credits included with Max, Ultra, and Team plans aren’t purchased, so they can’t be refunded. They expire at the end of each billing cycle. If you cancel or get a refund for your plan, new monthly credits stop, and credits you already have stay usable until they expire.

- If you have unused limit resets, use them before your plan ends. We can't guarantee they'll be available if you resubscribe. Learn more about **[limit resets](https://support.claude.com/en/articles/17007452)**.

- If you use Personal Finance, you can’t open it after your paid plan ends, and your banks stay linked until you unlink them. If you don’t plan to come back, unlink your banks before your plan ends. Learn more in **[Use Personal Finance in Claude](https://support.claude.com/en/articles/18185620-use-personal-finance-with-claude)**.

## Cancel your Pro, Max, or Ultra subscription on Claude and Claude Desktop

If you signed up for a paid plan on the web version of Claude (**[claude.ai](https://claude.ai)**) or Claude Desktop (Mac, Windows, or Linux), start by logging into your account on a web browser or opening the desktop app. Click on your initials or name in the lower left corner and select “Settings” from the menu. Navigate to **[Settings > Billing](https://claude.ai/settings/billing)** and click the “Cancel” button.

## Cancel your Pro, Max, or Ultra subscription on Claude for iOS

If you subscribed to a Pro, Max, or Ultra plan via Claude for iOS, your subscription and payment will be handled directly on your iOS device.

To cancel your subscription on Claude for iOS, open the side menu, tap the gear or your initials at the bottom, and then tap “Billing.” Select “Manage subscription” and follow the prompts for cancellation. If you’ve already removed the app from your device, you can also follow the instructions located in this App Store resource to unsubscribe: **[If you want to cancel a subscription from Apple](https://support.apple.com/en-us/118428)**.

You may cancel your Pro, Max, or Ultra subscription at any time from the platform you signed up on. To avoid being charged for your next billing period, cancel your subscription at least 24 hours before your next billing date.

## Cancel your Pro, Max, or Ultra subscription on Claude for Android

If you subscribed to a Pro, Max, or Ultra plan via Claude for Android, your subscription and payment will be handled directly on your Android device.

To cancel your subscription on Claude for Android, open the side menu, tap the gear (or your initials or photo) at the bottom, and then tap “Billing.” Tap “Manage subscriptions” and follow the prompts in Google Play to cancel. If you’ve already removed the app from your device, you can also follow the instructions located in this Play Store resource to unsubscribe: **[Cancel, pause, or change a subscription on Google Play](https://support.google.com/googleplay/answer/7018481?hl=en&co=GENIE.Platform%3DAndroid)**.

You may cancel your Pro, Max, or Ultra subscription at any time from the platform you signed up on. To avoid being charged for your next billing period, cancel your subscription at least 24 hours before your next billing date.