Skip to main content

Cancel your Pro, Max, or Ultra subscription

You may cancel your Pro, Max, or Ultra plan subscription at any time by following the cancellation instructions for the platform you signed up on. Your cancellation will take effect at the end of your current billing period and you can continue using your paid plan until then. If you cancel a gifted plan, you keep it until the gift's end date, and then your account moves to the Free plan. If you resubscribe before then, the gift still ends on that date, but the paid plan you had before it won't restart.

Note:

  • To avoid being charged for your next billing period, cancel your subscription at least 24 hours before your next billing date.

  • Cancelling doesn't refund any usage credits you've purchased. Your balance stays on your account, but usage credits can only be used with an active paid plan. Learn more about usage credit expiration and refunds.

  • Monthly API credits included with Max, Ultra, and Team plans aren’t purchased, so they can’t be refunded. They expire at the end of each billing cycle. If you cancel or get a refund for your plan, new monthly credits stop, and credits you already have stay usable until they expire.

  • If you have unused limit resets, use them before your plan ends. We can't guarantee they'll be available if you resubscribe. Learn more about limit resets.

  • If you use Personal Finance, you can’t open it after your paid plan ends, and your banks stay linked until you unlink them. If you don’t plan to come back, unlink your banks before your plan ends. Learn more in Use Personal Finance in Claude.

  • If you use Claude Duet, you can't open it after your paid plan ends, and your scheduled tasks are put on hold. Your Claude Duet data is kept, so it's there if you resubscribe. If you don't want us to keep it, delete your Claude Duet data before your plan ends.

Cancel your Pro, Max, or Ultra subscription on Claude and Claude Desktop

If you signed up for a paid plan on the web version of Claude (claude.ai) or Claude Desktop (Mac, Windows, or Linux), start by logging into your account on a web browser or opening the desktop app. Click on your initials or name in the lower left corner and select “Settings” from the menu. Navigate to Settings > Billing and click the “Cancel” button.

Cancel your Pro, Max, or Ultra subscription on Claude for iOS

If you subscribed to a Pro, Max, or Ultra plan via Claude for iOS, your subscription and payment will be handled directly on your iOS device.

To cancel your subscription on Claude for iOS, open the side menu, tap the gear or your initials at the bottom, and then tap “Billing.” Select “Manage subscription” and follow the prompts for cancellation. If you’ve already removed the app from your device, you can also follow the instructions located in this App Store resource to unsubscribe: If you want to cancel a subscription from Apple.

You may cancel your Pro, Max, or Ultra subscription at any time from the platform you signed up on. To avoid being charged for your next billing period, cancel your subscription at least 24 hours before your next billing date.

Cancel your Pro, Max, or Ultra subscription on Claude for Android

If you subscribed to a Pro, Max, or Ultra plan via Claude for Android, your subscription and payment will be handled directly on your Android device.

To cancel your subscription on Claude for Android, open the side menu, tap the gear (or your initials or photo) at the bottom, and then tap “Billing.” Tap “Manage subscriptions” and follow the prompts in Google Play to cancel. If you’ve already removed the app from your device, you can also follow the instructions located in this Play Store resource to unsubscribe: Cancel, pause, or change a subscription on Google Play.

You may cancel your Pro, Max, or Ultra subscription at any time from the platform you signed up on. To avoid being charged for your next billing period, cancel your subscription at least 24 hours before your next billing date.

Did this answer your question?