You may cancel your Pro, Max, or Ultra plan subscription at any time by following the cancellation instructions for the platform you signed up on. Your cancellation will take effect at the end of your current billing period and you can continue using your paid plan until then. If you cancel a gifted plan, you keep it until the gift's end date, and then your account moves to the Free plan. If you resubscribe before then, the gift still ends on that date, but the paid plan you had before it won't restart.
Note:
To avoid being charged for your next billing period, cancel your subscription at least 24 hours before your next billing date.
Cancelling doesn't refund any usage credits you've purchased. Your balance stays on your account, but usage credits can only be used with an active paid plan. Learn more about usage credit expiration and refunds.
Monthly API credits included with Max, Ultra, and Team plans aren’t purchased, so they can’t be refunded. They expire at the end of each billing cycle. If you cancel or get a refund for your plan, new monthly credits stop, and credits you already have stay usable until they expire.
If you have unused limit resets, use them before your plan ends. We can't guarantee they'll be available if you resubscribe. Learn more about limit resets.
If you use Personal Finance, you can’t open it after your paid plan ends, and your banks stay linked until you unlink them. If you don’t plan to come back, unlink your banks before your plan ends. Learn more in Use Personal Finance in Claude.
If you use Claude Duet, you can't open it after your paid plan ends, and your scheduled tasks are put on hold. Your Claude Duet data is kept, so it's there if you resubscribe. If you don't want us to keep it, delete your Claude Duet data before your plan ends.
Cancel your Pro, Max, or Ultra subscription on Claude and Claude Desktop
If you signed up for a paid plan on the web version of Claude (claude.ai) or Claude Desktop (Mac, Windows, or Linux), start by logging into your account on a web browser or opening the desktop app. Click on your initials or name in the lower left corner and select “Settings” from the menu. Navigate to Settings > Billing and click the “Cancel” button.
Cancel your Pro, Max, or Ultra subscription on Claude for iOS
If you subscribed to a Pro, Max, or Ultra plan via Claude for iOS, your subscription and payment will be handled directly on your iOS device.
To cancel your subscription on Claude for iOS, open the side menu, tap the gear or your initials at the bottom, and then tap “Billing.” Select “Manage subscription” and follow the prompts for cancellation. If you’ve already removed the app from your device, you can also follow the instructions located in this App Store resource to unsubscribe: If you want to cancel a subscription from Apple.
You may cancel your Pro, Max, or Ultra subscription at any time from the platform you signed up on. To avoid being charged for your next billing period, cancel your subscription at least 24 hours before your next billing date.
Cancel your Pro, Max, or Ultra subscription on Claude for Android
If you subscribed to a Pro, Max, or Ultra plan via Claude for Android, your subscription and payment will be handled directly on your Android device.
To cancel your subscription on Claude for Android, open the side menu, tap the gear (or your initials or photo) at the bottom, and then tap “Billing.” Tap “Manage subscriptions” and follow the prompts in Google Play to cancel. If you’ve already removed the app from your device, you can also follow the instructions located in this Play Store resource to unsubscribe: Cancel, pause, or change a subscription on Google Play.
You may cancel your Pro, Max, or Ultra subscription at any time from the platform you signed up on. To avoid being charged for your next billing period, cancel your subscription at least 24 hours before your next billing date.
