Skip to main content

Paid plan billing FAQs

This article covers Pro, Max, and Ultra subscriptions purchased on the web. If you subscribed through Claude for iOS or Claude for Android, your payment is handled by the Apple App Store or Google Play, and you'll manage your payment method and receipts through your app store account. To cancel or manage an app store subscription, see Cancel your Pro, Max, and Ultra subscription.

Where can I find the invoice or receipt for my Pro, Max, or Ultra plan payment?

If you are subscribed to a paid plan (Pro, Max, or Ultra), follow these steps to access your invoices:

  1. Click on your initials or name in the lower left corner and select “Settings” from the menu.

  2. Navigate to Settings > Billing.

  3. Find the Invoices section.

  4. Click the "View" button next to the invoice you want to open.

Additionally, all invoices are automatically emailed to your billing email address. To find previously emailed invoices in your inbox, search by the subject line "Your receipt from Anthropic."

How can I edit the billing details for my existing paid Claude subscription?

  1. Click on your initials or name in the lower left corner and select “Settings” from the menu.

  2. Navigate to Settings > Billing.

  3. Click the "Update" button next to your payment method.

  4. Enter your new billing details in the payment update form.

  5. Click "Update" to save your changes.

  6. Your updated payment method will be charged the next time your subscription renews.

How can I change or remove the card on my Pro, Max, or Ultra subscription?

To change the card on your Pro, Max, or Ultra subscription:

  1. Navigate to Settings > Billing.

  2. Click the “Update” button next to your payment method.

  3. Enter your new card details.

  4. Click “Update” to save your changes.

The new card becomes your default payment method, and all future subscription renewals are charged to it. Your previous card is no longer billed.

There's no separate option to remove a card, and updating to a new card replaces the old one for billing purposes. The billing page only shows your current default card. Previously used cards are no longer charged, but they may remain stored with our payment processor. If you need a previous card fully removed from your account, please contact our support team.

How can I use a different name on my invoices?

If you want to use a name other than the one tied to your payment method, check the "Use a different name on invoices" box when adding or updating your payment method in Settings > Billing.

How can I edit a paid invoice?

Once an invoice is paid, there isn't a way to edit the information on the finalized invoice. Additionally, our internal teams cannot reissue paid invoices or modify information on previous invoices.

Can I change the date I'm charged for my Pro, Max, or Ultra subscription?

No, there isn't a direct way to change your subscription billing date. However, you can unsubscribe from your current plan, then resubscribe on your preferred billing date to establish your new monthly billing cycle on a different date.

What alternate payment methods are available?

For subscriptions purchased on the web, we only accept credit or debit cards. If you subscribed through Claude for iOS or Claude for Android, available payment options are determined by the Apple App Store or Google Play.

I have a paid plan, but my account is showing as free; how can I access my paid account?

If you've paid for a Pro, Max, or Ultra plan but are not seeing this reflected in your account, there are two things you should check:

  1. You've logged in with a different email. We recommend trying to sign in with any alternative emails you may have used to create your paid account.

  2. Your payment method failed and your account was downgraded. To check this, navigate to Settings > Billing to confirm your recent payment status and update your payment method or billing details if needed.

Where can I see my monthly API credits?

In the Claude Console. All credits appear under Settings > Billing in your linked Console organization, with their amount and expiry date. Usage is never charged to your Claude plan. Learn more about monthly API credits for Max, Ultra, and Team plans.

Did this answer your question?