Skip to main content

Paid plan billing FAQs

This article covers Pro, Max, and Ultra subscriptions purchased on the web. If you subscribed through Claude for iOS or Claude for Android, your payment is handled by the Apple App Store or Google Play, and you'll manage your payment method and receipts through your app store account. To cancel or manage an app store subscription, see Cancel your Pro, Max, and Ultra subscription.

Where can I find the invoice or receipt for my Pro, Max, or Ultra plan payment?

If you are subscribed to a paid plan (Pro, Max, or Ultra), follow these steps to access your invoices:

  1. Click on your initials or name in the lower left corner and select “Settings” from the menu.

  2. Navigate to Settings > Billing.

  3. Find the Invoices section.

  4. Click the "View" button next to the invoice you want to open.

Additionally, all invoices are automatically emailed to your billing email address. To find previously emailed invoices in your inbox, search by the subject line "Your receipt from Anthropic."

How can I edit the billing details for my existing paid Claude subscription?

  1. Click on your initials or name in the lower left corner and select “Settings” from the menu.

  2. Navigate to Settings > Billing.

  3. Click the "Update" button next to your default payment method.

  4. Enter your new billing details in the payment update form.

  5. Click "Update" to save your changes.

  6. Your updated payment method will be charged the next time your subscription renews.

How can I change or remove the card on my Pro, Max, or Ultra subscription?

To change the card on your Pro, Max, or Ultra subscription:

  1. Navigate to Settings > Billing.

  2. Click the “Update” button next to your default payment method.

  3. Enter your new card details.

  4. Click “Update” to save your changes.

The new card becomes your default payment method and is charged for future renewals. Your previous card stays saved and usually still appears in your list of payment methods in Settings > Billing until you remove it. Depending on your account, a saved card may be charged if your default card is declined, so remove any card you don't want used.

You can also click "Add payment method" there to save another card, or open the three-dot menu (More actions) next to a saved card and choose "Set as default" to make it your default.

To remove a saved card, open the three-dot menu (More actions) next to it, then choose "Remove". Your default payment method can't be removed, so you need to make another card the default first. You also can't remove a card while your subscription or an unpaid invoice is still using it.

A removed card isn't used for future renewals or auto-reload unless you add it back. Some cards you used in the past may not appear in the list but can remain stored with our payment processor. If you need one of those removed, or need to remove your only card, please contact our support team.

How can I use a different name on my invoices?

If you want to use a name other than the one tied to your payment method, check the "Use a different name on invoices" box when adding or updating your payment method in Settings > Billing.

How can I edit a paid invoice?

Once an invoice is paid, there isn't a way to edit the information on the finalized invoice. Additionally, our internal teams cannot reissue paid invoices or modify information on previous invoices.

Can I change the date I'm charged for my Pro, Max, or Ultra subscription?

No, there isn't a direct way to change your subscription billing date. However, you can unsubscribe from your current plan, then resubscribe on your preferred billing date to establish your new monthly billing cycle on a different date. If you have unused limit resets, use them before your plan ends, because we can't guarantee they'll be available when you resubscribe.

What alternate payment methods are available?

For subscriptions purchased on the web, we only accept credit or debit cards. If you subscribed through Claude for iOS or Claude for Android, available payment options are determined by the Apple App Store or Google Play.

I have a paid plan, but my account is showing as free; how can I access my paid account?

If you've paid for a Pro, Max, or Ultra plan but are not seeing this reflected in your account, there are two things you should check:

  1. You've logged in with a different email. We recommend trying to sign in with any alternative emails you may have used to create your paid account.

  2. Your payment method failed and your account was downgraded. To check this, navigate to Settings > Billing to confirm your recent payment status and update your payment method or billing details if needed.

Where can I see my monthly API credits?

In the Claude Console. All credits appear on the Billing page in your linked Console organization, with their amount and expiry date. Usage is never charged to your Claude plan. Learn more about monthly API credits for Max, Ultra, and Team plans.

Did this answer your question?