# I would like to input sensitive data into my chats with Claude. Who can view my conversations?

*This article is about our consumer products (e.g. Claude Free, Pro, Max (and when using Claude Code with those accounts)).*

## How we protect your data when you help improve Claude

When you allow us to use your chats or coding sessions to help improve Claude, we implement several layers of protection for your privacy.

## Privacy protections we provide

- We automatically de-link your data from your user ID (like your email address) before any review.

- Access is limited to a small number of personnel involved in model training.

- We will use tools and processes derived from our work on **[privacy-preserving analysis tools](https://www.anthropic.com/research/clio)** to filter or obfuscate sensitive data. In addition to that, our pioneering research in post-training techniques helps to minimize the amount of personal data included in Claude’s outputs.

- Your data is used solely to make Claude better for everyone - we do not use such personal data to contact people, build profiles about them, to try to sell or market anything to them, or to sell the information itself to any third party.

- You maintain full control and can adjust your **[privacy settings](https://claude.ai/settings/data-privacy-controls)** at any time.

- Your incognito chats are not used to improve Claude, even if you have enabled Model Improvement in your privacy settings. **[Learn more](https://support.claude.com/en/articles/12260368-)** about incognito chats.

**Note:** If our safety classifiers flag your conversations, they may still be used to improve our internal trust and safety models, detect harmful content, enforce our policies, or advance our safety research.

## Be mindful about sensitive information

While we have these protections in place, we also recommend being thoughtful about sharing highly sensitive personal details such as:

- Financial information (SSN, credit card numbers, bank account details)

- Health records or medical information

- Passwords or private login credentials

- Confidential business or personal documents

## Your control over privacy settings

You can adjust your privacy and model improvement settings at any time by following the steps here: **[How do I change my model improvement privacy settings?](https://privacy.claude.com/en/articles/12109829-how-do-i-change-my-model-improvement-privacy-settings)** Learn more about your privacy settings and controls in our **[Privacy Center](https://privacy.claude.com/en/collections/10672568-privacy-settings-controls)**.