Skip to main content

What should I do if I suspect my API key has been compromised?

If you suspect that your API key may be compromised, we recommend revoking the key immediately. You can do so by logging into your Claude Console account, going to the API keys page (platform.claude.com/settings/keys), clicking the menu (i.e. the three horizontal dots) next to the key in question, and selecting "Delete API key."

You can generate a new API key by clicking on the "Create key" button on the same page; make sure to save this key somewhere secure, such as a secrets management system and avoid keeping the key in version control. If you continue to see any suspicious API activity or have other concerns, please contact our Support team.

Did this answer your question?