Skip to main content

How do I change the email address associated with my account?

It's not possible to change the email address associated with your Claude account at this time. When creating an account, please make sure you use an email you'll have long-term access to.

If you need to use Claude with a different email address, do the following:

1. If you have a paid plan (Pro or Max), follow these steps to cancel it

  • Log in to your Claude account.

  • Click on your initials or name in the bottom left corner.

  • Navigate to Settings > Billing.

  • Find the Cancellation section and click "Cancel."

Your cancellation will take effect at the end of your current billing period and you can continue using your paid plan until your billing period ends.

Note: To avoid charges for the next billing period, cancel at least 24 hours before your next billing date.

If you lost access to the email address you used and can't log in to your account, please contact our Support team from an email address you can access and 'cc' the email in question on your response. Confirm that you want to cancel the subscription associated with the copied email address so our team can assist.

2. Unlink your phone number from the account

If you want to use the same phone number to verify your new Claude account, you should also request that we unlink it from the old account when you 'cc' that email address.

3. Delete the old account

After cancelling your previous subscription and unlinking your phone number, you can delete your account by navigating to Settings > Account, clicking "Delete Account," and following the prompts. Please note that deleting your account is permanent and you will no longer have access to saved chats. If you wish to keep your data, we recommend exporting it before deletion by following the steps in How can I export my Claude data?


If you see "Contact support" instead of a "Delete account" button, you'll need to reach out to our Support team to request assistance with deletion.

Did this answer your question?