Skip to main content

Where can I access Claude?

Updated over 3 weeks ago

You can access Claude in the following locations:

  • Albania

  • Algeria

  • Andorra

  • Angola

  • Antigua and Barbuda

  • Argentina

  • Armenia

  • Australia

  • Austria

  • Azerbaijan

  • Bahamas

  • Bahrain

  • Bangladesh

  • Barbados

  • Belgium

  • Belize

  • Benin

  • Bhutan

  • Bolivia

  • Bosnia and Herzegovina

  • Botswana

  • Brazil

  • Brunei

  • Bulgaria

  • Burkina Faso

  • Burundi

  • Cambodia

  • Cameroon

  • Canada

  • Cabo Verde

  • Chad

  • Chile

  • Colombia

  • Comoros

  • Congo (Brazzaville)

  • Costa Rica

  • Croatia

  • Czechia (Czech Republic)

  • Denmark

  • Djibouti

  • Dominica

  • Dominican Republic

  • East Timor

  • Ecuador

  • Egypt

  • El Salvador

  • Equatorial Guinea

  • Estonia

  • Eswatini

  • Fiji

  • Finland

  • France

  • Gabon

  • Gambia

  • Georgia

  • Germany

  • Ghana

  • Greece

  • Grenada

  • Guatemala

  • Guinea

  • Guinea-Bissau

  • Guyana

  • Haiti

  • Herzegovina

  • Honduras

  • Hungary

  • Iceland

  • India

  • Indonesia

  • Iraq

  • Ireland

  • Israel

  • Italy

  • Côte d'Ivoire

  • Jamaica

  • Japan

  • Jordan

  • Kazakhstan

  • Kenya

  • Kiribati

  • Kuwait

  • Kyrgyzstan

  • Laos

  • Latvia

  • Lebanon

  • Lesotho

  • Liberia

  • Liechtenstein

  • Lithuania

  • Luxembourg

  • Madagascar

  • Malawi

  • Malaysia

  • Maldives

  • Malta

  • Mariana Islands

  • Marshall Islands

  • Mauritania

  • Mauritius

  • Mexico

  • Micronesia

  • Moldova

  • Monaco

  • Mongolia

  • Montenegro

  • Morocco

  • Mozambique

  • Namibia

  • Nauru

  • Nepal

  • Netherlands

  • New Zealand

  • Niger

  • Nigeria

  • North Macedonia

  • Norway

  • Oman

  • Pakistan

  • Palau

  • Palestine

  • Panama

  • Papua New Guinea

  • Paraguay

  • Peru

  • Philippines

  • Poland

  • Portugal

  • Qatar

  • Republic of Cyprus

  • Romania

  • Rwanda

  • Saint Kitts and Nevis

  • Saint Lucia

  • Saint Vincent and the Grenadines

  • Samoa

  • San Marino

  • São Tomé and Príncipe

  • Saudi Arabia

  • Senegal

  • Serbia

  • Seychelles

  • Sierra Leone

  • Singapore

  • Slovakia

  • Slovenia

  • Solomon Islands

  • South Africa

  • South Korea

  • Spain

  • Sri Lanka

  • Suriname

  • Sweden

  • Switzerland

  • Taiwan

  • Tajikistan

  • Tanzania

  • Thailand

  • Togo

  • Tonga

  • Trinidad and Tobago

  • Tunisia

  • Türkiye (Turkey)

  • Turkmenistan

  • Tuvalu

  • Uganda

  • Ukraine

  • United Arab Emirates

  • United Kingdom

  • United States

  • Uruguay

  • Uzbekistan

  • Vanuatu

  • Vatican City

  • Vietnam

  • Zambia

  • Zimbabwe

Did this answer your question?