# Claude is providing incorrect or misleading responses. What’s going on?

In an attempt to be a helpful assistant, Claude can occasionally produce responses that are incorrect or misleading.

This is known as "hallucinating" information, and it’s a byproduct of some of the current limitations of frontier Generative AI models, like Claude. For example, in some subject areas, Claude might not have been trained on the most-up-to-date information and may get confused when prompted about current events. Another example is that Claude can display quotes that may look authoritative or sound convincing, but are not grounded in fact. In other words, Claude can write things that might look correct but are very mistaken.

Users should not rely on Claude as a singular source of truth and should carefully scrutinize any high-stakes advice given by Claude.

When working with web search results, users should review Claude's cited sources. Original websites may contain important context or details not included in Claude's synthesis. Additionally, the quality of Claude's responses depends on the underlying sources it references, so checking original content helps you identify any information that might be misinterpreted without the full context.

You can use the thumbs down button to let us know if a particular response was unhelpful, or write to us at <feedback@anthropic.com> with your thoughts or suggestions.

To learn more about how Anthropic’s technology works and our research on developing safer, steerable, and more reliable models, we recommend visiting: <https://www.anthropic.com/research>