# How large is the context window on paid Claude plans?

This article explains how large the context window is on paid Claude plans (Pro, Max, Ultra, Team, Enterprise) when you chat with Claude, or use Claude Code or Claude Cowork.

## Chatting with Claude

| **Model**         | **Context window** |
| ----------------- | ------------------ |
| Claude Fable 5.2  | 1M tokens          |
| Claude Fable 5.1  | 1M tokens          |
| Claude Fable 5    | 500K tokens        |
| Claude Opus 5.5   | 1M tokens          |
| Claude Opus 5     | 1M tokens          |
| Claude Opus 4.8   | 500K tokens        |
| Claude Opus 4.7   | 500K tokens        |
| Claude Opus 4.6   | 500K tokens        |
| Claude Sonnet 5.5 | 1M tokens          |
| Claude Sonnet 5   | 1M tokens          |
| Claude Sonnet 4.6 | 500K tokens        |
| Claude Haiku 5.5  | 1M tokens          |

Outside of these models, Claude’s context window size is 200K, meaning it can ingest 200K+ tokens (about 500 pages of text or more) when using a paid Claude plan to chat with Claude.

## Claude Code

| **Model**         | **Context window**                                                                                                                                                                       |
| ----------------- | ---------------------------------------------------------------------------------------------------------------------------------------------------------------------------------------- |
| Claude Fable 5.2  | 1M tokens                                                                                                                                                                                |
| Claude Fable 5.1  | 1M tokens                                                                                                                                                                                |
| Claude Fable 5    | 1M tokens                                                                                                                                                                                |
| Claude Opus 5.5   | 1M tokens                                                                                                                                                                                |
| Claude Opus 5     | 1M tokens                                                                                                                                                                                |
| Claude Opus 4.8   | 1M tokens                                                                                                                                                                                |
| Claude Opus 4.7   | 1M tokens                                                                                                                                                                                |
| Claude Opus 4.6   | 1M tokens<br>**Note:** 1M context window available by selecting `claude-opus-4-6[1m]` with `/model`; on Pro, usage credits must be enabled to access                                     |
| Claude Sonnet 5.5 | 1M tokens                                                                                                                                                                                |
| Claude Sonnet 5   | 1M tokens                                                                                                                                                                                |
| Claude Sonnet 4.6 | 1M tokens<br>**Note:** 1M context window available by selecting `claude-sonnet-4-6[1m]` with `/model`; usage credits must be enabled to access (except for usage-based Enterprise plans) |
| Claude Haiku 5.5  | 1M tokens                                                                                                                                                                                |

## Claude Cowork

| **Model**         | **Context window**                                                                     |
| ----------------- | -------------------------------------------------------------------------------------- |
| Claude Fable 5.2  | 1M tokens                                                                              |
| Claude Fable 5.1  | 1M tokens                                                                              |
| Claude Fable 5    | 1M tokens                                                                              |
| Claude Opus 5.5   | 1M tokens                                                                              |
| Claude Opus 5     | 1M tokens                                                                              |
| Claude Opus 4.8   | 1M tokens                                                                              |
| Claude Opus 4.7   | 1M tokens                                                                              |
| Claude Opus 4.6   | 200K tokens                                                                            |
| Claude Sonnet 5.5 | 1M tokens                                                                              |
| Claude Sonnet 5   | 1M tokens<br>**Note:** Sonnet 5 automatically compacts the conversation at 500K tokens |
| Claude Sonnet 4.6 | 200K tokens                                                                            |
| Claude Haiku 5.5  | 500K tokens                                                                            |
| Haiku 4.5         | 200K tokens                                                                            |

## Automatic context management

For users on paid plans with code execution enabled, Claude automatically manages your conversation context. When your conversation approaches the context window limit, Claude summarizes earlier messages to make room for new content. This allows conversations to continue indefinitely in most cases. Longer conversations that trigger automatic context management use more of your usage limit.

Your full chat history is preserved so Claude can reference it, even after earlier portions have been summarized. You may occasionally notice Claude "organizing its thoughts" during long conversations—this is the automatic context management at work.

**Note:** Code execution must be enabled for automatic context management to work. In rare edge cases (such as very large first messages or system errors), you may still encounter context window limits.

## Maximize your context window

While context is managed automatically for most conversations, you can still optimize how you use your available context space:

- **Utilize projects effectively:** Projects use retrieval-augmented generation (RAG), which allows Claude to work with larger amounts of information by only loading relevant content into the context window.

- **Keep project instructions concise:** Claude performs best when you use project instructions for general context around your project, key guidelines, and Claude's role.

- **Manage tools and connectors:** These features are token-intensive, so being mindful of how many you have active helps maximize your available context.