Skip to main content

Change the model, effort, and thinking settings

The model menu next to the send button controls three settings: which Claude model you're chatting with, how much effort it puts into each response, and whether it uses thinking. This article explains how to change each one and when to use them.

Change the model

  1. Start chatting with Claude or open an existing chat.

  2. The selected model and effort level appear next to the send button.

  3. To change the model, click on the model name and choose which Claude model you'd like to chat with instead.

  4. Click "More models" to view additional options.

If you're on an Enterprise plan and a model or effort level you expect is missing, your administrator may have turned it off for your role. If every new chat starts on the same model and effort level, your administrator may have configured it this way. You can still change both within a chat.

Note: You can change the model, effort level, or thinking setting at any point in a conversation. Changes apply starting with Claude's next response.

Change the model on iPhone

Tap the model name in the message box. If you don't see it, tap the message box first. Then tap the model you want, or tap "More models" for others.

To change effort, tap "Effort" in the same list, then choose a level. Some models don't have effort levels.


Choose an effort level

The effort level controls how much thinking Claude applies to a response. Higher effort means more thorough responses, but they take longer and use more tokens, so you'll reach your usage limits faster.

The effort selector is available for Claude Fable 5.2, Haiku 5.5, Sonnet 5.5, Opus 5.5, Fable 5.1, Opus 5, Sonnet 5, Fable 5, Opus 4.7, Opus 4.6, and Sonnet 4.6.

To change the effort level:

  1. Click the model name next to the send button.

  2. Click "Effort."

  3. Choose a level.

Each model has a recommended effort level, marked as "Default" in the menu:

  • Low and Medium work well for routine tasks and stretch your usage further.

  • High offers the best overall balance of quality and speed.

  • Extra high (xhigh) is designed for long-running coding and agentic tasks, offering deeper reasoning than high without the full token cost of max. Available on Opus 4.7 and newer models.

  • Max is the most thorough option, best for tasks requiring the deepest possible reasoning and most thorough analysis.


Use thinking

Thinking lets Claude spend more time breaking down problems, planning solutions, and exploring different approaches before responding.

Thinking and effort are separate settings, and you can use any combination of the two. The effort level controls how thorough Claude is with every response. The thinking toggle controls whether Claude works through its reasoning in an expandable section before responding.

Thinking cannot be turned off in Claude when using Claude Fable 5.2, Claude Haiku 5.5, Claude Sonnet 5.5, Claude Opus 5.5, Claude Fable 5.1, or Claude Opus 5.

On Fable 5.2, Opus 5.5 and Fable 5.1, thinking is always on at every effort level, including on the Claude API. On the Claude API, these models return an error for requests that set thinking to disabled or set a manual thinking budget (budget_tokens). Use adaptive thinking and set the effort level instead.

For Haiku 5.5 and Opus 5 on the Claude API, thinking can be turned off at effort levels high and below, but attempting to disable thinking at xhigh or max effort returns an error. If you run Sonnet 5.5 on the Claude API with thinking turned off, use the new between_tools setting to turn upfront thinking off. With between_tools, thinking only happens between tool calls, and total response time is the same or faster. Sonnet 5.5 returns an error for requests that set thinking to disabled, so make this change before you switch models.

Turn thinking on or off

For models with effort levels:

  1. Click the model name next to the send button.

  2. Mouse over "Effort."

  3. Switch the "Thinking" (or “Extended”) toggle on or off.

The thinking toggle doesn’t appear for models where thinking is always on. To make Claude think less on these models, choose a lower effort level.

For other models:

  1. Click the model name next to the send button.

  2. Switch the "Extended" toggle on or off.

View Claude's thought process

When thinking is enabled, you'll see:

  • A "Thinking" indicator with a timer showing how long Claude has been processing.

  • An expandable "Thinking" section above Claude's response.

Click the "Thinking" section to view Claude's thought process summary and problem-solving approach. Reviewing it can be valuable for verifying how Claude arrived at its conclusion.

Incomplete thought processes

Occasionally, you may notice that Claude's thinking stops before it's complete, with a message stating that the rest of Claude's thought process is not available.

This happens when Claude's thinking involves information our safety systems have identified as potentially posing an elevated risk of harm or misuse per our Usage Policy.

If the incomplete thought process affects Claude's ability to help with your request, you can try reframing your prompt to help Claude approach the problem from a different angle.

Choose the right settings for your task

For everyday tasks, the defaults work well. Simple questions, basic information requests, and general writing don't need extra effort or thinking, and lower effort stretches your usage further.

For complex tasks, raise the effort level, turn on thinking, or both. These settings help most with:

  • Mathematical calculations and proofs

  • Competition-level coding challenges

  • Comprehensive project planning

  • Detailed document analysis

  • Multi-step technical problems

For complex coding and agentic tasks on Opus 4.7 or newer, try Extra high (xhigh) first. For the most difficult, correctness-critical work, choose Max effort and expect longer response times.

Whichever settings you choose, be specific about your problem or question. Clear prompts help Claude use its effort and thinking time effectively.

Did this answer your question?