Skip to main content

Customizing your appearance settings

How to switch between light and dark mode

  1. Log in to your account and click your initials or name in the lower left corner.

  2. Navigate to Settings > Appearance (or Settings > General in the older Settings layout).

  3. Next to Theme, select System, Light, or Dark.

How to change your font

  1. In Settings > Appearance (or Settings > General in the older Settings layout), find Interface font.

  2. Select from Default, Anthropic Sans, System, OpenDyslexic, and Atkinson Hyperlegible Next. To choose whether Claude's responses use the same font, set Response font to Match interface or Anthropic Serif.

In the refreshed look on Claude for iOS, open the side menu, tap the gear (or your initials or photo) to open Settings, then tap “Appearance.” Tap “Response font” and choose “Anthropic Sans” or “Anthropic Serif.” If you don't see Appearance, “Response font” is on the main Settings list.

Can I disable the sidebar?

It's not currently possible to completely disable the sidebar. You can click the button at the top left of the sidebar to open or close it.

Did this answer your question?