As per industry standard, Anthropic uses a variety of robots to gather data from the public web for model development, to search the web, and to retrieve web content at users’ direction. Anthropic uses different robots to enable website owner transparency and choice. Below is information on the three robots that Anthropic uses and how to set your site preferences to enable those you want to access your content and limit those you don’t.
Bot | Use | What happens when you disable it |
ClaudeBot | ClaudeBot helps enhance the utility and safety of our generative AI models by collecting web content that could potentially contribute to their training. | When a site restricts ClaudeBot access, it signals that the site's future materials should be excluded from our AI model training datasets. |
Claude-User | Claude-User supports Claude AI users. When individuals ask questions to Claude, it may access websites using a Claude-User agent. | Claude-User allows site owners to control which sites can be accessed through these user-initiated requests. Disabling Claude-User on your site prevents our system from retrieving your content in response to a user query, which may reduce your site's visibility for user-directed web search. |
Claude-SearchBot | Claude-SearchBot navigates the web to improve search result quality for users. It analyzes online content specifically to enhance the relevance and accuracy of search responses. | Disabling Claude-SearchBot on your site prevents our system from indexing your content for search optimization, which may reduce your site's visibility and accuracy in user search results. |
As part of our mission to build safe and reliable frontier systems and advance the field of responsible AI development, we’re sharing the principles by which we collect data as well as instructions on how to opt out of our crawling going forward:
Our collection of data should be transparent. Anthropic uses the Bots described above to access web content.
Our crawling should not be intrusive or disruptive. We aim for minimal disruption by being thoughtful about how quickly we crawl the same domains and respecting Crawl-delay where appropriate.
Anthropic’s Bots respect “do not crawl” signals by honoring industry standard directives in robots.txt.
Anthropic’s Bots respect anti-circumvention technologies (e.g., we will not attempt to bypass CAPTCHAs for the sites we crawl.)
To limit crawling activity, we support the non-standard Crawl-delay extension to robots.txt. An example of this might be:
User-agent: ClaudeBot
Crawl-delay: 1
To block a Bot from your entire website, add this to the robots.txt file in your top-level directory. Please do this for every subdomain that you wish to opt out from. An example of this is:
User-agent: ClaudeBot
Disallow: /
Opting out of being crawled by Anthropic Bots requires modifying the robots.txt file in the manner above. Alternate methods like blocking IP address(es) from which Anthropic Bots operates may not work correctly or persistently guarantee an opt-out, as doing so impedes our ability to read your robots.txt file. If a crawler has a source IP address on this list, it indicates that the crawler is coming from Anthropic.
You can learn more about our data handling practices and commitments at our Help Center. If you have further questions, or believe that our Bots may be malfunctioning, please reach out to [email protected]. Please reach out from an email that includes the domain you are contacting us about, as it is otherwise difficult to verify reports.
You can be notified of substantial changes to this article by clicking here and completing the form: