Skip to main content

How do I pay for my Claude API usage?

This article explains how billing works for the Claude API, the playground, and Claude Code when you use them through a Claude Console account. Most organizations pay with prepaid usage credits. Organizations with an invoicing arrangement are billed monthly instead.

Prepaid usage credits

Claude API and playground usage is billed through prepaid usage credits. Buy credits before you use the API, and they're applied to your usage according to our current pricing. Purchased credits cover API access, playground usage, and Claude Code.

You're billed only for successful API calls and completed tasks. Failed requests aren't charged.

Note: If your client disconnects or times out in the middle of a request that was on track to succeed, that request is still charged.

If you run out of credits, you can no longer call the API or use the playground until you add more.

Monthly API credits for Max, Ultra, and Team plans

Claude Max, Ultra, and Team plans include monthly credits for the Claude API. To claim your credits, you link a Claude Console organization to your plan. For usage they cover, your monthly credits are spent before any credits you’ve purchased, and unused credits expire at the end of each billing cycle. Monthly API credits can’t be used in Claude Code or the Claude apps, including for extra usage. They also can’t pay for Claude usage in third-party apps that’s billed through linked billing.

If your organization is invoiced through Anthropic sales, usage beyond the credits is billed as usual. Learn more about monthly API credits for Max, Ultra, and Team plans.

Buy credits

  1. Log in to the Console with an Admin or Billing role.

  2. Go to the Billing page (platform.claude.com/spending/billing).

  3. Click "Buy credits."

  4. Enter the amount of credits you want to purchase and confirm.

Purchased credits are available immediately. Your organization's available credit balance and credit usage are shown on the same Billing page.

Set up auto-reload

Auto-reload purchases additional credits automatically when your balance falls below a threshold you set.

  1. Go to the Billing page.

  2. In the Credit balance section, click “Set up auto-reload.” If auto-reload is already on, the button reads “Manage auto-reload.”

  3. In When credit balance reaches, enter the balance that triggers a purchase.

  4. In Bring credit balance back up to, enter the balance to reload to.

  5. Click “Turn on,” or “Update” if you’re changing existing settings.

Note: If your balance is already at or below the minimum you set, the button reads “Turn on and purchase” or “Update and purchase,” and you’re charged right away to bring your balance up to the target, plus applicable taxes.

To turn off auto-reload, click “Manage auto-reload,” then “Turn off,” and confirm by clicking “Turn off” again.

Credit expiration and refunds

Purchased credits are subject to our Credit Terms. Credits expire one year from the purchase date, and the expiration date can't be extended. Expired credits appear in your Invoice history on the Billing page. All credit purchases are non-refundable.

Learn more about how credit usage relates to rate limits in the Claude API docs.

Monthly invoicing

Some organizations are billed monthly in arrears instead of buying credits upfront. This applies to Console organizations with an invoicing arrangement set up through our Sales team.

On monthly invoicing, we aggregate your usage across API calls, Console usage, and any other services associated with your account, and bill it at our standard pay-as-you-go pricing. At the end of each calendar month, you'll receive an invoice from Stripe. Enter your payment details in Stripe to pay it.

You can view charges for the current billing period on the Billing page (platform.claude.com/spending/billing) in the Claude Console.

If you need custom rate limits, monthly invoicing, or hands-on support, contact our Sales team.

Update your Console payment method

  1. Log in to the Console with an Admin or Billing role.

  2. Go to the Billing page (platform.claude.com/spending/billing).

  3. Click the pencil icon next to your current payment method.

  4. Enter your new card details in the Update payment method modal, then click "Update."

Did this answer your question?