Skip to main content

Can I have a Claude account and a Console account?

Yes. You can have a Claude account (free, Pro, Max, Team, or Enterprise) and a Console account (to access the Claude API) with the same email address. These two accounts will operate independently.

Claude Max and Team plans include monthly credits for the Claude API. To claim your credits, you link a Claude Console organization to your plan. Learn more about monthly API credits for Max and Team plans.

Tip: Sign in to the Claude Console with the same email you use for your Claude account.

Did this answer your question?