Skip to main content

How to get support

This guide explains how to get support for your Claude or Console account. Different support options are available depending on your plan. Support is provided in writing through the support messenger and email. We don't offer phone support.

Pro, Max, and Ultra plans, Team and Enterprise plan owners, and Console Admins

You have full access to:

  • All help documentation

  • Fin, our AI support bot

  • Further assistance from our Product Support team

While we don't offer phone or live chat support, our Product Support team will gladly assist you through our support messenger.

Note for Enterprise admins: Primary Owners and Owners can configure which members of their organization reach human support by designating support contacts. By default, Admins and Owners keep human support access. For configuration details, see Designate support contacts for human support.

Seeking support for Claude

  1. Log in to your Claude account.

  2. Click your initials or name in the lower left corner, select "Help," and then select "Get help."

  3. In the support messenger:

    • Search help resources

    • Chat with Fin, our AI support bot

  4. Click “Send us a message” to start chatting with Fin.

  5. Click "Accept," then select your issue from the available options.

  6. Depending on the selected issue, provide additional details when prompted.

  7. If your issue requires additional investigation or input from our Product Support team, Fin will pass your inquiry along. The team's reply appears in this same conversation. You'll see it in the messenger and receive a copy by email at the address on your Claude account, so you don't need to keep this window open.

Seeking support for the Claude API or Console

  1. Log in to your Console account.

  2. Click your initials or name in the lower left corner of the Console and select “Get help” from the menu.

  3. This will open a support messenger in the lower right corner of the Console.

  4. In the support messenger:

    • Search help resources

    • Chat with Fin, our AI support bot

  5. Click “Send us a message” to start chatting with Fin.

  6. Click "Accept," then select your issue from the available options.

  7. Depending on the selected issue, provide additional details when prompted.

  8. If your issue requires additional investigation or input from our Product Support team, Fin will pass your inquiry along. The team's reply appears in this same conversation. You'll see it in the messenger and receive a copy by email at the address on your Claude account, so you don't need to keep this window open.

Seeking support for any account type from the Help Center

Users who are logged in to their Claude or Console accounts will be able to click the icon in the lower right corner of any Help Center page to open the support messenger and start chatting with Fin.

What happens after you message us

Support is asynchronous. After your request reaches our team, a specialist investigates and replies in the same conversation. Response times vary by plan and by the severity of the issue.

Chat and email are the same conversation

  • Every reply we send appears in the support messenger and is emailed to the address on your Claude account (the account you were signed in with when you started the conversation).

  • Replying to that email continues the same conversation. You don't need to return to the chat, and you can close the chat window at any time without missing our reply.

  • Keep one conversation per issue. Opening a second request for the same problem creates a duplicate that has to be re-triaged, which usually slows the answer down. If you haven't heard back, reply in your existing conversation instead.

Keep colleagues in the loop

  • A conversation started in the messenger includes only you. To bring in a colleague, such as the affected user or your IT admin, reply to the conversation from the email thread and cc them. Their replies join the same conversation.

  • If you're reporting an issue on behalf of someone else, include their work email address, any error messages or screenshots, and when the issue started in your first message. This avoids an extra round of questions.

  • Enterprise organizations can also designate support contacts.

Team and Enterprise plan non-owners, and Console non-Admins

You’ll chat with Fin, an AI support agent, to help answer your questions.

On Team and Enterprise plans, for help with access, seats, or features your organization manages, such as turning on a feature or adding a seat, contact your organization first. Settings > Account usually shows whom to ask: your organization's internal help contact if your Owners have named one, otherwise your Primary Owner.

Team plans and Console organizations

Human specialist support is not directly available for your account seat type. If Fin can't find a resolution and you need to escalate to our human team of specialists, your account's Primary Owner, Owner, or Console Admin can reach out on your behalf.

Enterprise plans

Primary Owners and Owners can designate support contacts: members who can reach human support without holding an Owner role. If you're a designated support contact, you'll have the option to wait for a human when chatting with Fin. Otherwise, Fin will handle your conversation, and if escalation is needed, your account's Primary Owner, Owner, or a designated support contact can reach out on your behalf.

For configuration details, see Designate support contacts for human support.

Free Claude users

Free Claude users have access to:

  • All help documentation

  • Fin, our AI support bot

  • Account deletion support in cases where self-serve is unavailable

To get support:

  1. Log in to your Claude.ai account.

  2. Click your initials or name in the lower left corner.

  3. Select "Help," then select "Get help."

  4. Use the support messenger to:

    • Search help resources.

    • Chat with Fin, our AI support bot.

Unable to log in?

If you can't access your account, we can still help with:

  1. Account deletion

  2. Data exports

  3. Subscription support

To request assistance:

  1. Click the message icon in the lower right corner of the Help Center.

  2. Start a conversation.

  3. Select "I can't login."

About subscription support

If you're a paid subscriber having trouble accessing your account, our team can:

  • Help locate login information

  • Process subscription cancellations

  • Check refund eligibility

Note: In order to assist with these tasks, we will need to validate details about your account and the payment method used.

Designated point of contact for users in the EU

Users in the EU can find instructions on how to find the single point of contact for users in the EU under the DSA here: Designated point of contact for users in the EU.

Report compliance concerns - UK and Australian users

  • Users in the UK can find instructions to report non-compliance with UK OSA duties here: Report a concern. This includes reporting related to illegal content safety duties, content reporting obligations, freedom of expression and privacy, or the use of proactive technology by Anthropic in breach of Anthropic’s Terms of Service.

  • Users in Australia can find instructions to report non-compliance with the DIS Standard and information about the role and functions of the eSafety Commissioner here: Report a Concern: Australian DIS Standard compliance.


Frequently asked questions

Do you offer phone or video support?

No. Support is provided in writing through the messenger and email. Enterprise customers who need a live working session can arrange one through their Anthropic account team.


Can I close the chat window while I wait?

Yes. Replies are delivered to the messenger and to your account email, so you won't miss one.

Which email address will you use to reply?

The email address on the Claude account you were signed in with when you started the conversation.
​

I haven't heard back. Should I open another request?

No. Reply in your existing conversation, in the messenger or by email, and it moves back into the queue with its history intact.
​

I have a business-critical outage. Is there a faster path?

Organization owners and admins on qualifying Enterprise plans have prioritized options in the messenger. Platform status is always available on our status page.

Does chatting with Fin impact Claude usage or spend limits?

No. Chatting with Fin will not impact Claude usage or spend limits.

Did this answer your question?