Skip to main content

CSAM Detection and Reporting

Anthropic strictly prohibits Child Sexual Abuse Material (CSAM) on our services. We are committed to combatting CSAM distribution across our products and will report flagged media and related information to the National Center for Missing and Exploited Children (NCMEC).

As just one example of how we are combatting CSAM distribution: on our first-party services, we use a hash-matching tool to detect and report known CSAM that is included in a user or organization’s inputs. This tool provides access to NCMEC’s database of known CSAM hash values. When an image is sent in an input to our services, we will calculate a perceptual hash of the image. This hash will be automatically compared against the database. In the case of a match, we will notify and provide NCMEC information about the input and the related Account.

As part of Anthropic’s safety process, we will also send a notice to the user or organization any time we report CSAM to NCMEC. If you receive a notification from us about CSAM detection and believe we’ve made an error, please email [email protected].

Did this answer your question?