Skip to main content

Law Enforcement Requests

Anthropic PBC discloses account records solely in accordance with our Terms of Service and applicable law. For more information about Anthropic’s policies for handling governmental requests for user information, see here. If you are a law enforcement agent who is authorized to gather evidence in connection with an official investigation, you may request records from Anthropic by emailing [email protected].

Please include the following information with your request:

  • Law Enforcement Agency Country

  • City

  • State/Province

  • Zip/Postal Code

  • Law Enforcement Address

  • Name of Court/Policy Department/Authority/Agency

  • Name of Contact Person Handling this Matter (Detective, Investigator, etc.)

  • Official Law Enforcement Agency Request Email Address

  • Contact Person’s Phone Number

  • Description of legal Inquiry

  • Matter Type of legal Inquiry

  • Attach Any Relevant Documentation (e.g., Subpoena, Warrant)

  • NCMEC Report Identifier (If Applicable)

Did this answer your question?