# What is the External Researcher Access Program?

Our External Researcher Access Program is specifically designed to support and lower the barrier to entry for researchers working on AI safety and alignment topics that we consider high priority by providing free API credits.

If you are an alignment researcher and are interested in receiving free API credits for AI safety and alignment research purposes, you might qualify for our External Researcher Access Program.

Please complete the following application form with details about your team and research topic:

**[Application Form - Anthropic's External Researcher Access Program](https://forms.gle/pZYC8f6qYqSKvRWn9)**

**Note:** In special cases, we support API access to certain retired models (models that are no longer generally available). Users may request access via [this form](https://docs.google.com/forms/d/1O2Om9t4CQoLKHQew7XguQYKrPGS8-sCmK42KNXcwn3k/edit). This is separate from our External Researcher Access Program. Standard API pricing applies.

## About this Program

**Note:** You can access the Claude model family immediately via API by simply creating a [Claude Console](https://platform.claude.com/dashboard) account – you do not need to contact us first.

1. This program provides **free API credits** for our **standard model suite** to researchers working on AI safety and alignment topics we consider high priority.

2. Note that these credits are for **API use** and *do not* apply to the Claude web app.

3. This program does *not* provide access to **non-standard or nonpublic models.**

4. **Applicants through this program do *not* receive exemption from our [Usage Policy](https://www.anthropic.com/legal/aup).** Our Trust & Safety team will follow our standard enforcement procedures and take action whenever an organization’s prompt activity hits our violation rate thresholds.

## About our Process

1. **We evaluate submissions on the first Monday of each month**. This schedule helps us manage the program sustainably. Please note that if this timeline poses a significant obstacle for the applicant, it does not block them from simply purchasing API credits in the interim.

2. If successful, we will apply $1000 in API credits to the account. For rare special cases, we may approve a higher quantity of credit.

3. **Please note that given the substantial number of applications we receive (sometimes thousands in a single week), we regret that we cannot provide individual responses to unapproved submissions.** In addition, we reserve the right to reject submissions for any reason and will not be able to provide explanations for each individual applicant. However, we appreciate the time and effort put into each submission and will carefully review all entries. Thank you for your understanding.

If you are having an issue that requires a response urgently (e.g., you’ve suddenly run out of your credits before a major conference), please email <researcheraccess@anthropic.com>. However, please note that we will not be able to respond if your question is already addressed by the following FAQ.

---

## FAQ

### I would like access to non-standard or nonpublic models for my research. Is this possible?

We understand the potential value this could bring to your work, however, to balance supporting valuable research with maintaining the safety and integrity of our systems, we currently have the following policy in place:

- To maintain the sustainability of this free, high-volume program, we are unable to extend access to any nonpublic or experimental models through this External Researcher Access program. This non-standard or nonpublic model access is reserved for a very limited number of pre-deployment testing partnerships, which are not part of this program.

- We do not currently provide finetuning access via an API at this time. Finetuning access to Claude models is in preview mode via [AWS Bedrock](https://aws.amazon.com/about-aws/whats-new/2024/07/fine-tuning-anthropics-claude-3-haiku-bedrock-preview/) and not covered via this program.

- We continually evaluate our offerings and may consider expanding access to additional models in the future.

### I run a research program with many researchers and collaborators. What's the best way for us to apply for free API credits via this program?

For research programs with multiple researchers and collaborators, we recommend setting up a single account to represent your entire program, and submit an application through our application form: [Application Form - Anthropic's External Researcher Access Program](https://forms.gle/pZYC8f6qYqSKvRWn9)

If approved, we'll allocate credits to a single Claude Console organization ID, which you can then flexibly distribute among your researchers. This enables you to easily add or remove collaborators as needed, monitor usage across your team, and ensure compliance with our policies.

If your program's needs change significantly over time, please submit an updated application to discuss potential adjustments to your allocation.

### I am performing red-teaming or jailbreaking research. Is there a way to make sure our account does not get flagged for potentially breaking your [Usage Policy](https://www.anthropic.com/legal/aup) while our researchers are purposefully red-teaming?

We appreciate your interest in conducting red-teaming or jailbreaking research, as it plays a crucial role in improving AI safety. However, to maintain the sustainability of our External Researcher Access Program, participants *are not exempt* from our [Usage Policy](https://www.anthropic.com/legal/aup). Our Trust & Safety team will follow our standard enforcement procedures and take action whenever an organization’s prompt activity hits our violation rate thresholds.

However, to balance supporting valuable research with maintaining the safety and integrity of our systems, we have created two alternative opportunities:

1. **Close collaborators of Anthropic employees**: If you are already collaborating closely with an Anthropic employee on your research and require an exemption to our Usage Policy, please inform your Anthropic collaborator about your needs. They can initiate our internal approval process, and, *if approved via this process*, your account will be appropriately labeled.

2. **Model Safety Bug Bounty Program**: For researchers focusing specifically on jailbreaking, we encourage you to apply to our Model Safety Bug Bounty Program. This program is designed to support and reward research in this area.

### Does your Researcher Access Program provide free API credits for other areas of research?

Our Researcher Access Program is specifically designed to support and lower the barrier to entry for researchers working on AI safety and alignment topics that we consider high priority. To maintain the sustainability of this free, high-volume program, we are currently focusing our resources on these specific areas.

While we're unable to extend free API credits to other fields of research at this time, we want to emphasize that this doesn't prevent you from accessing our API for your research purposes. We welcome researchers from all disciplines to purchase API credits and conduct their studies using our platform. We value the diverse range of research being conducted with our API and are always excited to hear about the innovative ways it's being used across various fields.

### I am a researcher based in a country where Claude is currently unavailable. Can I access your API through this program?

We greatly appreciate your interest in using Claude for your research. However, we are unable to provide API access in countries where Claude is not yet officially available.

We understand this may be disappointing. In the meantime, we encourage you to stay informed about Claude's availability updates through our news updates.

### I have contacted you about free API credits through your Researcher Access Program and have not heard back about my application. Who should I contact?

Thank you for your interest in our Researcher Access Program and for taking the time to submit an application. We appreciate your patience. Here's what you need to know about our application process:

1. **High volume of applications:** We receive thousands of applications each month. To maintain the sustainability of this free, high-volume program, we are unable to provide individual responses to all applicants.

2. **Monthly evaluation schedule:** We evaluate submissions on the 1st Monday of each month. This schedule helps us manage the program sustainably and ensure fair consideration for all applicants.

3. **Other options:** If our monthly evaluation schedule poses a significant obstacle for your research timeline, please note that you're welcome to purchase API credits in the interim to begin your work immediately.

4. **Approval notifications:**

  1. If your application is approved, you will be notified promptly after the monthly evaluation.

  2. If you haven't heard back from us, it means that your application has not been approved.

5. **Reapplication:** Please note that this program was substantially revised in **July 2024**. If you contacted us before that time, or if significant time has passed since your initial application, you're welcome to submit a new application through the new application form with any updated information about your research: [Application Form - Anthropic's External Researcher Access Program](https://forms.gle/pZYC8f6qYqSKvRWn9).

​Thank you for your understanding. We're committed to supporting the AI research community to the best of our ability while maintaining a sustainable process.