Skip to main content

Terms of Service Updates

At Anthropic, we review our policies and terms to ensure we’re providing the highest level of protection and clarity for our users. This support article covers the changes to our Consumer Terms of Service that take effect April 15, 2024.

We encourage you to read our updated Terms of Service in full, but here is a summary of key changes:

  • Enhanced clarity. With some help from Claude, we reorganized and simplified our Terms of Service to make them easier to understand.

  • “Provider” definition. We updated the definition of “Providers” to include our affiliates, licensors, distributors, and service providers. We also clarified that our Providers are intended third-party beneficiaries of specified disclaimers and limitations of liability.

  • Software updates. We clarified our terms about software updates, including that we may offer automatic updates to our software to ensure our users have access to the latest version.

  • Open Source. We have also clarified that our software may include open source software and describe how open source license terms interact with our Consumer Terms of Service.

Did this answer your question?