# API Safeguards Tools

Whether you are just starting the process of setting up safeguards for your API deployment of Claude, or your deployment is already running, here are some strategies to consider when building your own AI safety program. These suggestions are designed to help you comply with our **[Terms of Service](https://www.anthropic.com/legal/commercial-terms)** and **[Usage Policy](https://www.anthropic.com/legal/aup)**, which prohibit certain uses of Claude. Failure to comply with the **[Terms](https://www.anthropic.com/legal/commercial-terms)** and **[Usage Policy](https://www.anthropic.com/legal/aup)** may result in suspension or termination of your access to the services.

**Basic Safeguards**

- Store IDs linked with each API call, so if you need to pinpoint specific violative content you have the ability to find it in your systems.

- Consider assigning IDs to users, which can help you track specific individuals who are violating Anthropic’s AUP, allowing for more targeted action in cases of misuse.

  - The choice to **[pass IDs to Anthropic through the API](https://docs.anthropic.com/claude/reference/messages_post#:~:text=models%20for%20details.-,metadata,object,-An%20object%20describing)** is up to you. But, if provided, we can more precisely pinpoint violations. To help protect end-users' privacy, any IDs passed should be cryptographically hashed.

- Consider requiring customer to sign-up for an account on your platform before utilizing Claude

- Ensure your customers understand permitted uses

- Warn, throttle, or suspend users who repeatedly violate Anthropic’s **[Terms of Service](https://www.anthropic.com/legal/commercial-terms)** and **[Usage Policy](https://www.anthropic.com/legal/aup)**

**Intermediate Safeguards**

- Create customization frameworks that restrict end-user interactions with Claude to a limited set of prompts or only allow Claude to review a specific knowledge corpus that you already have, which will decrease the ability of users to engage in violative behavior.

- Anthropic runs real-time safeguards on API inputs and outputs by default. There is no additional opt-in filter to enable. You can add your own moderation layer in your application; see the moderation guidance in the developer docs.

- *For Bedrock Customers:*

  - Activate your private S3 bucket in order to store prompts and completions for your own evaluation

**Advanced Safeguards**

- **[Use Claude for your content moderation](https://docs.anthropic.com/claude/docs/content-moderation)**

- Run a moderation API against all end-user prompts before they are sent to Claude to ensure they are not harmful

**Comprehensive Safeguards**

- Set up an internal human review system to flag prompts that are marked by Claude (being used for content moderation) or a moderation API as harmful so you can intervene to restrict or remove users with high violation rates.