Skip to main content

Why am I receiving an 'Output blocked by content filtering policy' error?

Some Claude users may encounter refusals or errors with the message ‘Output blocked by content filtering policy’. These refusals do not reflect Anthropic’s judgments about the propriety of any content. Instead, they generally arise from Anthropic’s efforts to prevent Claude from being used to replicate or regurgitate pre-existing materials. Anthropic takes these steps because Claude’s purpose is to generate new content and ideas, not to reproduce content that already exists. We also prohibit in our terms and policies use of our services in ways that infringe, misappropriate, or violate intellectual property or other legal rights.

We’re mindful that some users may encounter these refusals or errors when they aren’t intending for Claude to replicate or regurgitate anything. We know this can be frustrating, and welcome your feedback and insights as we iterate on our tooling to improve our users’ experiences with our services.

Conversely, if you are receiving these messages because you are trying to elicit copyrighted content, we may warn you or, in cases of repeat violations, suspend or terminate your account.

Did this answer your question?