Skip to main content

Consumer Terms of Service Updates

This support article covers the changes to our Consumer Terms of Service that take effect May 1, 2024. At Anthropic, we review our policies and terms to ensure we’re providing the highest level of protection and clarity for our users.

We encourage you to read our updated Consumer Terms of Service in full, but at a high level, our latest updates provide clarity about how you can pay for and manage your subscription to our consumer services (like Claude Pro), if you purchased your subscription via an app.

In case you haven't heard, Claude is now available as an iOS app via the Apple App Store, putting the power of AI right in your pocket! And for businesses looking to supercharge their productivity, the new Team plan helps you collaborate with Claude like never before.

Did this answer your question?