# Who owns and manages the data of my team?

This article provides important information about your Claude for Work account associated with your organization's Claude for Work plan (Team or Enterprise plans). It includes details about data access and control that were shared with you when your Claude for Work plan account was set up.

*This article is about our commercial products such as Claude for Work and the Anthropic API. For our consumer products such as Claude Free, Pro, Max, Ultra, and when accounts from those plans use Claude Code, see [here](https://privacy.claude.com/en/collections/10663362-consumers).*

## Account Management

Your organization's designated Primary Owner manages your Work account and all associated data. This includes the ability to request access to your user data through data exports, which may contain your conversations with Claude, uploaded files, and usage patterns. Primary Owners can also remove your access to the Claude for Work plan account if necessary.

Your organization determines which Claude services and features you can access in your Claude for Work plan account and they may choose to limit certain functionality.

## Governing Agreements

The use of your Claude for Work plan account is governed by the agreement between Anthropic and your organization. Please contact your Primary Owner for details of this agreement.

While Anthropic’s [Privacy Policy](https://www.anthropic.com/legal/privacy) describes how we collect, use, and share personal information when acting as a data controller in providing the Claude services to your organization, please note that the Anthropic [Consumer Terms of Service](https://www.anthropic.com/legal/consumer-terms) and [Privacy Policy](https://www.anthropic.com/legal/privacy) do not apply to the use of the Claude for Work plan where Anthropic acts as the data processor.

## Organizational Policies

Your organization may have its own internal policies regarding usage of Claude for Work plan. Please refer to your Primary Owner for guidance.

## Questions about Privacy

If you have any questions about data privacy in your Claude for Work plan account, we encourage you to contact your organization's account owner(s).