# Install Claude for iOS

## How do I install the Claude for iOS app?

You can install the Claude app onto your iOS device by navigating to the App Store and searching for “Claude by Anthropic”, or by navigating directly to our [App Store listing](https://apps.apple.com/us/app/claude/id6473753684). Click on “Get” from the app listing to prompt your download.

## Why can’t I find Claude for iOS in the App Store?

If you’re unable to locate Claude for iOS in your App Store, you may be located in an [unsupported region](https://support.claude.com/en/articles/8461763-where-can-i-access-claude), using an unsupported device, or using an unsupported version of iOS.

## What versions of iOS are supported?

We currently support iOS version 18.0 and above, and iPadOS 18.0 and above.

## How do I uninstall the Claude for iOS app?

To uninstall the Claude for iOS from your device, hold down on the app from your home screen until you see the menu options. Click on “Remove App.” From the next series of options, select “Delete App.”

Note that if you have an active paid Claude subscription and would like to uninstall the app, your subscription will not be automatically canceled. To cancel your subscription, follow the instructions here: [How do I cancel my paid Claude subscription?](https://support.claude.com/en/articles/8325617-how-do-i-cancel-my-paid-claude-subscription)