Skip to main content

How do I sign up for Claude Pro on the Claude app for iOS?

To sign up for Claude Pro on Claude for iOS:

  1. Open the app, then open the side menu.

  2. Tap the gear (or your initials or photo) at the bottom left.

  3. In Settings, tap “Upgrade” on the “Get more Claude” card.

  4. Tap “Get Pro plan.”

  5. Follow the payment instructions to complete your in-app purchase.

Did this answer your question?