Skip to main content

What is the Team plan?

The Team plan is a paid plan for our Claude chat experience built for ambitious teams. It is currently available in certain supported locations.

What’s included in the Team plan?

Users with Standard seats on the Team plan can access the following:

  • Increased usage: A larger per-session usage allowance than the Pro plan, so every team member can get what they need from Claude.

  • Option to purchase usage credits: Prepay for usage credits, allowing team members to continue working after reaching limits.

  • Admin tools and billing management: Manage access and billing in a centralized place.

  • Advanced identity and access management:

    • Single-Sign-On (SSO) and Domain Capture: Enhance authentication security and user experience.

    • Just-in-Time Provisioning (JIT): Streamline user authentication and manage access across your organization.

    • Role-based permissioning: Customize access levels and control user privileges across your organization.

  • Spend controls: Set spending caps for your organization, and for individual users where available.

  • Enterprise search capabilities: Dedicated search project for unified knowledge access.

    • Pre-configured with optimized search instructions

    • Automatic provisioning for all organization members

    • Search across Slack, Microsoft 365, and custom connectors

    • For more details, see Use enterprise search

  • Connectors for your workplace tools: Connect Claude to Google Drive, Gmail, Google Calendar, GitHub, Microsoft 365, and Slack to search and retrieve context from your existing documents, emails, calendars, and team communications—without manual uploads.

  • Monthly API credits: Claude Max, Ultra, and Team plans include monthly credits for the Claude API. Learn more about monthly API credits for Max, Ultra, and Team plans.

  • Everything in Pro, including:

    • Access to all available models.

    • Access to Claude Code to delegate coding tasks from concept to completion directly from your terminal.

    • Access to Cowork.

    • Access to projects, knowledge bases, and collaboration features.

    • 200k context window. Room to process long documents, discuss complex topics, and maintain multi-step conversations.

    • Priority access during high-traffic periods, early access to new features, more usage, and more.


Premium seats for Team plans

In addition to all features of Standard seats listed above, Premium seats offer significantly more usage than Standard seats. This makes Premium seats ideal for power users who need extended capacity for demanding workloads.

Organizations can mix and match seat types, assigning Premium seats to power users who need more usage while keeping other team members on Standard seats.

Refer to this article for more information about Premium seats: Purchase and manage seats on Team plans.


How much does the Team plan cost?

Team plans require a minimum of two members. Pricing varies by seat type and billing interval:

Standard seats

  • $25 per member per month, billed monthly

  • $20 per member per month, billed annually

Premium seats

  • $125 per member per month, billed monthly

  • $100 per member per month, billed annually

Prices shown are for US customers and exclude applicable taxes. Pricing, currency, and tax handling vary by region. Visit claude.ai/upgrade to see current pricing for your location.

For more details on billing, see How is my Team plan bill calculated?

Team plans support up to 150 seats. If your organization is on the Team plan and needs more than 150 seats, you can upgrade to the Enterprise plan. For more information, see Migrate your organization from Team to Enterprise.

Price and plans are subject to change at Anthropic's discretion.


Do Team plans have any usage limits?

Yes. For both Standard and Premium seats, weekly limits reset at a fixed time each week that is assigned to your account. Your reset day and time stay the same regardless of when you start using Claude or when your subscription begins, and you receive your full weekly allowance each cycle. You can see your next reset time in Settings > Usage.
​
Usage limits differ between Standard and Premium seats in the following ways:

Standard seats: Team plan Standard seats include 1.25x the Pro plan's per-session usage allowance and have a weekly usage limit that applies across all models.

Premium seats: Team plan Premium seats include 6.25x the Pro plan's per-session usage allowance and have a weekly usage limit that applies across all models.

Note: If you have a limit reset, you can use it to reset your five-hour session limit or weekly usage limits back to full. Learn more about limit resets.

Do usage limits apply across the team or to individual members?

Usage limits on Team plans are per-member, rather than applied to the team as a whole.


This means:

  • Each team member has their own set of usage limits.

  • If one team member reaches their seat's included usage limit, it does not affect the limits of other team members.

  • Other team members can continue to use the service even if one member has reached their seat's included limit.

  • Usage limits can't be transferred or shared between team members. Each seat is for one named individual. Learn more about who can use a seat.

How do I increase my Team plan usage limits?

Your Team plan organization can enable usage credits to allow team members on all seat types to continue working with Claude, Cowork, and Claude Code after reaching their included usage limits. For more information, see Manage usage credits for Team and seat-based Enterprise plans.

Did this answer your question?