What an individual can see and do in their Team or Enterprise plan account is dictated by their role. Roles are provisioned with the following permissions.
Important notes about the Primary Owner role:
Team and Enterprise organizations can only have one Primary Owner.
The Primary Owner seat uses one of your plan's licenses.
Your organization's Primary Owner can be a service account that isn't tied to an individual user.
If you're unsure of your organization's Primary Owner, you can usually check in Settings > Account. If your organization has set an internal help contact, Settings > Account shows that contact instead, and you can ask them who your Primary Owner is. Setting a help contact doesn't change who the Primary Owner is.
About custom roles (Enterprise plans only): Enterprise plans support custom roles, which let you control feature access at the group level. Members with roles set to “Custom” have no default permissions—their access is determined entirely by the custom roles assigned to their groups. Because these members have no built-in permissions, they don't appear in the tables below.
To learn more, refer to the following articles:
Billing
| User | Admin | Owner | Primary Owner |
View/pay for invoices |
|
| ✅ | ✅ |
Add/modify billing methods |
|
| ✅ | ✅ |
Provision new seats |
|
| ✅ | ✅ |
Chat controls
| User | Admin | Owner | Primary Owner |
Create and modify chats | ✅ | ✅ | ✅ | ✅ |
Use projects | ✅ | ✅ | ✅ | ✅ |
Use the new version of projects (beta), when turned on | ✅ | ✅ | ✅ | ✅ |
Features and integrations
| User | Admin | Owner | Primary Owner |
Enable native integrations |
|
| ✅ | ✅ |
Enable custom integrations |
|
| ✅ | ✅ |
Enable capabilities |
|
| ✅ | ✅ |
Enable public projects |
|
| ✅ | ✅ |
Enable project sharing |
|
| ✅ | ✅ |
Turn on the new version of projects (beta) |
|
| ✅ | ✅ |
Turn Explore (beta) on or off |
|
| ✅ | ✅ |
Feature or remove artifacts on Explore |
| ✅ | ✅ | ✅ |
View Explore usage |
|
| ✅ | ✅ |
Turn Claude Duet on or off (Team plans) |
|
| ✅ | ✅ |
Membership management
| User | Admin | Owner | Primary Owner |
Invite new members |
| ✅ | ✅ | ✅ |
Remove members/cancel invitations |
| ✅ | ✅ | ✅ |
Invite/remove new Admins/Owners |
|
| ✅ | ✅ |
Modify roles |
|
| ✅ | ✅ |
Security and data controls (Team and Enterprise plans)
| User | Admin | Owner | Primary Owner |
Request data exports |
|
|
| ✅ |
Request Primary Ownership transfers |
|
|
| ✅ |
Manage SSO / auth |
|
| ✅ | ✅ |
Manage feedback settings |
|
| ✅ | ✅ |
Delete the organization's Claude Duet data (Team plans) |
|
| ✅ | ✅ |
Security and data controls (Enterprise plan only)
| User | Admin | Owner | Primary Owner |
Request audit logs |
|
| ✅ | ✅ |
Manage data retention controls |
|
| ✅ | ✅ |
Usage analytics (Enterprise plans)
| User | Admin | Owner | Primary Owner |
View usage analytics |
| ✅ | ✅ | ✅ |
Use smart reports and Smart Reports MCP (beta), when turned on |
| ✅ | ✅ | ✅ |
Turn smart reports and Smart Reports MCP (beta) on or off |
|
| ✅ | ✅ |
Usage analytics (Team plans)
| User | Admin | Owner | Primary Owner |
View usage analytics |
|
| ✅ | ✅ |
