What an individual can see and do in their Team or Enterprise plan account is dictated by their role. Roles are provisioned with the following permissions.
Important notes about the Primary Owner role:
Team and Enterprise organizations can only have one Primary Owner.
The Primary Owner seat uses one of your plan's licenses.
Your organization's Primary Owner can be a service account that isn't tied to an individual user.
If you're unsure of your organization's Primary Owner, you can check by going to Settings > Account.
About custom roles (Enterprise plans only): Enterprise plans support custom roles, which let you control feature access at the group level. Members who are set to “Custom roles” have no default permissions—their access is determined entirely by the custom roles assigned to their groups. Because these members have no built-in permissions, they don't appear in the tables below.
To learn more, refer to the following articles:
Billing
| User | Admin | Owner | Primary Owner |
View/pay for invoices |
|
| ✅ | ✅ |
Add/modify billing methods |
|
| ✅ | ✅ |
Provision new seats |
|
|
| ✅ |
Chat Controls
| User | Admin | Owner | Primary Owner |
Create and modify chats | ✅ | ✅ | ✅ | ✅ |
Use projects | ✅ | ✅ | ✅ | ✅ |
Features and Integrations
| User | Admin | Owner | Primary Owner |
Enable native integrations |
|
| ✅ | ✅ |
Enable custom integrations |
|
| ✅ | ✅ |
Enable capabilities |
|
| ✅ | ✅ |
Enable public projects |
|
| ✅ | ✅ |
Membership Management
| User | Admin | Owner | Primary Owner |
Invite new members |
| ✅ | ✅ | ✅ |
Remove members/cancel invitations |
| ✅ | ✅ | ✅ |
Invite/remove new Admins/Owners |
|
| ✅ | ✅ |
Modify roles |
|
| ✅ | ✅ |
Prioritized Support Routing (Enterprise plan only)
| User | Admin | Owner | Primary Owner |
Prioritized Support routing |
|
| ✅ | ✅ |
Security and Data Controls (Team and Enterprise plans)
| User | Admin | Owner | Primary Owner |
Request data exports |
|
|
| ✅ |
Request Primary Ownership transfers |
|
|
| ✅ |
Security and Data Controls (Enterprise plan only)
| User | Admin | Owner | Primary Owner |
Manage SSO / auth |
|
| ✅ | ✅ |
Request audit logs |
|
| ✅ | ✅ |
Manage data retention controls |
|
| ✅ | ✅ |
Manage feedback settings |
|
| ✅ | ✅ |
Usage Analytics (Enterprise plans)
| User | Admin | Owner | Primary Owner |
View usage analytics |
| ✅ | ✅ | ✅ |
Usage Analytics (Team plans)
| User | Admin | Owner | Primary Owner |
View usage analytics |
|
| ✅ | ✅ |
