Skip to main content

How is my Team plan bill calculated?

Prices shown are for US customers and exclude applicable taxes. Pricing, currency, and tax handling vary by region. Visit claude.ai/upgrade to see current pricing for your location.

For current pricing by seat type and billing interval, see What is the Team plan?

For information on seat types and what's included, see Purchasing and managing seats on Team plans.


How does adding or removing members affect my bill?

Adding members or upgrading seats: You will be charged the prorated amount immediately.

Removing members: You will not receive an immediate credit or refund. The seat becomes available to assign to another member.

For instructions to add and remove members, see Manage members on Team and Enterprise plans.


Usage credits

If usage credits are enabled, your bill may include charges for usage beyond seat limits. For details on how usage credits work and how they're billed on your plan, see Manage usage credits for Team and seat-based Enterprise plans.

Monthly API credits

Claude Max, Ultra, and Team plans include monthly credits for the Claude API. On Team plans, credits for all seats are pooled into one monthly balance, capped at $500. Usage is never charged to your Claude plan.

The pool follows your seat count. It’s calculated from the seats on your plan each time credits are deposited. For example, a team with three Standard seats and two Premium seats receives $260 a month. Adding another Premium seat would increase the next cycle’s credits to $360. Learn more about monthly API credits for Max, Ultra, and Team plans.


Billing examples

Annual plan example

On January 1 (the start date of your annual subscription), your annual plan has 10 standard seats. The amount charged would be $2,400 ($20 × 10 seats × 12 months) due on January 1st.

On April 1st, you decide to upgrade five of the existing standard seats to premium seats. Since there are 275 days remaining in your subscription year, the prorated cost for the seat upgrades would be: ($80 × 5 seats × 12 months) × (275 days ÷ 365 days in the year) = $3,616.44. Your payment method will be charged $3,616.44 on April 1st for the seat upgrades for the remainder of the subscription year.

If you remove members during your subscription year, their seats will become available to assign to other team members.

Taxes are not included in this example.

Monthly plan example

On January 1 (the first day of your billing cycle), your Team plan has 10 standard seats. The amount charged would be $250 ($25 × 10 seats) due on January 1st.

On January 15th, you decide to upgrade five standard seats to premium seats. Since there are 16 days remaining in January, the prorated cost for the seat upgrades would be: ($100 × 5 seats × 16 days) ÷ 31 days in January = $258.06. Your payment method will be charged $258.06 on January 15th for the seat upgrades in January.

You will be charged for the number of seats on your plan at the beginning of each billing cycle. If you remove members in the middle of a billing cycle, their seats will become available to assign to other team members.

Taxes are not included in this example.

Note: The "Projected total" displayed on your organization’s Billing page is not inclusive of taxes.

Price and plans are subject to change at Anthropic's discretion.

Did this answer your question?