Skip to main content

How is my Team plan bill calculated?

Prices shown are for US customers and exclude applicable taxes. Pricing, currency, and tax handling vary by region. Visit claude.ai/upgrade to see current pricing for your location.

For current pricing by seat type and billing interval, see What is the Team plan? or our pricing page.

For information on seat types and what's included, see Purchasing and managing seats on Team plans.


How does adding or removing members affect my bill?

Adding members or upgrading seats: You will be charged the prorated amount immediately.

Removing members: You will not receive an immediate credit or refund. The seat becomes available to assign to another member.

For instructions to add and remove members, see Manage members on Team and Enterprise plans.


Usage credits

If usage credits are enabled, your bill may include charges for usage beyond seat limits. For details on how usage credits work and how they're billed on your plan, see Manage usage credits for Team and seat-based Enterprise plans.

Monthly API credits

Claude Max, Ultra, and Team plans include monthly credits for the Claude API. On Team plans, credits for all seats are pooled into one monthly balance, capped at $500. Usage is never charged to your Claude plan.

The pool follows your seat count. It’s calculated from the seats on your plan each time credits are deposited. For example, a team with three Standard seats and two Premium seats receives $260 a month. Adding another Premium seat would increase the next cycle’s credits to $360. Learn more about monthly API credits for Max, Ultra, and Team plans.


Billing examples

Monthly plans

On January 1 (the first day of your billing cycle), your Team plan has 10 standard seats. The amount charged would be $250 ($25 × 10 seats) due on January 1st.

On January 15th, you decide to upgrade five standard seats to premium seats. Since there are 16 days remaining in January, the prorated cost for the seat upgrades would be: ($100 × 5 seats × 16 days) ÷ 31 days in January = $258.06. Your payment method will be charged $258.06 on January 15th for the seat upgrades in January.

You will be charged for the number of seats on your plan at the beginning of each billing cycle. If you remove members in the middle of a billing cycle, their seats will become available to assign to other team members.

Taxes are not included in this example. This example uses current monthly prices, which are subject to change.

Annual plans

Annual plans work the same way: you're charged for the year up front, and seat upgrades are prorated for the days left in your subscription year. If you remove members during your subscription year, their seats will become available to assign to other team members.

Note: The "Projected total" displayed on your organization’s Billing page is not inclusive of taxes.

Price and plans are subject to change at Anthropic's discretion.

Did this answer your question?