Skip to main content

Cancel your organization's Team plan subscription

An Owner or Primary Owner can cancel Team plan access by navigating to Organization settings > Billing. Canceling your Team plan subscription means that your organization won't be charged for the next billing cycle. Your team will continue to have access to Claude until the end of the current billing cycle.

Removing a member from your Team plan ends their access immediately. If the removed member occupied an additional seat beyond the five members included by default, you will receive a prorated credit for the current billing cycle. If there are less than five current members, you can still add up to five members until the end of the billing cycle. For all other membership changes, you would need to resubscribe.

Did this answer your question?