This article is about our commercial products such as Claude for Work and the Anthropic API. For our consumer products such as Claude Free, Pro, Max and when accounts from those plans use Claude Code, see here.
When a commercial customer creates a Claude for Work account (Team or Enterprise plan), under our Commercial Terms of Service the customer is the "Controller" of the data submitted by its Users. This means:
The customer has control over who can be a member of their team and provides us with instructions for how submitted data can be used.
The customer may access and export data (such as conversation history) submitted by its Users.
Anthropic acts as a "Processor" of the data on behalf of the customer. Anthropic only processes the data as instructed by the customer in order to provide the Claude service.
Anthropic does not use the data you share when using our commercial products to train our models, unless you choose to participate in our Development Partner Program.
In summary, for Claude for Work, the customer organization maintains control over their Users' data, and Anthropic only processes that data to provide the service on the customer's behalf, according to our agreement. You should consult with your organization's administrators regarding Claude usage policies.
Resources
For more details on our data practices, please see the: