Skip to main content
API docs
Release notes
How to get support
English
Français
Deutsch
Bahasa Indonesia
Italiano
日本語
한국어
Português
Pусский
简体中文
Español
繁體中文
English
Search
⌘
K
All Collections
Team and Enterprise plans
Security and compliance
How can I access the personal information that Anthropic has on my account?
How can I access the personal information that Anthropic has on my account?
March 16, 2026
Copy for LLM
Please refer to our
Privacy Center
for more information about this.
Did this answer your question?
Disappointed Reaction
Neutral Reaction
Smiley Reaction
Related Articles
I would like to input sensitive data into my chats with Claude. Who can view my conversations?
Does Anthropic Act as a Data Processor or Controller?
What Certifications has Anthropic obtained?
Where can I learn more about Anthropic's Privacy practices?
Who owns and manages the data of my Claude for Education account?