Skip to main content

Move your personal Claude account to a Team or Enterprise organization

If you're using Claude with a personal account (Free, Pro, Max, or Ultra) on the same email address you use with your organization, you may be able to bring much of your work into your organization's Team or Enterprise workspace. Not everything can move. There are two paths: you can start a migration yourself (Team and Enterprise) or your admin can claim accounts on your domain (Enterprise only).

Your personal account is the Claude account you signed up for yourself. Your organization account is the one you get in your organization's Team or Enterprise plan. Both can be on one email address, and you switch between them by clicking your initials or name in the lower left corner.

Unless your admin has claimed your account, you don't have to decide now. You can keep both accounts and nothing changes. You can move your account later from Settings > Account.

Note: Enterprise organizations that have turned on HIPAA readiness or customer-managed encryption keys (CMEK) can't receive data from a personal account. If your organization uses either, you can't bring your data, whether you start the move or your admin does. You can export your data first if you want a copy. The export doesn't include the original files you uploaded. Learn more about HIPAA-ready Enterprise plans and customer-managed encryption keys.


What moves when you migrate

Both paths move the same content for each person. Before you confirm, the last screen lists what will and won't move from your account. You can't pick which chats move.

Important: A move can't be reversed, and not everything moves. Nothing changes until you click "Move now." When the move finishes, your personal account closes (a few weeks later if you subscribed through the Apple App Store), and you can't open it or export from it. What's left in it will be deleted with the account per our data retention practices, including any Claude Docs, other artifacts that didn't move, custom skills, and Cowork tasks in the cloud. Your organization can access what moves. Save what you want to keep first (see Before you migrate). Learn more about how long Anthropic stores your data.

What moves

  • Chats

  • Artifacts within chats

  • Artifacts in your Artifacts tab, if artifacts are available to you in your organization. You get private copies under new links, so old links, and previews in moved chats, may say you no longer have access.

  • Projects, project instructions, and files, including projects created through or used with Cowork. Projects on the new version of projects (beta) don't move.

  • Uploaded files and attachments

  • Project sync configurations (which Drive folders and repositories a project syncs)

  • Claude's memory from chats and projects, unless your organization has memory turned off. Your organization's settings may stop some of it from moving.

  • Claude Code memory and personal settings such as tool settings, notification preferences, and consents, unless your organization account already has its own values set

  • Your instructions for Claude

  • Claude Design systems and projects migrated since August 14, 2026. If Claude Design is turned off for your organization, they don't move. If it isn't turned on yet, they move and appear once it is.

What doesn't move

  • Custom skills. There's no migration path for skills. Download any you want to keep before you migrate.

  • Claude Docs and Claude Sheets. Export any docs or sheets you want to keep before you migrate.

  • Claude Data artifacts, other artifacts that store data, and a few other kinds of artifacts.

  • Projects on the new version of projects (beta), and the chats in them. If we've switched a project of yours to the new version, only its earlier version moves: an archived project with the chats from before the switch.

  • Chats that are too large to move. The last screen says how many. Your other chats still move.

  • Connections to apps and services. They're turned off, and you'll reconnect each one from your organization account.

  • Personal Finance. It isn’t available on Team and Enterprise plans. Unlink your banks before you move.

  • Custom connectors you added yourself. You'll need to add them again in your organization account, and your organization's policy may not allow them.

  • Published legacy artifacts (made in a chat). Their public links stop working permanently. Publishing a legacy artifact isn't available on Team and Enterprise plans.

  • Public share links to chats. These stop working permanently.

  • Public links to artifacts you shared with anyone who has the link. These usually stop working. The artifact itself can still move, as a private copy.

  • Pending share invites

  • Cowork tasks in the cloud, including scheduled tasks. On Pro, Max, and Ultra plans, tasks started since October 6, 2026 run in the cloud, even in Claude Desktop. They sit beside your chats, so they're easy to mistake for chats. Download any files or outputs you want to keep before you migrate.

  • Cowork tasks that run only on your computer. Each one shows a banner saying so. These, and the folders you've connected, stay on your computer but don't move. Copy anything you want to keep.

  • Claude Code cloud sessions (web, scheduled tasks, and mobile)

  • Claude Design systems and projects migrated before August 14, 2026

Before you migrate

Before you migrate, do the following in your personal account:

  1. To keep a copy of your chats, export your data. Download the file before you start the move: that export's link stops working once the account closes. The export doesn't include the original files you uploaded.

  2. Export any Claude Docs or Claude Sheets you want to keep. You can export a doc as Word, PDF, Markdown, or Google Docs.

  3. Download any custom skills you want to keep: go to Customize > Skills, click the skill to open it, then click "..." and select "Download."

  4. Download any files you want from Cowork tasks in the cloud.

  5. If your organization has code execution and file creation turned off, files Claude created in your chats move but can't be opened. Download them first.

  6. Save a copy of anything you've published as an artifact, since published artifacts won't be available afterward.

  7. Share any content you've sent out as a public link another way, because most of those links will stop working.

  8. Make a note of the apps you've connected so you can reconnect them.

  9. Some shared links may keep working, so turn off sharing on any artifact you don't want left shared. You can't change it once your personal account closes.

Note: A migration usually takes a few minutes. When it's done, you're signed out on all your devices. Sign in again with the same email address. After a migration, your chat list can take a little while to fill in. Searching by chat title works right away. The first time Claude searches your past chats in your new organization, it rebuilds its search index, so Claude might not find everything at first. If chats still seem to be missing, sign out, sign back in, and search again.

Will my organization be able to see my old conversations?

Yes. Your organization can access what moves, the same way it can access the rest of its data. For example, its Primary Owner can export it. Any data retention policy your organization has set applies to it too. For more information, see Who owns and manages the data of my team?


Voluntary migration

Voluntary migration is supported on Team and Enterprise plans.

If you have a personal Claude account on the same email address as your organization, you can choose how to handle it when you join a Team or Enterprise organization:

  • Keep both accounts: Your personal account stays active. You can switch between it and your organization account from your account menu.

  • Use your organization only: You'll see two migration options after selecting this.

    • Bring what you can: What can move goes into the organization's workspace, as described above in What moves when you migrate. After you click "Move now," the move can't be reversed. Your personal account closes and will be deleted, along with anything left in it, per our data retention practices. If you bought a paid subscription directly from us, it's canceled automatically and you get a prorated refund. If you bought it through Google Play, we ask Google Play to cancel it and refund your unused time. Check Google Play, and cancel there if your plan is still active.

    • Start fresh: Nothing moves into the organization. Your personal account closes, and its data will be deleted, per our data retention practices. This can't be undone. If you bought a paid subscription directly from us, you get a prorated refund. If you bought it through Google Play, we ask Google Play to refund your unused time (see How do refunds work for migrated accounts?). You can usually download a copy on the next step (original uploaded files aren't included). See Close your personal account without moving your work.

If your organization has turned on HIPAA readiness or CMEK, you won't see these choices or Close your personal account. Your personal account stays as it is. If your personal account has too much data to move, the screen says so and Bring what you can isn't offered. You can keep both accounts. Start fresh is still offered, but it doesn't move anything and can't be undone.

How do refunds work for migrated accounts?

What happens to your Pro, Max, or Ultra plan after migrating depends on where you bought it:

  • Directly (not through a mobile app): Your Pro, Max, or Ultra subscription is canceled automatically as part of the move, and you receive a prorated refund for unused time. The refund is issued about 24 hours after your plan is canceled, and depending on your bank, it can take several more business days to appear on your statement.

  • Google Play Store: We ask Google Play to cancel your Pro, Max, or Ultra subscription as part of the move, and to refund your unused time. Refunds usually take one to two weeks. Check Google Play, and cancel there if your plan is still active.

  • Apple App Store: Your Pro, Max, or Ultra subscription isn't canceled. Apple doesn't allow third-party cancellation, so you'll need to cancel it yourself through your Apple ID settings. If you don't, Apple keeps charging you after your personal account closes.

If you’ve claimed monthly API credits on your Max or Ultra plan:

  • Moving to a Team organization: The link between your Max or Ultra plan and your Console organization ends, so new credits stop. A Team Owner or Primary Owner can claim the team’s credits once the Team plan has been active for seven days.

  • Moving to an Enterprise organization: New credits stop. Credits you already have stay usable until they expire. Enterprise plans aren’t eligible for monthly API credits.

Credits you bought directly from us are refunded too, but credits bought in the mobile apps aren't. For cancellation instructions, see Cancel your Pro, Max, or Ultra subscription.

How to start a migration

Use Claude on the web or Claude Desktop: you can't start a migration from the mobile apps. Start from your organization account, not your personal account. If you're signed in to your personal account, switch first by clicking your initials or name in the lower left corner and selecting your organization.

On a Team plan, you'll be prompted to choose when you accept an invite to your organization. If you don't pick an option right away, you'll see a reminder banner for about seven days. You can also go to Settings > Account > Close your personal account at any time to initiate the migration.

On an Enterprise plan, you won't see a prompt when you join. To start the migration, go to Settings > Account > Close your personal account.

Despite its name, Close your personal account is also where a move starts. Nothing will close until you confirm it.

If you don't see it:

  • Check that you've switched to your organization account.

  • Ask your admin whether you have a seat in your organization. Owners need one too.

  • Check that your personal account is on the same email address (see If your personal account is on a different email address below).

  • If you subscribed through the Apple App Store, look for Move to [your organization] instead.

  • If a banner at the top of Claude says "Choose what happens to your personal data," use that instead.

If you still don't see it, your organization's settings may be the reason. Ask your admin.

If a move fails, try again. If it fails again, contact Support, and don't choose "Start fresh" in the meantime: what hasn't moved yet wouldn't move at all.

If you own both accounts

Owning the Team organization doesn't change where you start the migration. If you created the organization from your personal account, you may still be signed in to the personal one, and Close your personal account won't appear there. Switch to your organization account first, then go to Settings > Account.

If your personal account is on a different email address

Claude keeps your chats and projects under the email address you log in with. Creating a Team plan needs a work email address, so if you've been using a different one (like Gmail), your earlier chats aren't in your organization. Those chats, and any subscription, remain unchanged in your personal account.

If your chats seem to be missing after you create or join an organization:

  1. Click your initials or name in the lower left corner. The menu shows the email address you're logged in with.

  2. If it isn't the address you used before, click "Log out" and log in with the earlier address.

  3. If it's the same address, switch accounts from that menu.

Migration can't move chats from one email address to another, and you can't change the email address on an account.

Apple App Store subscribers

If you subscribed to the Pro, Max, or Ultra plan through the Apple App Store, you can still bring your chats and projects to your organization:

  • How to move: If you're invited to a Team, choose "Bring my work to [your organization]" when you join. Otherwise, on the web or in Claude Desktop, go to Settings > Account and select "Move to [your organization]."

  • Cancel your subscription yourself: We can't cancel or refund it. Cancel your iOS subscription in your Apple ID settings. Until you do, Apple keeps charging you, even after your personal account closes. To ask Apple for a refund, see Request a refund for a paid Claude plan.

  • When your personal account closes: A few weeks after you move. It's then deleted, per our data retention practices. Chats you start in your personal account before it closes usually move to your organization too, and your organization can access them. Credits you buy after you move aren't refunded.

Start fresh isn't offered until your App Store plan has ended.


Domain claiming

Domain claiming is supported on Claude Enterprise plans only.

Enterprise admins can claim all existing personal accounts on their organization's verified domain. If your admin initiates a domain claim, you'll receive an email and in-product notification with a deadline (at least 30 days out) to choose between bringing what you can into the Enterprise workspace or starting fresh. If your organization has turned on HIPAA readiness or CMEK, you'll still get the notification and deadline, but bringing your data isn't offered. Export anything you want to keep before the deadline, then start fresh. The export doesn't include the original files you uploaded.

For the full walkthrough of your options, deadlines, and what happens to your subscription, see Respond to an Enterprise domain claim on your Claude account.


Manage personal and organization accounts

You may have both a personal account and an organization account tied to the same email address. You can switch between them by clicking your initials or name in the lower left corner of the screen.

A blue checkmark shows which account you're currently using. Click the other account to switch to it and access its separate chats and projects.


Close your personal account without moving your work

If you're in a Team or Enterprise organization and want to close your personal account without moving any of your work:

  1. From your organization account, go to Settings > Account > Close your personal account and choose "Start fresh." If you bought a paid plan directly from us, it's canceled for you. If you bought it through Google Play, we ask Google Play to cancel it. Check Google Play, and cancel there if your plan is still active (see How do refunds work for migrated accounts?).

  2. On the next step, choose "Download your data" to get a copy of your chats, projects, and memory, or "Delete your data" if you don't want one. Either way, your personal account closes and its data will be deleted, per our data retention practices. We'll email you the download link after that. The download doesn't include the original files you uploaded. Download the file right away: the link expires after 24 hours and may work only once. If it has expired or won't open, contact Support (an Owner of your organization may need to reach out for you). If you don't see "Download your data," a download isn't available for your account.

  3. Confirm and click "Delete account." This can't be undone. Your organization account isn't affected.

If you don't see Close your personal account, see How to start a migration.

If you're not in an organization, or your personal account is on a different email address from your organization, log in to your personal account and see Delete your Claude account.

Did this answer your question?