# Responsible Use of Anthropic's Models: Guidelines for Organizations Serving Minors

At Anthropic, we recognize the unique vulnerabilities and needs of children in digital spaces. In order to create a safer digital environment and mitigate risks, organizations providing minors with the ability to directly interact with products that incorporate our API(s) should implement the following safeguards:

**1. Additional Technical Measures**

Organizations with products serving minors should implement additional safety features tailored to their unique use cases, as they are best situated to understand the specific ways their end users may interact with products that incorporate Anthropic's services. These safety measures may include, but are not limited to:

- Age verification systems to ensure only intended users can access the product

- Content moderation and filtering to block inappropriate or harmful content

- Monitoring and reporting mechanisms to identify and address potential issues

- Educational resources and guidance for minors on safe and responsible use of the product

In addition to these organization-specific measures, Anthropic may make available technical measures intended to tailor product experiences for certain end users, including minors. For example, we may provide a child-safety system prompt, which organizations serving minors should implement as part of a comprehensive suite of safety measures. It is important to note that, while helpful, these technical measures are not infallible and should be used in conjunction with the organization's own safety features to ensure a robust approach to child safety.

**2. Regulatory Compliance**

It is the responsibility of organizations to comply with all applicable child safety and data privacy regulations, such as the Children's Online Privacy Protection Act (COPPA) in the United States. Compliance with these regulations should be clearly stated on the organization’s website or similar public-facing documentation.

**3. Disclosure Requirements**

Organizations must disclose to their users that they are interacting with an AI system rather than a human.

Anthropic will periodically audit organizations for compliance with these safeguards. If your organization has a high violation rate and has not implemented these safety recommendations, we may ask you to implement them. Failure to implement these recommendations when requested, or a continued high violation rate, may lead to the suspension or termination of your account.