Skip to main content

Why was my card declined?

There are several reasons your card may have been declined when trying to process this transaction. While we don't receive detailed information from issuing banks regarding the specific reasons for a decline, there are several common factors that may contribute to this issue. A few ideas to try are:

Ensure Supported Billing Location

Please review our list of supported billing locations to confirm that your payment method's billing address and origin country are eligible for processing. Ensure that your payment method’s billing address matches the origin country.

Verify Billing Address

Ensure that the billing address associated with your payment method matches the address on file with your bank. Even minor discrepancies, such as a missing accent mark or a misspelled street name, can trigger a decline.

Complete 3DS Verification (if applicable)

If your transaction requires 3D Secure (3DS) verification, ensure that you have successfully completed the authentication process. This may involve entering a one-time password sent to your registered mobile device or confirming the transaction through your bank's app or website.

Use an Accepted Payment Method

We accept credit cards and debit cards for all purchases. For API accounts on monthly invoicing, we also accept to ACH bank transfers.

Please note that we do not accept third-party payment processors such as PayPal or Venmo. If you attempt to use an unsupported payment method, your transaction will likely be declined.

Confirm Sufficient Funds

Verify that your payment method has sufficient funds to cover the total amount of your purchase. If you're unsure about your account balance, we recommend contacting your bank directly for assistance.

Retry the Payment

If you have access to another payment method, consider using it to complete your purchase. It may be worthwhile to attempt the transaction again at a later time as temporary technical issues or network disruptions can sometimes cause declines, which may resolve on their own.

Contact Your Bank

Reach out to your issuing bank directly to inquire about the reason for the decline. They may be able to provide additional information or insights that can help you resolve the issue.

If you've tried the troubleshooting steps above and are still encountering difficulties, please don't hesitate to contact our support team for further assistance.

Did this answer your question?