Skip to main content

Export your Claude data

Data exports are available to individual Claude users on Free, Pro, Max, and Ultra plans. Data exports include conversation data and the user data for your account, along with any voice recordings you've shared with Anthropic. They don't include the original files you uploaded. Data exports don’t yet include your saved Personal Finance dashboard. They include your saved monthly recaps, with some exceptions. For details, see Is my recap in my data export? in See your monthly recap. Exports list artifacts as links.

If you’re on a Team or Enterprise plan, you can export your own data once an organization Owner or Primary Owner turns this on. Primary Owners export the whole organization’s data instead.

Individual Claude users can export user information and chat history from Settings > Privacy on the web app or Claude Desktop. It's not possible to run an export from Claude for iOS or Android.

To export your data:

  1. Click “Export data”.

Once the export has been processed, you will receive a download link via email.

Please note:

  • There may be a small delay while the export is generated.

  • The email will be sent to the address associated with your account.

  • You must be signed in to your account to download your data using this link.

  • The download link will expire 24 hours after it's created, and it may work only once, so download the file right away.

  • If your link expires, you can request a new one by repeating the export process. If the link was emailed to you because your personal account closed, you can't repeat the export. If it has expired or won't open, contact Support soon: once the account's data is deleted, the export can't be sent again. An owner of your organization may need to reach out for you.


Export your data on a Team or Enterprise plan

If you’re on a Team or Enterprise plan, you can export your own chats by following the steps above once an owner turns on the “Allow members to export their own data” setting for your organization. If you don’t see the “Export data” button, ask an owner whether the setting is on. The export includes your own chats and links to artifacts you own. It doesn’t include the contents of files you uploaded. If you leave the organization, you may not be able to open those links.

Important: Primary Owners don’t see the “Export data” button in their personal settings. Primary Owners export the whole organization’s data from Organization settings > Data and privacy instead. Learn more about exporting your organization’s data.


Artifacts in your export

Note: This change is rolling out. Until it reaches you, your export may still include artifacts’ contents.

Your export includes a list of artifacts with a link to each one. The list can also include details such as title, description, type, dates, view counts, and how many people each artifact is shared with.

The export doesn’t include artifacts’ text, files, comments, or earlier versions. It also doesn’t include files uploaded to artifacts. The list doesn’t include deleted artifacts or legacy artifacts (made in a chat before September 16, 2026). The text of a legacy artifact is usually in its chat.

To open a link, sign in with an active Claude account that has access to the artifact. A link won’t open if the artifact is no longer available. To keep your own copy, open the artifact, then export or download it, if that’s available. Learn more about viewing and exporting artifacts.

A large export may split the list across several ZIP files. Unzip each file into its own folder, because the parts may overwrite each other.

Important: Save any artifacts you want to keep before you delete or close your account. You can’t open the links afterward. The export we email you when your personal account closes doesn’t include artifacts.


Can I import or migrate this data to another Claude account?

Exported data can't be imported into another personal Claude account, and we don't support migrating data between personal accounts.

If you're joining a Team or Enterprise organization, you can bring much of your work directly into the organization's workspace without an export. Not everything moves. You can do this only if you use the same email address for your personal account and your organization. For details, see Move your personal Claude account to a Team or Enterprise organization.

Did this answer your question?