Data exports are available to individual Claude users on Free, Pro, Max, and Ultra plans. Data exports include conversation data and the user data for your account, along with any voice recordings you've shared with Anthropic. They don't include the original files you uploaded. Data exports don’t yet include your saved Personal Finance dashboard. On Pro, Max, and Ultra plans, they include your Claude Duet chats, working notes, and scheduled tasks, but not your files. They include your saved monthly recaps, with some exceptions. For details, see Is my recap in my data export? in See your monthly recap. Exports list artifacts as links.
If you’re on a Team or Enterprise plan, you can export your own data once an organization Owner or Primary Owner turns this on. Primary Owners export the whole organization’s data instead.
Individual Claude users can export user information and chat history from Settings > Privacy on the web app or Claude Desktop. It's not possible to run an export from Claude for iOS or Android.
To export your data:
Go to Settings > Privacy.
Click “Export data”.
Once the export has been processed, you will receive a download link via email.
Please note:
There may be a small delay while the export is generated.
The email will be sent to the address associated with your account.
You must be signed in to your account to download your data using this link.
The download link will expire 24 hours after it's created, and it may work only once, so download the file right away.
If only a small file called
manifest.jsondownloads, open it to find the links to your data. While you're signed in to the same account, open one link at a time and let each file finish downloading.Some newer chats may be in a separate ZIP file. Unzip each file into its own folder, because files with the same name may overwrite each other. In these chats, long tool results may be shortened and some details left out.
The export we email when a personal account closes may be missing some newer chats or their messages, so export your data before it closes.
If your link expires, you can request a new one by repeating the export process. If the link was emailed to you because your personal account closed, you can't repeat the export. If it has expired or won't open, contact Support soon: once the account's data is deleted, the export can't be sent again. An owner of your organization may need to reach out for you.
Export your data on a Team or Enterprise plan
If you’re on a Team or Enterprise plan, you can export your own chats by following the steps above once an owner turns on the “Allow members to export their own data” setting for your organization. If you don’t see the “Export data” button, ask an owner whether the setting is on. The export includes your own chats and links to artifacts you own. It doesn’t include the contents of files you uploaded. If you leave the organization, you may not be able to open those links. Your export doesn't have a separate Claude Meetings (beta) folder yet.
Important: Primary Owners don’t see the “Export data” button in their personal settings. Primary Owners export the whole organization’s data from Organization settings > Data and privacy instead. Learn more about exporting your organization’s data.
Artifacts in your export
Note: We’re removing artifacts’ saved data from exports. Until this change reaches you, your export may still include it.
Your export includes a list of artifacts with a link to each one. The list can also include details such as title, description, type, dates, view counts, and how many people each artifact is shared with.
Your export also includes your Claude profile, a list of the artifacts you added or asked to add to your profile or Explore, and your hearts. Each heart shows when you gave it, plus the artifact's link if it's still public.
The export doesn’t include artifacts’ text, files, saved data, comments, or earlier versions. It also doesn’t include files uploaded to artifacts. The list doesn’t include deleted artifacts or legacy artifacts (made in a chat before September 16, 2026). The text of a legacy artifact is usually in its chat.
To open a link, sign in with an active Claude account that has access to the artifact. A link won’t open if the artifact is no longer available. To keep your own copy, open the artifact, then export or download it, if that’s available. A download or export may not include the artifact’s saved data. Learn more about viewing and exporting artifacts.
A large export may split the list across several ZIP files. Unzip each file into its own folder, because the parts may overwrite each other.
Important: Save any artifacts you want to keep before you delete or close your account. You can’t open the links afterward. The export we email you when your personal account closes doesn’t include copies of your artifacts. Even if it lists them as links, don’t rely on the links to open.
Can I import or migrate this data to another Claude account?
Exported data can't be imported into another personal Claude account, and we don't support migrating data between personal accounts.
If you're joining a Team or Enterprise organization, you can bring much of your work directly into the organization's workspace without an export. Not everything moves. You can do this only if you use the same email address for your personal account and your organization. For details, see Move your personal Claude account to a Team or Enterprise organization.
