Skip to main content

What are projects?

Note: A new version of projects is now available in beta, rolling out in stages. We've started moving existing projects for some Pro, Max, and Ultra users to the new version. See The new version of projects (beta) below.

Projects allow you to create self-contained workspaces with their own chat histories and knowledge bases. Within each project, you can upload documents, provide context, and have focused chats with Claude. Claude Duet can also work with your projects, and you can choose which ones it sees. It can't message classic projects. Learn more about using Claude Duet with your projects.

Projects are available to all users, including those with free Claude accounts. Free users can create a maximum of five projects.

The new version of projects (beta)

We're rolling out a new version of projects in stages. In the new version, a project is one conversation: you say what you need as it comes to you, and Claude breaks the work into parallel threads that run in the cloud. Claude tells you what's done and what's waiting on you, and if you close your laptop, the threads keep going. Every thread starts with the project's instructions, cloud threads also start with its files, repositories, and memory, and Context collects the files you add and the files Claude produces.

Who has it

The new version of projects is rolling out in beta on Pro, Max, and Ultra plans in chat, Cowork, and Claude Code. If you don't have access yet, you can join the waitlist.

The new version is also in beta on Team and Enterprise plans, where owners control whether it's on. If you have it, you'll see a Project coordinator switch if you click "New project" in chat or Cowork. Learn more about turning on the new version of projects for your organization.

Your existing projects

We’ve started moving existing projects for some Pro, Max, and Ultra users to the new version. Nothing is lost or deleted in the move. Everything in your project comes with it: your instructions, files, full chat history, and scheduled tasks. You’ll pick up right where you left off. If you've used an existing project within the last 30 days, we’ll email you before we move your projects. Other existing projects in chat and Cowork stay on the current version for now, and we’ll move them as the rollout expands.

On Team and Enterprise plans, existing projects stay on the current version unless their creator upgrades them.

Warning: Keep the original project, even if you only plan to use the new one. If you delete the original, its chats are permanently deleted and disappear from the new project too.

Usage

Projects draw from your plan's usage like any other use of Claude, and running several threads at once uses it faster.
​

For more on the new version, see Projects in the Claude Code docs. The rest of this article describes the classic version of projects.


Project knowledge

A key benefit of projects is the ability to provide context for your chats with Claude. You can upload relevant documents, text, code, or other files to a project's knowledge base, which Claude will use to better understand the context and background for your individual chats within that project.

In addition, you can define project instructions for each project to further tailor Claude's responses. For example, instructing Claude to use a more formal tone or answer questions from the perspective of a specific role or industry.

Enhanced project knowledge with RAG

Enhanced project knowledge with RAG is only available to users with paid Claude plans (Pro, Max, Ultra, Team, or Enterprise).

When using a paid plan, your projects automatically scale to handle large amounts of content through Retrieval Augmented Generation (RAG). When your project knowledge approaches context limits, Claude seamlessly enables RAG mode to expand capacity by up to 10x while maintaining response quality.

For more information on leveraging expanded project knowledge capacity, see Retrieval augmented generation (RAG) for projects.

Collaboration and sharing (Team and Enterprise plans only)

For users on Team and Enterprise plans, classic projects can be shared with other members of your organization, enabling powerful collaboration and knowledge sharing capabilities. Projects on the new version (beta) can't be shared with other members. The sharing system in classic projects includes:

Permission levels:

  • Can view: Members can see project contents, knowledge, and instructions, and chat within the project, but cannot edit it.

  • Can edit: Members can modify project instructions and knowledge, add/remove members, update member settings, and actively contribute to the project.

  • Project creators can:

    • Share to specific members instead of making a project fully private or public to the entire organization.

    • Make a previously-created private project visible to the whole organization.

Sharing options:

  • Individual sharing: Share projects with specific team members by email.

  • Bulk sharing: Add multiple users at once using email lists.

  • Organization-wide sharing: Make projects available to everyone in your organization either when creating the project or afterward.

    • Note: If an Owner or Primary Owner disables public projects, organization-wide sharing will be disabled both when creating the project and afterward.

  • Admin controls: Owners can turn off project sharing for your organization, or on Enterprise plans for specific roles. Turning off Share projects also turns off Public projects. When sharing is off, users can't share projects with new users or groups, and people and groups already added keep their access. Turning off Public projects for the organization makes existing public projects private, so people who had access only because a project was public lose it. Those projects stay private if sharing is turned back on.

Collaboration features:

  • Shared with me tab: Easily find projects that others have shared with you.

  • Email notifications: Get notified when someone shares a project with you.

  • Access management: Project creators can modify permissions or remove access as needed.

Multiple members can contribute documents, create chats, and work together within the same project environment, making projects ideal for team collaboration.

For more information on getting started with projects, see How can I create and manage projects?

For more information on private projects and visibility settings on Team and Enterprise plans, see Project visibility and sharing.

Did this answer your question?