# How can I create and manage projects?

Projects are available to all users, including those with free Claude accounts. Free users can create a maximum of five projects.

## How to create a project

1. Hover over the left side of your account and click “Projects,” or navigate directly to this section: **[claude.ai/projects](https://claude.ai/projects)**.

2. Click "+ New Project" in the upper right corner.

3. Give your project a name and description (note that Claude will not have access to these details).

4. If you are on a Team or Enterprise plan, choose the visibility settings:

  - **Keep it private:** Only you and members you invite can view or use this project.

  - **Share with your broader organization:** Everyone in your organization can view and use this project (where enabled by administrators).

5. If you're on an Enterprise plan and your organization requires project tags (beta), set a value for each required tag. See **[Track spend by cost code with project tags](https://support.claude.com/en/articles/18251257-track-spend-by-project-with-tags)**. Tag names and values are visible to all users in your organization, so keep sensitive information out of them.

Once your project is set up, you can initiate chats with Claude within the project.

## Add content to project knowledge

You'll find the project knowledge base on the right side of your project's main page. Anything you upload to this space will be used across all of your chats within that project.

### Add content to your project knowledge base

1. Click on the "+" button to add content to the project.

2. Upload relevant documents, text files, or code snippets.

3. Claude will process this information and use it as context in your chats within the project.

4. If you are using a paid Claude plan, when your project knowledge approaches the context window limit, **[Claude will automatically enable RAG mode to expand your project's capacity](https://support.anthropic.com/en/articles/11473015-retrieval-augmented-generation-rag-for-projects)**.

### Add project instructions to your project knowledge base

1. Click on "Set project instructions."

2. Add instructions for how you'd like Claude to behave and respond and click "Save instructions."

3. Claude will use these instructions for all the chats within the project.

**Note:** Context is not shared across chats within a project unless the information is added into the project knowledge base.

---

## Share projects

If you're on a Team or Enterprise plan, you can share projects with other users in your organization, unless your admin has turned off project sharing. See **[If you can't share projects](https://support.claude.com/en/articles/9519189-manage-project-visibility-and-sharing#h_d5a68ef397)** for what to expect.

### To share a project

1. Open the project you want to share.

2. Click the "Share project" button to the right of the project name.

3. Add individual members using their name or email address, or copy and paste a list of email addresses for bulk sharing.

4. Select the appropriate permission level for each member:

  - **Can view:** Members can see project contents, knowledge, and instructions, and chat within the project, but cannot edit it.

  - **Can edit:** Members can modify project instructions and knowledge, update member settings, add project tags (beta) on Enterprise plans, and actively contribute to the project.

5. Click "Share" to send invitations.

### Manage shared project access

- **To change permissions:** Open the sharing menu and select a new role for the member.

- **To view who has access:** The sharing menu shows all current members and their permission levels.

- **To remove access:** The project creator can click on the member's current role and select "Remove access."

### Find shared projects

Your **[Projects page](https://claude.ai/projects)** has three tabs: "Your projects," "Organization," and "Shared with you." "Your projects" lists the projects you created, and "Organization" lists projects that other members have shared with your organization. If you can't find a project, check all three tabs.

---

## Star projects for quick access

Starring a project allows for quick access from your projects and chats list, visible when hovering over the left side of your account. You can star a project from two different areas:

### From the “Projects” page

1. Locate the project on the “Projects” page.

2. Click on the three dots ("..." button) on the upper right corner of the project.

3. Select "Star" from the menu that appears.

### From the project

1. Open the relevant project.

2. Click on the star icon in the upper right corner.

3. The project will now appear in your starred items in the left side panel of your account.

---

## How to move chats into projects

You can move a standalone chat into a project by clicking on the dropdown arrow next to the chat name, then “Add to project”:

![](https://downloads.intercomcdn.com/i/o/lupk8zyo/1784190248/0f19c8de18b494a27be252fdfaff/d4e7a5c5-25f5-4623-862b-c593d2dc0b39?expires=1795540500&amp;signature=0956686b6879f96ea633c5db6cf68d0de15c07f23e383296d89c4eb3ca05cb7e&amp;req=dScvEsh3nYNbUfMW1HO4zQABaGRpTqAQBSXNVFXQ%2FVGa7g04rasc%2FqKEnamd%0A31k46ZStrzkrzdrjNFE%3D%0A)

Browse or search for the correct project in the **Move chat** modal that appears, then click on it to move the chat.

![](https://downloads.intercomcdn.com/i/o/lupk8zyo/1784190951/34dc256ccd4c0cf74976f31062e6/55365cf2-059d-41b2-ac95-4b00c4389a76?expires=1795540500&amp;signature=03a69a5aa7df86fe4f6b3ec3fc430d1d8b046ba8514dfd3b50807b067ed3c132&amp;req=dScvEsh3nYhaWPMW1HO4zSMECyW1zwkEgYbpTjViBxB%2BVmb3JJdzJt8x8mw6%0AucbJwttnowwMWJK7%2FXM%3D%0A)

You can also remove chats from projects, or move them between projects, using the same dropdown menu within the chat:

![](https://downloads.intercomcdn.com/i/o/lupk8zyo/1784185682/8625eac15b9fa452f148a6c47250/c53a1bc4-a991-4684-a789-5447ed789d35?expires=1795540500&amp;signature=20b8a5a9b004b0728d94dd4a55c3dc9fbf516a3fbcadb4a6f8ad0126fdfa616f&amp;req=dScvEsh2mIdXW%2FMW1HO4zb6DufIpCkUPS2r1%2FGRlqOQtNda3yCkalb931Ir4%0AgWjvnMLdnMZEoUMo4io%3D%0A)

---

## Manage Claude’s memory in projects

Memory is on by default for Free, Pro, Max, and Ultra plans on the web, Claude Desktop, and Claude Mobile. On Team and Enterprise plans, owners control whether memory is available.

Each project has its own memory. While working in a project, Claude uses the project's memory alongside your memory from chats outside of projects, but not memory from other projects. New memory is saved to the project, and if you have memory turned on, Claude can reference it in chats outside of projects too. To keep a project's memory fully separate, turn off "Use account memory" under **Memory** on the project's page.

You can turn memory off for a single chat, inside or outside a project, by turning off "Memory" in the "+" menu before you send your first message. A project chat started this way doesn't use or add to the project's memory.

Refer to our article on chat search and memory for more information: **[What is Claude’s memory?](https://support.claude.com/en/articles/11817273-use-claude-s-chat-search-and-memory-to-build-on-previous-context#h_82126ebcc9)**

---

## How to archive projects

Archiving is a way to organize your projects and declutter your project list. It's particularly useful for completed projects or those you're not actively working on but may need to reference in the future.

**Important:** Archiving a project doesn't reset its sharing permissions or remove members. All members, permission levels, and project knowledge are preserved, and everything is restored exactly as it was when you unarchive the project. To revoke someone's access, remove them in the project's sharing settings.

Here's what you need to know about archiving:

- Archived projects will appear at the bottom of your main projects list.

- You can still access conversations from archived projects.

- There is no way to delete archived projects at this time (you must unarchive it first).

### To archive a project, follow these steps

1. Navigate to the project you want to archive.

2. Click on the three dots ("..." button) in the upper right corner.

3. Confirm that you want to archive the project.

### How to access archived projects

You can access an archived project in the archived projects tab on the **[Projects page](https://claude.ai/projects)**.

## How to unarchive a project

There are two ways to make archived project active again:

### From the archived projects tab

1. Locate the archived project.

2. Click on the three dots ("..." button) in the upper right corner.

3. Select "Unarchive" from the menu that appears.

### From the project

1. Navigate to the archived project.

2. Click on the three dots ("..." button) in the upper right corner.

3. Confirm that you want to unarchive the project.

---

## Delete projects

**Note:** It's not possible to delete archived projects. To see the option to delete an archived project, you must unarchive it first.

### From the “Projects” page

1. Locate the project on the **[Projects page](https://claude.ai/projects)**.

2. Click on the three dots ("..." button) on the upper right corner of the project.

3. Select "Delete" from the menu that appears.

4. Confirm deletion in the pop-up by clicking "Yes, delete."

### From the project

1. Navigate to the project

2. Click on the three dots ("..." button) next to the star.

3. Select "Delete."

4. Confirm deletion in the pop-up by clicking "Yes, delete."