Skip to main content

What is Anthropic’s policy for handling governmental requests for user information?

Trust and transparency are paramount values. Accordingly:

  1. Anthropic does not disclose information about customers or end users of our services in response to government requests except in accordance with valid legal process (eg., a validly issued subpoena or warrant). We will make an exception to this policy if we believe there is an emergency that may result in imminent physical harm or death, and providing such information without delay may avert that emergency.

  2. We evaluate each request to ensure that it’s legally valid, and we may reject requests that are overly broad or vague.

  3. We will also provide users notice if their data is requested, unless we believe we're legally prohibited from doing so, or other rare exceptions apply, including where a child is at risk of harm or in cases of emergency. In particular, if data is sought on an API or enterprise customer, we will generally ask the requester to contact our customer in the first instance.

Did this answer your question?