Skip to main content

Cost and usage reporting in the Claude Console

The Claude Console provides detailed cost and usage reporting to help you effectively manage your API usage and associated costs. This guide walks you through these features and how to use them.

Usage and Cost reporting is visible to the following user roles: Developer, Billing, and Admin. See Claude Console roles and permissions for more information.

Access cost and usage reports

Users with access can open these reports at the addresses below.

Usage reporting

The Usage page (platform.claude.com/usage) offers a detailed breakdown of your API usage across different models and API keys.

Key features

  • Detailed Breakdown: View usage data by model, date/time, and API key. Click into the bars on the bar chart for hour and minute granularity.

  • Flexible Filtering: Use selectors to choose specific models, months, or API keys

  • Visual Representation: A chart with input and output token counts.

  • Usage Statistics: See total input and output tokens for your selected filters.

  • Rate-Limited Requests: Review your requests that were blocked due to hitting rate limits.

  • Rate Limit Use: Visualizations of input and output tokens per minute compared with the overall ITPM or OTPM rate limit.

  • CSV Export: Download your usage data for further analysis or reporting.

How to use

  1. Select the Workspace you want to view (or choose "All Workspaces").

  2. Select the model you want to view (or choose "All Models").

  3. Choose the month you're interested in (or narrow to a specific month/day).

  4. Select an API key (or view data for all keys).

  5. The chart and statistics will update based on your selections.

  6. Use the export button to download a CSV of the displayed data.

Rate limit use

The Usage page also includes a separate section displaying rate limit use per-model for input and output tokens. You can click the dropdown in the upper left corner of this section to change the model and view related rate limit metrics. These visualizations can be used to determine when you’re hitting peak use for your organization, which specific rate limits need to be increased, and how you can increase your caching rate.

Rate Limit Use + Caching - Input Tokens: This chart displays the hourly maximum number of uncached input tokens per minute (ITPM) alongside your cache rate (i.e. the percentage of input tokens read from the cache) and your current ITPM rate limit.

Rate Limit Use - Output Tokens: This chart displays the hourly maximum number of output tokens per minute (OTPM) alongside your current OTPM rate limit.


Cost reporting

The Cost page (platform.claude.com/cost) helps you understand your spending across different models.

Key features

  • Model-Specific Data: View costs for individual models or all models combined.

  • Monthly Breakdown: See costs for specific months.

  • Daily Cost Chart: Visualize your spending over time.

  • Total Cost Statistics: Get an overview of your total spending for the selected period, including web search and code execution costs.

  • CSV Export: Download cost data for your records for further analysis.

How to use

  1. Choose the Workspace you want to view costs for (or select "All Workspaces").

  2. Choose the model you want to view costs for (or select "All Models").

  3. Select the month you're interested in.

  4. You can see the chart, token cost, and tool use costs, which will update based on your selections.

  5. Use the export button to download a CSV of the cost data.

Note: Currently, it's not possible to break down usage or cost by individual users.

Did this answer your question?