Skip to main content

Share artifacts

This article explains how to share an artifact, who can open it, and what people see when they do. It covers every plan and every place you make artifacts: in a chat, from a template, and in Claude Code.

Artifacts start private to you. Nothing is shared until you share it.

Sharing option

Free

Pro

Max

Ultra

Team

Enterprise

Share with anyone who has the link

✅

✅

✅

✅

✅

Share with everyone, or with specific people, in your organization

✅

✅

Share with groups

✅

Invite specific people by email (beta)

✅

✅

✅

✅

✅

Publish a legacy artifact (made in a chat)

✅

✅

✅

✅

Share a legacy artifact with "Share & copy link"

✅

✅

On Team and Enterprise plans, an owner decides whether users can share artifacts outside your organization. On Team plans, email invitations outside your organization start on. External sharing starts off, unless you created your Team by upgrading a Pro, Max, or Ultra account in place. Learn more in the Artifacts admin guide for Team and Enterprise plans.

Note: Live artifacts, which are Cowork artifacts made before August 19, 2026, have their own sharing rules. Learn more about using live artifacts in Claude Cowork.

Legacy artifacts show "Publish" or "Share & copy link" instead of "Share." To share those, see Publish or share a legacy artifact.


Share an artifact

  1. Open the artifact and click "Share."

  2. On Team and Enterprise plans, add people from your organization, and choose each one's access level. Enterprise plans can also add groups.

  3. Under Who has access, choose who else can open the artifact.

  4. Copy the link and send it.

Note: You can't change sharing settings in Claude for iOS or Claude for Android. Use Claude on the web or Claude Desktop.

Choose who has access

  • Pro, Max, and Ultra plans: "Only you" or "Anyone with the link." To give specific people access, invite them by email.

  • Team and Enterprise plans: "Only people invited," "Anyone at [your organization's name]," or "Anyone with the link." "Only you" shows when you haven't added anyone. "Anyone with the link" is available only when External sharing is on or an Owner has allowed that artifact individually. If it's grayed out, ask an Owner or Primary Owner.

Choose an access level

Access

What people can do

Viewer

Open the artifact and read its comments. People can also export most docs you share with them as Word, PDF, Markdown, HTML, or plain text. That includes people you invite from outside your organization.

Commenter

Everything in Viewer, plus add comments and download any files the artifact offers.

Editor

Everything in Commenter, plus make changes.


Invite people by email

Available in beta on Pro, Max, Ultra, Team, and Enterprise plans.

You can invite specific people by email to access an artifact. They sign in to Claude with the email address you used and open the artifact with the access you give them. Unlike "Anyone with the link," an invitation works only for the person you invite.

Before you invite someone

  • Who can invite: The artifact's owner. On Team and Enterprise plans, anyone who can edit the artifact can also invite people, including people invited from outside your organization. The owner is notified when someone else invites a person or changes an invited person's access.

  • Team and Enterprise plans: Email invitations outside your organization needs to be on in Organization settings > Artifacts. It's on by default on Team plans and off on Enterprise plans. If you don't see the option, ask an Owner or Primary Owner. On Enterprise plans, an Owner can turn on Email invitations within your parent organization instead, to allow invitations only to colleagues in your company's other organizations.

  • The invitee needs a Claude account with the email address you invited. If they don't have one, they need to create one with that address before they can open the artifact. Claude doesn't tell you whether or not they have an account.

  • Some artifacts can't be shared this way. The "Share" menu tells you when this applies:

    • Artifacts that connect to other websites

    • Artifacts with an uploaded file that's still being checked or didn't pass the check

Send an invitation

  1. Open the artifact and click "Share."

  2. In the field at the top of the Share menu (Add people, or Invite people by email on Pro, Max, and Ultra plans), type the person's email address.

  3. Select the Invite option that shows their address.

  4. Under Their access, choose "Viewer," "Commenter," or "Editor."

  5. Click "Invite."

On Team and Enterprise plans, if you type the address of someone in your organization, they're added to the artifact directly instead of getting an invitation.

Invite a colleague in another organization

Available in beta on Enterprise plans.

If your company has more than one organization under the same parent organization, an Owner can let you invite colleagues in the others, even when Email invitations outside your organization is off. If the steps here don't work, ask your admin whether Email invitations within your parent organization is on.

Follow the steps in Send an invitation, with two differences:

  • Type the full address. Colleagues in other organizations aren't suggested as you type. Use their work email address, at a domain your company has verified.

  • Check the label. When only this setting allows invitations, the Invite option reads "Within your parent organization" for an address at a domain your company has verified. Any other address is refused: "Your organization only allows inviting people with an email address at your company. Check the address, or ask your admin."

What your colleague does

They follow Open an artifact you were invited to, signed in with the address you invited. They also need to be signed in to an organization under the same parent organization. If they belong to more than one organization, or also have a personal account, they switch to the right one first. Otherwise they see "This invitation isn't available" or "Page not found."

Your colleague counts as someone invited from outside your organization in every other way, including the limit of 50 people per artifact. At any access level, they can duplicate most artifacts into their own organization, and removing their access doesn't remove that copy. See What people you invite can do. To comment, edit, or open a doc or sheet, they need Artifacts turned on in their own organization.

What people you invite can do

People you invite from outside your organization with "Editor" access can invite others, the same as people in your organization who can edit the artifact. The artifact’s owner is notified when someone else invites a person or changes an invited person's access. Parts of the artifact that use Claude or your connectors don't work for them. Docs are different: people you invite to a doc can ask their own Claude to work on it. Learn more about how people you invite can use Claude in a doc. People with "Editor" access can't delete the artifact, and they can upload only images and videos to it.

People you invite with “Commenter” or "Editor" access can comment, but they can't mention people, and they don’t get email notifications about comments. They can’t ask Claude in a comment, except in a doc, where people with "Editor" access can. They can't comment on a sheet, or on any artifact that's also shared with "Anyone with the link."

Manage people you've invited

In the artifact's Share menu, people you've invited appear under Invited from outside your organization, and pending invitations show when they expire. From there, you can change someone's access or remove them. Removing someone takes away their access right away.

If someone didn't get an invitation email because they didn't have a Claude account yet, ask them to create one with that address. Then remove the invitation and invite them again.

When access changes

  • Pending invitations expire after 30 days. Accepted invitations don't expire.

  • If you change who can open the artifact to "Only you": On Team and Enterprise plans, everyone you invited from outside your organization loses access, and their invitations are removed. On Pro, Max, and Ultra plans, people you invited keep their access.

  • If you delete the artifact: Everyone you invited loses access.

  • If the person who sent an invitation leaves your organization or loses edit access: Their pending invitations stop working. People who already accepted keep access until someone removes them.

  • If an owner turns off email invitations: People you invited can't open the artifact until the setting is turned back on. Accepted invitations aren't deleted, and pending ones still expire 30 days after they were sent. Colleagues you invited at a domain your company has verified keep access while they're signed in to another organization under your parent organization and Email invitations within your parent organization is on.

Limits

  • You can invite up to 50 people from outside your organization per artifact, counting pending and accepted invitations.

  • Invitation emails are in English.


Who can open a shared artifact

  • Who needs a Claude account: To open an artifact shared with them or with your organization, people sign in to Claude. Most artifacts shared with "Anyone with the link" open without a Claude account or sign-in. Docs and sheets open only for people signed in to Claude, who can only view them. Some other artifacts show part or all of their content only after the visitor signs in. Legacy artifacts have their own rules, described in Publish or share a legacy artifact.

  • Everyone in your organization: Only people signed in to your organization can open it.

  • Anyone with the link: Anyone who has the link can open it, including people outside your organization and, for most artifacts shared this way, people who aren't signed in to Claude. On Team and Enterprise plans, if an owner turns off External sharing, these links stop working until it's turned back on, unless an owner has allowed that artifact individually.

Artifacts that can't be shared outside your organization

  • By link: Artifacts that connect to other websites, and artifacts with an uploaded file that's still being checked or didn't pass the check, can't use "Anyone with the link."

  • By email invitation: See the list in Before you invite someone.

What people see when they open your artifact

  • Viewers use their own access. An artifact that pulls from connected apps uses the viewer's connections, not yours. If a viewer can't access a data source, that part of the artifact shows an error instead of your data. The exception is a Claude Data dashboard shared with live sharing (beta), which shows people in your organization results from your connection. Learn more in Get started with Claude Data.

  • Stored information can be shared. Some artifacts save information that everyone who opens them can see, like items in a shared tracker. Before you enter sensitive information, check whether the artifact uses shared storage.

  • People who only have the link see less. Someone who opens an "Anyone with the link" artifact from outside your organization, or without signing in, sees the artifact, but the parts that use connected apps or Claude don't work for them, and they can't see or add comments. If the artifact saves information, people outside your organization can read it once they sign in to Claude, but they can't change it. People who aren't signed in can't see that information, so an artifact that keeps most of its content there shows them little or nothing until they sign in. On Pro, Max, and Ultra plans, "outside your organization" means anyone other than you.

Important: Only open shared artifacts from people you trust. Treat someone else's artifact the way you'd treat a file from an unknown sender.


Stop sharing an artifact

To stop sharing an artifact, open it, click "Share," and under Who has access, choose "Only you" (Pro, Max, and Ultra) or "Only people invited" (Team and Enterprise). To remove someone you added, open their access level and select "Remove."

On Team and Enterprise plans, owners can also remove outside access to individual artifacts. Learn more in the Artifacts admin guide for Team and Enterprise plans.

When an artifact's creator leaves your organization

Artifacts shared with your organization stay shared after their creator leaves. On Enterprise plans, they stay on Explore only if someone turned on "Show on Explore," an owner added them, or they're featured. On Team plans, they stay on Explore. An owner or Admin can remove them.

To stop sharing an artifact, an Owner or Primary Owner can open Organization settings > Artifacts, find it by name under Published artifacts, and choose "Stop sharing with [organization name]" or "Delete" from its menu.

Legacy artifacts aren't listed there. Only the creator can unshare a legacy artifact, and it can't be transferred. You can add that person back with the same email address so that they can unshare it, or, on Enterprise plans, permanently delete the chat it was made in through the Compliance API.


Open an artifact you were invited to

  1. Open the email from Claude ([email protected]). It shows the email address of the person who invited you and what access you'll have.

  2. Click "View invitation" and sign in to Claude in a web browser with the address the invitation was sent to.

  3. Click "Accept and open."

To come back to the artifact later, open the link in the invitation email again or bookmark the artifact. If you were invited to a doc made with Claude Docs, you can ask Claude to work on it with you. Click "Start chat" at the top of the doc (the button reads "Chat" once you’ve started one). Claude can do some of what your access allows. What it reads becomes part of a chat in your account.

Report an invitation you didn't expect

Click "Report this invitation" in the email, or "Didn't expect this? Report this invitation" on the invitation page. Reporting declines the invitation, and the person who sent it isn't notified. After you report an invitation, that person can't invite you by email again.


Publish or share a legacy artifact

Legacy artifacts show "Publish" (Free, Pro, Max, and Ultra plans) or "Share & copy link" (Team and Enterprise plans) instead of "Share." Use the steps in this section for those artifacts.

Publish a legacy artifact on Free, Pro, Max, and Ultra plans

  1. Open the artifact you want to publish.

  2. Click "Publish."

  3. Copy the public link and send it.

Publishing adds the artifact to Artifacts (claude.ai/artifacts), so you can find it again outside the original chat.

Who can open a published chat artifact:

  • Anyone with the link can view and use it without a Claude account. They're asked to sign up only for features that use Claude.

  • People signed in on Free, Pro, Max, or Ultra plans can also copy and save it. Features that use Claude count toward their own usage limits.

  • If you published it before upgrading to Team, its public link keeps working after the upgrade.

Embed a published chat artifact

After you publish, click "Get embed code" to get code you can paste into another website. In the Allowed domains field, enter the websites that can embed your artifact, separated by commas.

Unpublish a chat artifact

Click "Unpublish" to revoke access to a published artifact.

Important: You can't publish an artifact again after you unpublish it. To share it later, you'll need to create a new artifact. Unpublishing also permanently deletes any personal and shared storage data the artifact used.

Share a chat artifact on Team and Enterprise plans

  1. Open the artifact you want to share.

  2. Click "Share."

  3. Click "Share & copy link."

Who can open it:

  • Users in your organization, signed in with their Team or Enterprise account.

  • People outside your organization can't open a link made with "Share & copy link," even when External sharing is on.

  • If the artifact was made in a project, viewers also need access to that project.

Important: When you share an artifact made in a chat, viewers also get access to the attachments and files in that chat. Check for sensitive documents before you share.

To unshare a chat artifact:

  1. Click "Share" in the upper right corner of the artifact.

  2. In the Artifact shared modal, click "Unshare."

If the person who created a chat artifact leaves your organization, see When an artifact's creator leaves your organization.


Learn more

Learn more about creating and working with artifacts. For organization settings that control sharing, see the Artifacts admin guide for Team and Enterprise plans. For Claude Code, see the artifacts documentation on Claude Code Docs.

Did this answer your question?