Skip to main content

Share artifacts

This article explains how to share an artifact, who can open it, and what people see when they do. It covers every plan and every place you make artifacts: in a chat, from a template, and in Claude Code.

Artifacts start private to you, and nothing is shared until you share it. You can't share home screen widgets (beta).

Sharing option

Free

Pro

Max

Ultra

Team

Enterprise

Share with anyone who has the link

✅*

✅

✅

✅

✅

✅

Share with everyone, or with specific people, in your organization

✅

✅

Share with groups

✅

Invite specific people by email (beta)

✅

✅

✅

✅

✅

Publish a legacy artifact (made in a chat)

✅

✅

✅

✅

Share a legacy artifact with "Share & copy link"

✅

✅

*For docs, slides, and sheets. Your account must be at least 30 days old.

On Team and Enterprise plans, an owner decides whether users can share artifacts outside your organization. On Team plans, email invitations outside your organization start on. External sharing starts off, unless you created your Team by upgrading a Pro, Max, or Ultra account in place. Learn more in the Artifacts admin guide for Team and Enterprise plans.

Note: Live artifacts, which are Cowork artifacts made before August 19, 2026, have their own sharing rules. Learn more about using live artifacts in Claude Cowork.

Legacy artifacts show "Publish" or "Share & copy link" instead of "Share." To share those, see Publish or share a legacy artifact.


Share an artifact

  1. Open the artifact and click "Share."

  2. On Team and Enterprise plans, add people from your organization, and choose each one's access level. Enterprise plans can also add groups.

  3. Under the list of people, open the menu that shows who can open the artifact (such as "Only you"), and choose who else can open it.

  4. Copy the link and send it.

Note: You can't change sharing settings in Claude for iOS or Claude for Android. Use Claude on the web or Claude Desktop.

Choose who has access

  • Free plan: "Only people invited" or "Anyone with the link," for docs, slides, and sheets. The menu reads "Only you" until you share the artifact.

  • Pro, Max, and Ultra plans: "Only people invited" or "Anyone with the link." The menu reads "Only you" until you share the artifact. To give specific people access, invite them by email.

  • Team and Enterprise plans: "Only people invited," "Anyone at [your organization's name]," or "Anyone with the link." "Only you" shows when you haven't added anyone. "Anyone with the link" is available only when External sharing is on or an Owner has allowed that artifact individually. If it's grayed out, ask an Owner or Primary Owner. If your organization has a HIPAA-ready configuration, Owners and Primary Owners can't turn this on.

Choose an access level

Access

What people can do

Viewer

Open the artifact and read its comments. On most artifacts, people in your organization can also download any files the artifact offers. People can also export most docs you share with them as Word, PDF, Markdown, HTML, or plain text. That includes people you invite from outside your organization.

Commenter

Everything in Viewer, plus add comments and download any files the artifact offers.

Contributor (Team and Enterprise plans only)

Change the artifact's data, but not the artifact itself. Available only for artifacts that store shared data.

Editor

Everything in Commenter, plus make changes.

On Team and Enterprise plans, if an artifact allows Contributors to upload files and is shared with "Anyone with the link," almost anyone signed in to your organization who has the link can upload, including people you added as Viewer or Commenter. People outside your organization can't upload as Contributors or open files that Contributors upload.

Invite people by email

Available in beta on Pro, Max, Ultra, Team, and Enterprise plans.

You can invite specific people by email to access an artifact. They sign in to Claude and open the artifact with the access you give them. Unlike "Anyone with the link," each invitation can be accepted by only one person.

Important: Anyone with the link in an invitation email can accept it with their own Claude account, including someone it's forwarded to. If your organization only allows invitations within your parent organization, only people in that parent organization can accept.

Before you invite someone

  • Who can invite: The artifact's owner. On Team and Enterprise plans, anyone who can edit the artifact can also invite people, including people invited from outside your organization. The owner is notified when someone else invites a person or changes an invited person's access.

  • Team and Enterprise plans: Email invitations outside your organization needs to be on in Organization settings > Artifacts. It's on by default on Team plans and off on Enterprise plans. If you don't see the option, ask an Owner or Primary Owner. On Enterprise plans, an Owner can turn on Email invitations within your parent organization instead, to allow invitations only to colleagues in your company's other organizations. If your organization has a HIPAA-ready configuration, Owners and Primary Owners can't turn on either setting.

  • The invitee needs a Claude account. They can accept with their existing Claude account, even if it uses a different email address. Claude doesn't tell you whether or not they have an account.

  • Some artifacts can't be shared this way. The "Share" menu tells you when this applies:

    • Artifacts that connect to other websites

    • Artifacts with an uploaded file that's still being checked or didn't pass the check

Send an invitation

  1. Open the artifact and click "Share."

  2. In the field at the top of the Share menu (Add people, or Invite people by email on Pro, Max, and Ultra plans), type the person's email address.

  3. Select the Invite option that shows their address.

  4. Under Their access, choose "Viewer," "Commenter," or "Editor."

  5. Click "Invite."

On Team and Enterprise plans, if you type the address of someone in your organization, they're added to the artifact directly instead of getting an invitation.

Invite a colleague in another organization

Available in beta on Enterprise plans.

If your company has more than one organization under the same parent organization, an Owner can let you invite colleagues in the others, even when Email invitations outside your organization is off. If the steps here don't work, ask your admin whether Email invitations within your parent organization is on.

Follow the steps in Send an invitation, with two differences:

  • Type the full address. Colleagues in other organizations aren't suggested as you type. Use their work email address, at a domain your company has verified.

  • Check the label. When only this setting allows invitations, the Invite option reads "Within your parent organization" for an address at a domain your company has verified. Any other address is refused: "Your organization only allows inviting people with an email address at your company. Check the address, or ask your admin."

What your colleague does

They follow Open an artifact you were invited to, signed in with an email address at a domain your company has verified. They also need to be signed in to an organization under the same parent organization. If they belong to more than one organization, or also have a personal account, they switch to the right one first. Otherwise they see "This invitation isn't available" or "Page not found."

Your colleague counts as someone invited from outside your organization in every other way, including the limit of 50 people per artifact. At any access level, they can duplicate most artifacts into their own organization, and removing their access doesn't remove that copy. See What people you invite can do. To comment, edit, or open a doc or sheet, they need Artifacts turned on in their own organization.

What people you invite can do

People you invite from outside your organization with "Editor" access can invite others, the same as people in your organization who can edit the artifact. The artifact’s owner is notified when someone else invites a person or changes an invited person's access. Parts of the artifact that use Claude may not work for them, and parts that use your connectors don't. Docs and sheets are different: people you invite to a doc or sheet can ask their own Claude to work on it, within the access you gave them. Learn more about how people you invite can use Claude in a doc. People with "Editor" access can't delete the artifact, and they can upload only images and videos to it.

People you invite with “Commenter” or "Editor" access can comment, but they can't mention people, and they don’t get email notifications about comments. They can’t ask Claude in a comment, except in a doc, where people with "Editor" access can. They can't comment on a sheet, or on any artifact that's also shared with "Anyone with the link."

Manage people you've invited

In the artifact's Share menu, people you've invited appear under Guests on Team and Enterprise plans. On Pro, Max, and Ultra plans, they're usually listed right after you. Invitations that haven't been accepted yet appear under Pending invites. To see when one expires, point at it or move to it with the keyboard. In the same menu, you can change someone's access or remove them. Removing someone takes away their access right away.

People don't need a Claude account to get an invitation email. If someone didn't get one, they may have unsubscribed, an earlier email to their address may have bounced, or a daily sending limit may have been reached.

When access changes

  • Pending invitations expire after 30 days. Accepted invitations don't expire.

  • If you change who can open the artifact to "Only people invited": People you invited keep their access until you remove them.

  • If you delete the artifact: Everyone you invited loses access.

  • If the person who sent an invitation leaves your organization or loses edit access: Their pending invitations stop working. People who already accepted keep access until someone removes them.

  • If an owner turns off email invitations: People you invited can't open the artifact until the setting is turned back on. Accepted invitations aren't deleted, and pending ones still expire 30 days after they were sent. Colleagues you invited at a domain your company has verified keep access while they're signed in to another organization under your parent organization and Email invitations within your parent organization is on.

Limits

  • You can invite up to 50 people from outside your organization per artifact, counting pending and accepted invitations.

  • Invitation emails are in English.


Who can open a shared artifact

  • Who needs a Claude account: To open an artifact shared with them or with your organization, people sign in to Claude. Most artifacts shared with "Anyone with the link" open without a Claude account or sign-in. Most docs created after 4 PM PT on December 14, 2026 do too. Older docs and all sheets open only for people signed in to Claude. Anyone with the link can only view a doc or sheet, and people who aren't signed in won't see comments, charts, diagrams, or some other parts. Some other artifacts show part or all of their content only after the visitor signs in. Legacy artifacts have their own rules, described in Publish or share a legacy artifact.

  • Everyone in your organization: Only people signed in to your organization can open it.

  • Anyone with the link: Anyone who has the link can open it, including people outside your organization and, for most artifacts shared this way, people who aren't signed in to Claude. On Team and Enterprise plans, if an owner turns off External sharing, these links stop working until it's turned back on, unless an owner has allowed that artifact individually.

Artifacts that can't be shared outside your organization

  • By link: Artifacts that connect to other websites, and artifacts with an uploaded file that's still being checked or didn't pass the check, can't use "Anyone with the link."

  • By email invitation: See the list in Before you invite someone.

What people see when they open your artifact

  • Viewers use their own access. An artifact that pulls from connected apps uses the viewer's connections, not yours. If a viewer can't access a data source, that part of the artifact shows an error instead of your data. The exception is a Claude Data dashboard shared with live sharing, which shows people in your organization results from your connection. Learn more in Get started with Claude Data.

  • Stored information can be shared. Some artifacts save information that everyone who opens them can see, like items in a shared tracker. Before you enter sensitive information, check whether the artifact uses shared storage.

  • People who only have the link see less. Someone who opens an "Anyone with the link" artifact from outside your organization, or without signing in, sees the artifact, but the parts that use connected apps or Claude don't work for them, and they can't see or add comments. If the artifact saves information, people outside your organization can read it once they sign in to Claude, but they can't change it. People who aren't signed in can't see that information, so an artifact that keeps most of its content there shows them little or nothing until they sign in. On Pro, Max, and Ultra plans, "outside your organization" means anyone other than you.

Important: Only open shared artifacts from people you trust. Treat someone else's artifact the way you'd treat a file from an unknown sender.


Stop sharing an artifact

To stop sharing an artifact, open it and click "Shared" (once an artifact is shared, its "Share" button reads "Shared"). Next to "Copy link," open the menu that shows who can open the artifact, and choose "Only people invited." If you haven't invited anyone, it then reads "Only you."

People you've added or invited keep their access until you remove them. To remove someone, open their access level and select "Remove." With a keyboard, press Tab to reach "Remove." Deleting the chat where you made the artifact may not stop sharing it. To be sure, delete the artifact.

On Team and Enterprise plans, owners can also remove outside access to individual artifacts. Learn more in the Artifacts admin guide for Team and Enterprise plans.

When an artifact's creator leaves your organization

Artifacts shared with your organization stay shared after their creator leaves. On Enterprise plans, they stay on Explore only if someone turned on "Show on Explore," an owner added them, or they're featured. On Team plans, any that were showing stay on Explore. An owner or Admin can remove them.

To stop sharing an artifact, an Owner or Primary Owner can open Organization settings > Artifacts, find it by name under Published artifacts, and choose "Stop sharing with [organization name]" or "Delete" from its menu.

Legacy artifacts aren't listed there. Only the creator can unshare a legacy artifact, and it can't be transferred. You can add that person back with the same email address so that they can unshare it, or, on Enterprise plans, permanently delete the chat it was made in through the Compliance API.


Open an artifact you were invited to

  1. Open the email from Claude ([email protected]). It shows the email address of the person who invited you and what access you'll have.

  2. Click "View invitation" and sign in to your existing Claude account in a web browser, even if it uses a different email address. If you see "This invitation isn't available," sign in with the address the invitation was sent to.

  3. Click "Accept and open," or "Accept with this account" if you're signed in with a different address.

To come back to the artifact later, open the link in the invitation email again or bookmark the artifact. If you were invited to a doc made with Claude Docs or a sheet made with Claude Sheets, you can ask Claude to work on it with you. Click "Start chat" at the top of the doc or sheet (the button reads "Chat" once you've started one). Claude can do some of what your access allows. What it reads becomes part of a chat in your account. For a sheet, the button isn't in Claude Mobile, so open the sheet in a browser.

Report an invitation you didn't expect

Sign in with the address the invitation was sent to. Then click "Report this invitation" in the email, or "Didn't expect this? Report this invitation" on the invitation page. Reporting declines the invitation and blocks further invitations from that person. They aren't notified.

If you're signed in with a different address, report the invitation from the invitation page. This blocks that person's invitations to the account you're using, but it doesn't decline this one, so it can still be accepted.


Publish or share a legacy artifact

Legacy artifacts show "Publish" (Free, Pro, Max, and Ultra plans) or "Share & copy link" (Team and Enterprise plans) instead of "Share." Use the steps in this section for those artifacts.

Publish a legacy artifact on Free, Pro, Max, and Ultra plans

  1. Open the artifact you want to publish.

  2. Click "Publish."

  3. Copy the public link and send it.

Publishing adds the artifact to Artifacts or your library (claude.ai/artifacts), so you can find it again outside the original chat.

Who can open a published chat artifact:

  • Anyone with the link can view and use it without a Claude account. They're asked to sign up only for features that use Claude.

  • People signed in on Free, Pro, Max, or Ultra plans can also copy and save it. Features that use Claude count toward their own usage limits.

  • If you published it before upgrading to Team, its public link keeps working after the upgrade.

Embed a published chat artifact

After you publish, click "Get embed code" to get code you can paste into another website. In the Allowed domains field, enter the websites that can embed your artifact, separated by commas.

Unpublish a chat artifact

Click "Unpublish" to revoke access to a published artifact.

Important: You can't publish an artifact again after you unpublish it. To share it later, you'll need to create a new artifact. Unpublishing also permanently deletes any personal and shared storage data the artifact used.

Share a chat artifact on Team and Enterprise plans

  1. Open the artifact you want to share.

  2. Click "Share."

  3. Click "Share & copy link."

Who can open it:

  • Users in your organization, signed in with their Team or Enterprise account.

  • People outside your organization can't open a link made with "Share & copy link," even when External sharing is on.

  • If the artifact was made in a project, viewers also need access to that project.

Important: When you share an artifact made in a chat, viewers also get access to the attachments and files in that chat. Check for sensitive documents before you share.

To unshare a chat artifact:

  1. Click "Share" in the upper right corner of the artifact.

  2. In the Artifact shared modal, click "Unshare."

If the person who created a chat artifact leaves your organization, see When an artifact's creator leaves your organization.


Learn more

Learn more about creating and working with artifacts. For organization settings that control sharing, see the Artifacts admin guide for Team and Enterprise plans. For Claude Code, see the artifacts documentation on Claude Code Docs.

Did this answer your question?