# Install Claude for Android

## Install the Claude for Android app

You can install the Claude app onto your device by navigating to the Play Store and searching for "Claude by Anthropic," or by navigating directly to our **[Play Store listing](https://play.google.com/store/apps/details?id=com.anthropic.claude)**. Click on “Install” from the app listing to prompt your download.

## Why can’t I find Claude for Android in the Play Store?

If you’re unable to locate Claude for Android in your Play Store, you may be located in an **[unsupported region](https://support.claude.com/en/articles/8461763)**, using an unsupported device, or using an unsupported version of Android.

## What versions of Android are supported?

We currently support Android 8.0 Oreo and above.

## Uninstall the Claude for Android app

To uninstall the Claude app from your Android device, hold down on the app from your screen until you see the menu options. Click on "App Info." From the next series of options, select "Uninstall."

Note that if you have an active paid subscription and would like to uninstall the app, your subscription will not be automatically canceled. To cancel your subscription, follow the instructions here: **[Cancel your Pro, Max, or Ultra subscription on Claude for Android](https://support.claude.com/en/articles/8325617-cancel-your-pro-or-max-subscription#h_916bc20742)**.