Skip to main content

How do I sign up for Claude Pro on Claude for Android?

To sign up for Claude Pro on Claude for Android:

  1. Open the app, then open the side menu.

  2. Tap the gear (or your initials or photo) at the bottom.

  3. In Settings, tap “Upgrade” on the “Want more Claude?” card, then tap “Pro.” If you see a “Claude Pro” card instead, tap the button on it that starts with “Get Pro plan” and go to step 5.

  4. Choose monthly or annual billing, then tap “Get Pro plan.”

  5. Follow the payment instructions to complete your in-app purchase.

Did this answer your question?