Skip to main content

API key best practices: keep your keys safe and secure

API keys enable access to the Claude API, but they can pose significant security risks if not handled properly. Your API key is a digital key to your account. Much like a credit card number, if someone obtains and uses your API key, they incur charges on your behalf. This article outlines best practices for managing API keys to ensure they remain secure and prevent unauthorized access and charges to your Claude Console account.

Common risks and vulnerabilities

One of the most frequent causes of API key leaks is accidental exposure in public code repositories or third-party tools. Developers often inadvertently commit plaintext API keys to public GitHub repositories or input them into third party tools, which can lead to unauthorized access and potential abuse of the associated accounts.

Best practices for API key security

1. Never share your API key

  • Keep it confidential: Just as you wouldn't share your personal password, don't share your API key. If someone needs access to the Claude API, they should obtain their own key.

  • Don’t share your key in public forums: Don't include your API key in public discussions, emails, or support tickets, even between you and Anthropic.

  • Exercise caution with third-party tools: Consider that when you upload your API key to third-party tools or platforms (such as an web-based IDE, Cloud Provider, or CI/CD platform), you are giving the developer of that tool access to your Claude Console account. If you don’t trust their reputation, don’t trust them with your API key.

    • When using a third-party provider, always add your API key as an encrypted secret. Never include it directly in your code or configuration files.

2. Monitor usage and logs closely

We recommend regularly reviewing the Logs page (platform.claude.com/logs) and the Usage page (platform.claude.com/usage) for your API keys in the Console.

  • For custom rate limit API orgs: Set spend limits on the Billing page (platform.claude.com/settings/billing) and workspace rate limits on the Rate limits page (platform.claude.com/usage/limits).

    • These limits act as a safeguard against unexpected usage due to leaked keys or errant scripts.

  • For standard rate limit API orgs: Turn on and configure auto-reload on the Billing page (platform.claude.com/settings/billing).

    • This feature allows you to set a threshold at which your account will automatically charge the card on file to replenish usage credits.

      • Carefully consider auto-reload limits. While they ensure continuous service, they also act as a safeguard against unexpected high usage that could result from leaked keys or mistakes in your code.

3. Handle API keys securely with environment variables and secrets

A best practice for safely handling API keys is to use environment variables to securely inject and share environment variables. When you deploy your application to a cloud environment, you can use their secret management solution to securely pass the API key to your application via an environment variable without inadvertently sharing your API key.

If you are storing secrets locally using dotenv, you must add your .env files to your source control ignore file (e.g., .gitignore for git) to prevent inadvertently distributing sensitive information publicly. In cloud environments, prefer encypted secret storage instead of dotenv files.

Python example:

1. Create a .env file in your project directory.

2. Add your API key to the .env file:

ANTHROPIC_API_KEY=your-api-key-here

3. Install the python-dotenv package:

pip install python-dotenv

4. Load the API key in your Python script:

from dotenv import load_dotenv

import os

load_dotenv()
my_api_key = os.getenv("ANTHROPIC_API_KEY")

5. If you are deploying your application to a cloud hosting environment, refer to your cloud provider’s documentation on how to add your Claude API Key and share it with your application (AWS, GCP, Azure, Vercel, Heroku). Some providers offer multiple ways to securely inject environment variables into your app.

4. Rotate API keys regularly

Regularly rotate your API keys on a consistent schedule (for example, every 90 days) by creating new ones and deactivating old ones. This routine helps minimize potential risks if a key is ever compromised.

5. Use separate keys for different purposes

If possible, use different API keys for development, testing, and production environments. This way, you can correlate your usage to different internal use cases. If your API Key is compromised, this allows you to quickly disable just that use case and limit any potential damage.

6. Scan repositories for secrets

Regularly check your source control repositories for accidentally committed secrets.

By incorporating regular secret scanning into your development workflow, you can catch and prevent the accidental exposure of API keys and other sensitive information in your code repositories.

7. Use a secure Key Management System (KMS)

As organizations scale and the number of API keys and other secrets increases, managing these sensitive credentials securely becomes more challenging. This is where Key Management Systems (KMS) come into play. A KMS provides a centralized solution for storing, accessing, and managing secret keys, including API keys.

Benefits of using a KMS

  1. Centralized Security: Store all your secrets in one secure, encrypted location.

  2. Access Control: Implement fine-grained access controls to determine who can view or use specific keys.

  3. Audit Trails: Track all access and changes to your secrets for compliance and security purposes.

  4. Key Rotation: Easily rotate keys on a regular basis to enhance security.

  5. Integration: Many KMS solutions integrate with popular cloud platforms and development tools.

Anthropic's partnership with GitHub for API key protection

Anthropic has partnered directly with GitHub to provide an extra layer of protection for our users through GitHub's Secret scanning partner program. This partnership offers proactive security measures to prevent the misuse of accidentally exposed API keys:

  • GitHub actively scans public repositories for exposed Claude API keys.

  • If a Claude API key is detected in a public GitHub repository, GitHub immediately notifies Anthropic.

  • To prevent potential abuse, Anthropic automatically deactivates the exposed API key.

  • The affected user receives a detailed email notification from Anthropic about the incident.

What should I do if I suspect my API key has been compromised?

If you suspect that your API key may be compromised, we recommend revoking the key immediately. You can do so by logging into your Claude Console account, going to the API keys page (platform.claude.com/settings/keys), clicking the menu (i.e. the three horizontal dots) next to the key in question, and selecting "Delete API key."

Refer to this article for more information: What should I do if I suspect my API key has been compromised?

API key security is an ongoing process that requires vigilance and regular review of your security measure. By following these best practices, you can significantly reduce the risk of API key leaks and unauthorized access.

Did this answer your question?