Skip to main content

API key best practices: keep your keys safe and secure

API keys enable access to the Claude API, but they can pose significant security risks if not handled properly. Your API key is a digital key to your account. Much like a credit card number, if someone obtains and uses your API key, they incur charges on your behalf. This article outlines best practices for managing API keys to ensure they remain secure and prevent unauthorized access and charges to your Claude Console account.

Common risks and vulnerabilities

One of the most frequent causes of API key leaks is accidental exposure in public code repositories or third-party tools. Developers often inadvertently commit plaintext API keys to public GitHub repositories or input them into third party tools, which can lead to unauthorized access and potential abuse of the associated accounts.

Best practices for API key security

1. Never share your API key

  • Keep it confidential: Just as you wouldn't share your personal password, don't share your API key. If someone needs access to the Claude API, they should obtain their own key.

  • Don’t share your key in public forums: Don't include your API key in public discussions, emails, or support tickets, even between you and Anthropic.

  • Exercise caution with third-party tools: Consider that when you upload your API key to third-party tools or platforms (such as an web-based IDE, Cloud Provider, or CI/CD platform), you are giving the developer of that tool access to your Claude Console account. If you don’t trust their reputation, don’t trust them with your API key.

    • When using a third-party provider, always add your API key as an encrypted secret. Never include it directly in your code or configuration files.

2. Monitor usage and logs closely

We recommend regularly reviewing the Logs page (platform.claude.com/logs) and the Usage page (platform.claude.com/usage) for your API keys in the Console.

  • For custom rate limit API orgs: Set spend limits on the Spend limits page (platform.claude.com/spending/spend-limits) and workspace rate limits on the Rate limits page (platform.claude.com/spending/rate-limits).

    • These limits act as a safeguard against unexpected usage due to leaked keys or errant scripts.

  • For standard rate limit API orgs: Turn on and configure auto-reload on the Billing page (platform.claude.com/spending/billing).

    • This feature allows you to set a threshold at which your account will automatically charge the card on file to replenish usage credits.

      • Carefully consider auto-reload limits. While they ensure continuous service, they also act as a safeguard against unexpected high usage that could result from leaked keys or mistakes in your code.

3. Handle API keys securely with environment variables and secrets

A best practice for safely handling API keys is to use environment variables to securely inject and share environment variables. When you deploy your application to a cloud environment, you can use their secret management solution to securely pass the API key to your application via an environment variable without inadvertently sharing your API key.

If you are storing secrets locally using dotenv, you must add your .env files to your source control ignore file (e.g., .gitignore for git) to prevent inadvertently distributing sensitive information publicly. In cloud environments, prefer encypted secret storage instead of dotenv files.

Python example:

1. Create a .env file in your project directory.

2. Add your API key to the .env file:

ANTHROPIC_API_KEY=your-api-key-here

3. Install the python-dotenv package:

pip install python-dotenv

4. Load the API key in your Python script:

from dotenv import load_dotenv

import os

load_dotenv()
my_api_key = os.getenv("ANTHROPIC_API_KEY")

5. If you are deploying your application to a cloud hosting environment, refer to your cloud provider’s documentation on how to add your Claude API Key and share it with your application (AWS, GCP, Azure, Vercel, Heroku). Some providers offer multiple ways to securely inject environment variables into your app.

4. Rotate API keys regularly

Regularly rotate your API keys on a consistent schedule (for example, every 90 days) by creating new ones and deactivating old ones. This routine helps minimize potential risks if a key is ever compromised.

5. Use separate keys for different purposes

If possible, use different API keys for development, testing, and production environments. This way, you can correlate your usage to different internal use cases. If your API Key is compromised, this allows you to quickly disable just that use case and limit any potential damage.

6. Scan repositories for secrets

Regularly check your source control repositories for accidentally committed secrets.

By incorporating regular secret scanning into your development workflow, you can catch and prevent the accidental exposure of API keys and other sensitive information in your code repositories.

7. Use a secure Key Management System (KMS)

As organizations scale and the number of API keys and other secrets increases, managing these sensitive credentials securely becomes more challenging. This is where Key Management Systems (KMS) come into play. A KMS provides a centralized solution for storing, accessing, and managing secret keys, including API keys.

Benefits of using a KMS

  1. Centralized Security: Store all your secrets in one secure, encrypted location.

  2. Access Control: Implement fine-grained access controls to determine who can view or use specific keys.

  3. Audit Trails: Track all access and changes to your secrets for compliance and security purposes.

  4. Key Rotation: Easily rotate keys on a regular basis to enhance security.

  5. Integration: Many KMS solutions integrate with popular cloud platforms and development tools.

Anthropic's partnership with GitHub for API key protection

Anthropic has partnered directly with GitHub to provide an extra layer of protection for our users through GitHub's Secret scanning partner program. This partnership offers proactive security measures to prevent the misuse of accidentally exposed API keys:

  • GitHub actively scans public repositories for exposed Claude API keys.

  • If a Claude API key is detected in a public GitHub repository, GitHub immediately notifies Anthropic.

  • To prevent potential abuse, Anthropic automatically deactivates the exposed API key.

  • The affected user receives a detailed email notification from Anthropic about the incident. If you get this email, delete that key instead of turning it back on, create a new one, and update any apps that used it.

What should I do if I suspect my API key has been compromised?

If you suspect that your API key may be compromised, we recommend revoking the key immediately. You can do so by logging into your Claude Console account, going to the API keys page (platform.claude.com/settings/keys), clicking the menu (i.e. the three horizontal dots) next to the key in question, and selecting "Delete API key."

Refer to this article for more information: What should I do if I suspect my API key has been compromised?

API key security is an ongoing process that requires vigilance and regular review of your security measure. By following these best practices, you can significantly reduce the risk of API key leaks and unauthorized access.

Did this answer your question?