Skip to main content

Can you delete data that I sent via Team and Enterprise plans?

This article is about our commercial products such as Claude for Work and the Anthropic API. For our consumer products such as Claude Free, Pro, Max and when accounts from those plans use Claude Code, see here.

While using Team and Enterprise plans, prompts and conversations in the product are maintained so you can see your conversation history in the product. You can delete your chats to remove them from your visible history.

We also retain data in our backend systems as described here.

Read more here about deleting data sent via API.

Enterprise plan customers can also set custom retention timelines for their organization’s data.

Did this answer your question?