Skip to main content

Create and manage Workspaces in the Claude Console

This guide will walk you through the process of creating, editing, and managing Workspaces in your Claude Console organization.

What are Workspaces?

Workspaces are collaborative spaces within Console organizations where teams can separate API resources by use case.

If you need to create a fully separate organization with its own members, billing, and Workspaces, see Creating a separate Console organization below.

How to create a new Workspace

Note: Only Organization Admins can create new Workspaces.

  1. Log in to your Claude Console account.

  2. Go to the Workspaces page (platform.claude.com/settings/workspaces).

  3. Click "Create workspace." The Create workspace page opens (platform.claude.com/settings/workspaces/new).

  4. Enter a name for your new Workspace, and select a color. The color helps you identify your Workspace in the Claude Console.

  5. Click "Create workspace" to finalize the new Workspace.

Your new Workspace will now appear in the list of Workspaces.

Note: You are limited to 100 workspaces per organization.

Edit Workspace settings

  1. From the Workspaces list, click on the ellipsis next to the Workspace you want to edit.

  2. Select “Edit details."

  3. You can modify the following settings:

    • Workspace Name

    • Color

  4. After making your changes, click "Save" to apply them.

Note: You can’t rename the default Workspace or change its color, and you can’t archive or delete it.

Add members to a Workspace

Note: You must add members to your Console organization by following these instructions before you can add them to a Workspace.

  1. Go to the Members page (platform.claude.com/settings/members).

  2. Click "Add to workspace."

  3. Select the Workspace, the organization member to add, and their Workspace role.

  4. Click "Add to workspace" to confirm.

Note: Organization Admins are automatically added as Workspace Admin to every Workspace. Organization Billing role holders are automatically granted ability to see cost, usage, and limit values for all Workspaces, but can be upgraded to the Organization Admin role.

Delete members from a Workspace

  1. Go to the Members page (platform.claude.com/settings/members) and select the Workspace from the Workspace dropdown menu. If the menu shows "All," removing a member removes them from your organization instead.

  2. At the end of the member's row, open the "More actions" menu (three dots) and select "Remove member."

  3. Click "Remove" to confirm.

Note: Organization members with Admin and Billing roles are automatically granted permissions on all Workspaces and cannot be removed from Workspaces.

Manage API Keys in a Workspace

  1. Go to the API keys page (platform.claude.com/settings/keys).

  2. Select the Workspace from the Workspace dropdown menu to list only its keys.

  3. To create a new API key for this Workspace:

    • Click "Create key"

    • Give the key a descriptive name

    • Click "Create key"

  4. To revoke an existing API key:

    • Find the key in the list

    • Click the ellipsis next to it

    • Select "Disable API key" or “Delete API key”

      • Note: Deleting an API key is a permanent action and cannot be undone.

    • Confirm the action

Note: Workspace keys are legacy and work only in the Workspace where they were created. Personal and service account keys are scoped either to one Workspace or to the organization, and an organization-scoped key works in several Workspaces.

Set Workspace rate limits

  1. Go to the Rate limits page (platform.claude.com/usage/limits) and select the Workspace from the Workspace dropdown menu.

  2. Click "Edit" next to a model to set its limits.

  3. Set a limit for each model tier and limit type by clicking "Edit" next to each option.

  4. Workspace limits can be reset to the organization rate limit by selecting a model, leaving all the fields blank in the Edit workspace rate limits modal, and clicking "Save."

Note: Anthropic always evaluates all applicable limiters—at the Workspace and Organization level—for every request. In other words, if the Workspace limits are unset, Organization limits still apply.

Set Workspace spend limits or notifications

  1. Go to the Workspaces page (platform.claude.com/settings/workspaces) and select the Workspace.

  2. In the panel that opens, click "Spend limits."

  3. Choose one of the following:

    • Select "Change limit" under Monthly limit to set a specific spend limit for this Workspace.

      • Note: You can only set a spend limit that is lower than your organization’s limit. If unset, your spend limit defaults to the organization’s limit. You can’t set a spend limit for the default Workspace.

    • Select "+ Add notification" under Email notification to set up an email notification when the Workspace spend reaches a specific amount.

View Workspace usage and costs

Go to the Usage page (platform.claude.com/usage) or the Cost page (platform.claude.com/cost).

Archive a Workspace

If you no longer need a Workspace but want to retain its historical data:

  1. Navigate to the Workspaces page.

  2. Click the ellipsis next to the Workspace you would like to archive.

  3. Confirm that you want to archive the Workspace.

Note: Archiving a Workspace will archive all API keys in the Workspace. This action cannot be undone.

Manage the Default Workspace

Go to the API keys page (platform.claude.com/settings/keys) and select "Default" from the Workspace dropdown menu.


Create a separate Console organization

A single email address can create only one Console organization. If you've already created an organization with your email, signing up again routes you back to that organization instead of starting a new one. You can still be invited to other organizations and switch between them on the same email, but you can only create one yourself.

When you need a separate organization

You might need a fully separate organization for a different legal entity or for separate billing. A separate organization is independent of your existing one, with its own members, billing, and Workspaces.

To create a new organization, sign up with a work email address that isn't already registered with Anthropic.

How to create a new organization

The person who will own the new organization should complete these steps. Whoever signs up becomes the organization's Primary Owner.

  1. Sign up with a work email address, using “Continue with Google” or “Continue with email.” If your domain uses single sign-on, you’ll also see “Continue with SSO.”

  2. Verify the email address using the link sent to that inbox.

  3. Complete the organization details form, including organization name, entity type, country, and intended use, then choose "Complete setup."

The new organization is created automatically with a default Workspace, and the person who signed up is taken to the Console for that organization.

After setup

The Primary Owner can:

  • Invite members and assign roles (such as Admin, Billing, and Developer) on the Members page (platform.claude.com/settings/members).

  • Add a payment method on the Billing page (platform.claude.com/settings/billing).

Did this answer your question?