# What is the Enterprise plan?

The **[Enterprise plan](https://claude.com/solutions/enterprise)** is designed for organizations that need advanced security, compliance controls, and scalable AI across their teams. It includes everything in the **[Team plan](https://support.claude.com/en/articles/9266767-what-is-the-team-plan)**, plus additional security and compliance features. Enterprise plan pricing works differently than Team plans: the seat fee covers access only, and all usage is billed separately at API rates.

For more information on Enterprise plan pricing, refer to **[our pricing page](https://claude.com/pricing/enterprise)**.

Enterprise plans are available two ways:

- **[Self-serve](https://claude.ai/create/enterprise?utm_source=support&utm_medium=article&utm_content=enterprise-plan_self-serve_intro)** — purchase directly online without sales involvement.

- **[Sales-assisted](https://claude.com/contact-sales?utm_source=support&utm_medium=article&utm_content=enterprise-plan_contact-sales_intro)** — work with our Sales team for advanced options and dedicated support.

**Important:** If your organization currently uses **Chat** and **Chat + Claude Code** seats, or **Standard** and **Premium** seats, refer to the sections at the end of this article for information specific to your plan.

---

## What's included in the Enterprise plan?

Enterprise includes everything in the Team plan, plus the following:

- **Security features** to ensure the safety and compliance of your organization's data including:

  - **Audit logs:** capture key information about user actions, system events, and data access.

  - **System for Cross-domain Identity Management (SCIM)**

  - **Custom data retention controls**

  - **Compliance API:** programmatically access Claude usage data including activity logs, chat histories, and file content, with filtering capabilities by user and time range.

  - **Analytics API:** Programmatically access aggregated engagement and adoption metrics for your organization.

  - **Customer-managed encryption keys:** Provision an encryption key in your own cloud provider that your organization controls, and have Anthropic use it to protect your team's chats, projects, and files in Claude.

  - **US-only inference:** Keep your organization's inference within the United States.

- **Usage-based pricing**

  - The seat fee only covers access to the platform and doesn't include any usage. All usage across Claude, Claude Code, and Cowork is billed separately at standard API rates, based on what your team actually consumes. There are no per-seat usage limits and no included token allowance.

  - Admins can set spend limits at the organization and individual user levels to manage costs.

- **Connectors for workplace tools**

  - Connect Claude to Google Drive, Gmail, Google Calendar, GitHub, Microsoft 365, and Slack to search and retrieve context from your existing documents, emails, calendars, and team communications without manual uploads.

- **HIPAA-readiness**

  - Eligible organizations can enable a HIPAA-ready configuration and accept a BAA from organization settings. Learn more about **[HIPAA-ready Enterprise plans](https://support.claude.com/en/articles/13296973-hipaa-ready-enterprise-plans).**

---

## Pricing

Enterprise uses a single seat type, priced per user per month and billed annually. The seat fee gives each user access to Claude on web, desktop, and mobile, plus Claude Code and Cowork.

**Usage isn't included in the seat fee.** Every token your team uses—in Chat, Claude Code, or Cowork—is billed at standard API rates on top of your seat cost. For full details on how usage billing works for your plan, see **[How am I billed for my Enterprise plan?](https://support.claude.com/en/articles/11526368-how-am-i-billed-for-my-enterprise-plan)**

Price and plans are subject to change at Anthropic's discretion.

---

## Do Enterprise plans have any usage limits?

Usage-based Enterprise plans—including the single Enterprise seat described above—have **no plan or seat-level usage limits**. Usage is billed based on actual consumption rather than capped at a fixed amount.

If your organization is on a seat-based plan with Standard and Premium seats, usage limits do apply. See the **[Standard and Premium seats section](#h_f8351870fb)** below for details, including how to enable usage credits on those plans.

### How does usage apply across the team?

On usage-based Enterprise plans, there's no token allowance to divide up. Instead, every team member's usage is metered and billed to the organization at API rates. One person's heavy usage doesn't reduce what's available to anyone else, because nothing is allocated in the first place. If you need cost predictability, admins can set spend limits at the organization or user level.

---

## Self-serve vs. sales-assisted Enterprise

Both self-serve and sales-assisted Enterprise plans include the same features and the same seat pricing. The differences are in how you purchase, pay, and manage your plan:

|                             | **Self-serve**                                                                                                                       | **Sales-assisted**                                                                                                                                   |
| --------------------------- | ------------------------------------------------------------------------------------------------------------------------------------ | ---------------------------------------------------------------------------------------------------------------------------------------------------- |
| **How to purchase**         | **[Online](https://claude.ai/create/enterprise?utm_source=support&utm_medium=article&utm_content=enterprise-plan_self-serve_intro)** | Through our **[Sales team](https://claude.com/contact-sales?utm_source=support&utm_medium=article&utm_content=enterprise-plan_contact-sales_intro)** |
| **Minimum number of seats** | 20                                                                                                                                   | 50                                                                                                                                                   |
| **Payment methods**         | Credit card, ACH\*                                                                                                                   | Credit card†, ACH, invoicing                                                                                                                         |
| **Accepted currency**       | USD only                                                                                                                             | Multi-currency supported                                                                                                                             |
| **Usage billing**           | Credits purchased upfront                                                                                                            | Billed monthly in arrears                                                                                                                            |
| **HIPAA-readiness / BAA**   | Available                                                                                                                            | Available                                                                                                                                            |

*New self-serve Enterprise organizations can choose ACH bank transfer, credit card, or debit card at signup. Organizations upgrading from a Team plan start on credit card and can switch to ACH bank transfer afterward in **[Organization settings > Billing](https://claude.ai/admin-settings/billing)**.

†For sales-assisted invoices of $50,000 or more, only bank transfer (ACH or wire) is available.

**When to contact Sales:** If your organization needs invoicing, dedicated customer success management, or to pay with a currency other than USD, reach out to our **[Sales team](https://claude.com/contact-sales)** to set up a sales-assisted Enterprise plan.

---

## How to get the Enterprise plan

### Self-serve Enterprise plans

Visit **[claude.ai/create/enterprise](https://claude.ai/create/enterprise)** to purchase an Enterprise plan directly. You can pay with a credit card or ACH bank transfer (USD only).

**About ACH bank transfers**

New self-serve Enterprise organizations can choose to pay by ACH bank transfer instead of credit card. ACH is a push-based payment method, which means you initiate the transfer from your bank's interface to send funds to Anthropic's virtual bank account number (VBAN). You select your payment method when you create your organization, and you can switch between ACH bank transfer, credit card, or debit card at any time in **[Organization settings > Billing](https://claude.ai/admin-settings/billing)**.

Here's what to know about ACH payments:

- **Activation timing:** If you choose ACH as your payment method, your plan won't be activated until we receive the payment, which can take up to five business days.

- **No auto-reload for credits:** Auto-reload isn't available with ACH payments. To set up auto-reload for credits, you can add a credit card to your account.

- **Subscription and credits:** ACH organizations can pay both their subscription invoices and credit purchases via ACH. If you purchase credits with ACH, the credits won't be added to your account until the payment settles.

- **Adding seats:** If you increase your seat count, we'll generate an invoice for the additional seats, but the new seats are available to use right away.

- **Upgrading from Team:** Organizations upgrading from a Team plan pay by credit card during the upgrade. Once the upgrade is complete, you can switch to ACH in **Organization settings > Billing**.

### Sales-assisted Enterprise plans

**[Contact our Sales team](https://claude.com/contact-sales)** to discuss your organization's needs.

### AWS Marketplace

Enterprise is also available through the **[AWS Marketplace](https://aws.amazon.com/marketplace/pp/prodview-nnvi6wff6ef6m)**.

If your organization is currently on a Team plan and you're interested in upgrading to Enterprise, see this article for more information: **[Migrate your organization from Team to Enterprise](https://support.claude.com/en/articles/13779868-migrate-your-organization-from-team-to-enterprise)**.

---

## Information for organizations on Chat and Chat + Claude Code seats

**Note:** Organizations currently using usage-based Enterprise plans with Chat and Chat + Claude Code seats will not be able to continue with this billing model past your next contract renewal.

Some existing usage-based Enterprise organizations currently have two seat types: **Chat** and **Chat + Claude Code**. If you see these seat types in **[Organization settings > Members](https://claude.ai/admin-settings/members)**, this section applies to you.

Your current seat types and pricing will remain in place until your next contract renewal. At renewal, your plan will automatically transition to the single Enterprise seat model described above—all users will move to the all-inclusive **Enterprise seat** **priced** **per user per month**, which includes Claude Code access.

For details on how seat management works on your current plan, see **[Purchase and manage seats on Enterprise plans](https://support.claude.com/en/articles/13393991-purchasing-and-managing-seats-on-enterprise-plans#h_2673e097fb)**.

---

## Information for organizations on seat-based Enterprise plans

**Note:** Organizations currently using seat-based Enterprise plans with Standard and Premium seats will not be able to continue with this billing model past your next contract renewal.

Some Enterprise organizations are on older seat-based plans that use **Standard** and **Premium** seats with per-seat usage limits, rather than the usage-based model described above. If you see "Standard" and "Premium" seats when you navigate to **[Organization settings > Members](https://claude.ai/admin-settings/members)**, this section applies to you.

Seat-based Enterprise plans haven't changed; your seat types, usage limits, and usage credit options will remain as they are until you migrate to the current usage-based billing model. For details on how usage credits work on your plan, see **[Manage usage credits for Team and seat-based Enterprise plans](https://support.claude.com/en/articles/12005970-)**.

If you're interested in migrating to the current usage-based model, reach out to your Anthropic Contact or **[our Sales team](https://claude.com/contact-sales)**.