# Usage limit best practices

To learn how usage limits work, see **[How do usage and length limits work?](https://support.claude.com/en/articles/11647753)**

The number of messages you can send will vary based on your Claude plan. For more information on your plan’s usage, refer to the following resources.

- **[Free Claude](https://support.claude.com/en/articles/8114491-getting-started-with-claude#h_57262af5ae)**

- **[Pro plan](https://support.claude.com/en/articles/8325606-what-is-the-pro-plan#h_62ccc00135)**

- **[Max plan](https://support.claude.com/en/articles/11049741-what-is-the-max-plan#h_cfd2904008)**

- **[Ultra plan](https://support.claude.com/en/articles/17154008)**

- **[Team plan](https://support.claude.com/en/articles/9266767-what-is-the-team-plan#h_b59203dff2)**

- **[Enterprise plan](https://support.claude.com/en/articles/9797531-what-is-the-enterprise-plan#h_8294bce903)**

Additional factors that affect your usage limits include:

- Message length

- File attachment size

- Current conversation length

- Tool usage (e.g., Research, web search)

- Model choice

- Effort level

- Artifact creation and usage

- Multi-step tasks, like running code, creating files, or browsing websites

Our system also includes caching that helps you optimize your limits:

- Content in projects is cached and counts less against your limits when reused.

- Claude remembers context from earlier in the conversation.

---

## 1. Start by planning your conversations

Before starting a conversation with Claude, consider the following:

- What specific information or assistance do you need?

- Can you combine multiple related questions into a single message?

- Is there any background information you can provide upfront?

Planning helps reduce the number of back-and-forth messages needed.

## 2. Be specific and concise

- Provide clear, detailed instructions or questions in each message.

- Avoid vague queries that may require clarification.

- Include relevant context to help Claude understand your needs better.

## 3. Use Claude's chat search and memory capabilities

- All users can follow these guidelines to take advantage of Claude's memory within a single chat:

  - Refer back to previous information instead of repeating it.

  - Use phrases like "As mentioned earlier" to build on earlier parts of the conversation.

- Users with paid plans (Pro, Max, Ultra, Team, and Enterprise) can prompt Claude to search through previous conversations and reference relevant information in new chats. Giving Claude access to additional context prevents you from needing to provide the same information repeatedly.

  - Learn more here: **[Searching past chats with Claude](https://support.claude.com/en/articles/11817273-using-claude-s-chat-search-and-memory-to-build-on-previous-context#h_89b670b004)**

- Users with paid plans (Pro, Max, Ultra, Team, and Enterprise) can use Claude's memory and project summaries to build context across conversations.

  - Learn more here: **[What is Claude's memory?](https://support.claude.com/en/articles/11817273-using-claude-s-chat-search-and-memory-to-build-on-previous-context#h_c1c0b33879)**

## 4. Batch similar requests in one message

If you have multiple related tasks or questions, group them in a single message. For example, instead of sending separate messages for each math problem, send them all in one message.

## 5. Review and edit your prompt before sending

Take a moment to review your message for clarity and completeness to reduce the need for follow-up messages.

## 6. Use project knowledge bases effectively

Projects offer significant caching benefits:

- When you upload documents to a project, they're cached for future use.

- When you reference that content again while it’s still cached, cached portions count less against your limits than new content.

- This means you can work with the same documents repeatedly without using up your messages as quickly.

- Example: If you're working on a research paper and add all your reference materials to a project, you can ask multiple questions about those materials while using fewer messages than if you uploaded them each time.

- Caches expire after a period of inactivity. If you come back to a project after a long break, your first message counts that content in full again.

- Projects offer a Retrieval Augmented Generation (RAG) mode allowing for expanded project knowledge capacity.

  - Learn more here: **[Retrieval Augmented Generation (RAG) for projects](https://support.claude.com/en/articles/11473015-retrieval-augmented-generation-rag-for-projects)**

## 7. Monitor your consumption in Usage settings

- If you're using a Pro, Max, Ultra, Team, or seat-based Enterprise plan, you can navigate to **[Settings > Usage](https://claude.ai/settings/usage)** to view progress bars showing how much of your five-hour session and weekly usage limits you’ve consumed.

  - On the Ultra plan, verified accounts won’t see a five-hour session limit. **[Learn more](https://support.claude.com/en/articles/17728952-what-is-the-ultra-plan#h_ff4fcea367)**.

- The **Plan usage limits** section at the top shows your progress towards both your session limit and weekly limits.

  - **Current session:** How much of your plan’s five-hour session limit you’ve used thus far, plus the amount of time remaining in the session.

  - **Weekly limits:** Check when your plan’s weekly usage limit resets, for all models, and for Fable (if included in your plan).

- **Usage credits:** If you are using a Pro, Max, Ultra, Team, or seat-based Enterprise plan, your usage settings page will also show how much of your plan's limit you've used. Refer to these articles for more information about enabling usage credits depending on your plan:

  - **[Manage usage credits for paid Claude plans](https://support.claude.com/en/articles/12429409-)**

  - **[Manage usage credits for Team and seat-based Enterprise plans](https://support.claude.com/en/articles/12005970-)**

- If your organization is on a usage-based Enterprise plan, you won’t have specific usage limits, but will be charged based on consumption. You can also track this in **[Settings > Usage](https://claude.ai/settings/usage)**.

## 8. Quick caching tips

- Use projects for anything you'll reference multiple times.

- Upload your core working documents to the project knowledge section when starting a project.

- The more you use the same content, the more benefit you get from caching.

---

## Best practices for specific use cases

### For coding tasks

- Provide complete context about your coding environment in your initial message.

- Include entire relevant code snippets in one message for reviews or debugging.

### For writing assistance

- Outline requirements, target audience, and key points comprehensively.

- Send entire texts for editing in one message rather than breaking them up.

### For research and analysis

- Clearly define your research question and focus areas initially.

- Provide all relevant data in a single, well-structured message.

By following these best practices, you can make the most efficient use of your Claude plan's message allocation.