Skip to main content

Why is Claude API usage billed separately from my paid Claude plan?

Claude paid plans and the Claude Console are separate products designed for different purposes:

  • Claude paid plans give subscribers access to Claude on the web, desktop, and mobile, and offer enhanced features like more usage and priority access during high-traffic periods.

  • The Claude Console is our developer platform providing API keys and access to Claude models for building applications and integrations.

A paid Claude subscription enhances your chat experience, and the Claude API is billed separately. Claude Max, Ultra, and Team plans include monthly credits for the Claude API. Learn more about monthly API credits for Max, Ultra, and Team plans.

If you're interested in both enhanced chat features and API access, you'll need to sign up for a paid Claude plan and separately set up Console access for API usage. This allows you to benefit from both offerings based on your specific needs.

Refer to this article to learn more about Claude Console billing: How do I pay for my API usage?

Did this answer your question?