Skip to main content

Add or update your paid Claude account’s tax or VAT ID

Add your tax or VAT ID during signup

When you sign up for a Pro, Max, or Ultra subscription, you may have the option to enter your Tax or VAT ID depending on your location:

  1. During the sign-up process, enter your address information.

  2. If your address is eligible for tax purposes, an optional field for your Tax or VAT ID will appear.

  3. Enter your Tax or VAT ID in the provided field.

  4. If the ID is entered correctly, you'll be able to proceed with your signup.

Important: If you're signing up for an individual paid account as a business, and want to use a name other than the one tied to your payment method, check the "Use a different name on invoices" box when adding or updating your payment method in Settings > Billing. Then, enter your company name in the "Bill to" field to ensure it is reflected correctly on your invoice.

Update your tax or VAT ID after signup

Note: Updates to your billing details will only apply to future billing cycles. Previously completed invoices cannot be updated retroactively.

If you need to add or update your Tax or VAT ID after you've already signed up, follow these steps:

  1. Log in to your Claude account.

  2. Click on your initials or name in the lower left corner and select “Settings” from the menu.

  3. Navigate to Settings > Billing.

  4. Click the "Update" button next to your payment method.

  5. In the payment update form, you should see a field to enter or update your Tax or VAT ID.

  6. Enter or modify your Tax or VAT ID as needed.

  7. Save your changes.

Note: Your billing address determines your tax jurisdiction. See Understanding your billing address and tax calculation for details on how to view or update your billing address.

Did this answer your question?