Skip to main content

Add or update your Claude Console organization's tax or VAT ID

Add your tax or VAT ID during sign-up

When create a Claude Console organization, you may have the option to enter your tax or VAT ID depending on your location:

  1. During the signup process, enter your address information.

  2. If your address is eligible for tax purposes, an optional field for your tax or VAT ID will appear.

  3. Enter your tax or VAT ID in the provided field.

  4. If the ID is entered correctly, you'll be able to proceed with your signup.

Update your tax or VAT ID after sign-up

If you need to add or update your tax or VAT ID after you've already created a Claude Console organization, follow these steps:

  1. Log in to your API Console account.

  2. Go to the Organization page (platform.claude.com/settings/organization).

  3. Enter or modify your tax or VAT ID as needed.

  4. Click "Save changes" when you're finished.

Note: Your billing address determines your tax jurisdiction. For details on how to view or update your billing address, see Understanding your billing address and tax calculation.

Did this answer your question?