Skip to main content

Add or update your Team plan's tax or VAT ID

Add your tax or VAT ID during signup

When you sign up for a Team plan, you may have the option to enter your Tax or VAT ID depending on your location:

  1. During the signup process, enter your address information.

  2. If your address is eligible for tax purposes, an optional field for your Tax or VAT ID will appear.

  3. Enter your Tax or VAT ID in the provided field.

  4. If the ID is entered correctly, you'll be able to proceed with your signup.

Important: If you're signing up as a business and want to use a name other than the one tied to your payment method, an organization Owner should check the "Use a different name on invoices" box when adding or updating your payment method in Organization settings > Billing. Then, enter your company name in the "Bill to" field to ensure it is reflected correctly on your invoice.

Update your tax or VAT ID after signup

Note: Updates to your billing details will only apply to future billing cycles. Previously completed invoices cannot be updated retroactively.

If you need to add or update your Tax or VAT ID after you've already signed up, follow these steps:

  1. Navigate to your Billing Settings.

  2. Click on the "Update" button next to your payment method.

  3. In the payment update form, you should see a field to enter or update your Tax or VAT ID.

  4. Enter or modify your Tax or VAT ID as needed.

  5. Save your changes.

Note: Your billing address determines your tax jurisdiction. See Understanding your billing address and tax calculation for details on how to view or update your billing address.

Did this answer your question?