Skip to main content

Access audit logs

Audit logs are available for Enterprise organizations only.

Organization Owners and Primary Owners can export data within Organization settings > Data and Privacy and clicking the "Export logs" button. Upon triggering this export, all audit logs for the organization within the past 180 days will be aggregated. The Owner who requested the export will receive an email containing a download link, which is active for 24 hours. Note that there may be a delay between triggering the export and receiving the email as logs are aggregated.

If your organization runs Claude Desktop on a third-party provider (3P) and manages it from the Enterprise Admin Console, it doesn't have the Data and Privacy page. Instead, open Organization settings, go to the Telemetry & updates page under Desktop 3P, and click the "Export logs" button under Compliance. In that case, the file leaves out some administrator changes, such as new API keys and saves of the Claude Desktop configuration and permission policies. The Compliance API's Activity Feed records these changes, starting when the Primary Owner turns on the Compliance API switch.

Please note that title and content of chats and projects are not available to be exported in audit logs (only their unique identifiers will be exported). However, chat inputs/outputs will be exportable by Primary Owners via data exports.

Note:

  • You can’t export data using the "Export logs" button if your organization uses customer-managed encryption keys on an Enterprise plan. Audit log events are available in the Compliance API. For more information, refer to Access the Compliance API.

  • Audit log exports don't include the new version of projects (beta) or changes to its setting. The Compliance API activity feed records projects on the new version under the same events as classic projects.

Log Structure

Audit logs consist of the following columns:

Column Name

Type

Description

created_at

datetime

When the log was written

actor_info

dict[str, Any]

Information on the actor, if available

event

AuditEventType

Type of event.

event_info

dict[str, Any]

Other relevant information for a given event type.

entity_info

dict[str, Any]

Entity affected by the operation, if relevant. In general, the entity represents what is affected by the event.

ip_address

str | None

IP Address corresponding to the event, if available.

device_id

str | None

Device ID corresponding to the event, if available.

user_agent

str | None

User Agent header corresponding to the event, if available. Contains information detailing the program used to execute the event.

client_platform

str | None

Client Platform corresponding to the event, if available. Corresponds to mobile platforms, either iOS or Android.

Entities

The entities that can be affected by events. Entity info follows this structure:

Field Name

Field Type

Notes

type

AuditEntityType

Type of the entity.

uuid

str

UUID for the entity.

name

str | None

Name for the entity, when available

metadata

dict[str, Any] | None

Metadata related to the entity, when available

AuditEntityType

Metadata

Description

account

email_address: email address on the account

User accounts.

invite

role: Role the invite is for

Invite to join a team/organization

chat_project

is_private: The visibility of the project

Project consisting of chats

chat_project_document

project_uuid: UUID of the project this document is related to

Document in the knowledge base of a chat project

chat_conversation

project_uuid: UUID of the project this conversation is a part of, if relevant

Chat conversation with Claude. Can be in a project or standalone.

file

n/a

File uploaded to Claude

sso_connection

connection_type: Type of SSO connection

state: Connection state

domains: Domain(s) related to SSO connection

SSO connection

Recorded Events

Event

Description

Event Info

Entity Type

Date added

user_verified_phone_code

User verified using the sent phone code.

phone_number: The phone number used

channel: SMS or Call

n/a

2024-09-04

user_signed_out

User signed out from their account.

n/a

2024-09-04

user_signed_in_sso

User signed in via SSO.

domain: The relevant SSO domain

n/a

2024-09-04

user_signed_in_google

User signed in via Google.

email_address: The email address used.

n/a

2024-09-04

user_signed_in_apple

User signed in via Apple.

email_address: The email address used.

n/a

2024-09-04

user_sent_phone_code

User sent a phone code.

phone_number: The phone number used

channel: SMS or Call

n/a

2024-09-04

user_requested_magic_link

User requested a magic link.

email_address: The email address the link is sent to.

is_successful: Whether the request is successful or not.

n/a

2024-09-04

user_name_changed

User changed the name on their account.

old_name: The previous name.

new_name: The new name.

n/a

2024-09-04

user_attempted_magic_link_verification

User attempted to verify using a magic link

email_address: The email address the link is sent to.

is_successful: Whether the verification is successful or not.

n/a

2024-09-04

project_visibility_changed

The visibility of a project has been changed by a user.

updated_privacy: The new privacy/visibility of the project.

chat_project

2024-09-04

project_renamed

A project has been renamed by a user.

chat_project

2024-09-04

project_document_deleted

A document has been deleted from a project’s knowledge base.

chat_project_document

2024-09-04

project_document_created

A document has been added to a project’s knowledge base.

chat_project_document

2024-09-04

project_deleted

A project has been deleted by a user.

chat_project

2024-09-04

project_created

A project has been created by a user.

chat_project

2024-09-04

org_user_invite_sent

An invite was sent to the user to join the organization.

chat_project

2024-09-04

org_user_invite_rejected

A previously sent invite to a user was rejected.

invited_role: Role that the invitation was for.

invite

2024-09-04

org_user_invite_re_sent

An invite was re-sent to the user to join the organization.

invited_email_address: Email address invite is sent to.

invited_role: Role the invite is for.

invite_uuid: UUID for the created invite.

account

2024-09-04

org_user_invite_deleted

A previously sent invite to a user was deleted.

invited_email_address: Email address invite is sent to.

invited_role: Role the invite is for.

invite

2024-09-04

org_user_invite_accepted

A previously sent invite to a user was accepted.

invited_role: Role the invite is for.

invite

2024-09-04

org_user_deleted

A user was deleted from the organization.

account

2024-09-04

org_sso_toggled

SSO connections for the organization have been toggled.

sso_enforced: Whether SSO is enforced or not.

2024-09-04

org_sso_connection_deleted

A previously existing SSO connection has been deleted.

sso_connection

2024-09-10

org_sso_connection_deactivated

A previously existing SSO connection has been deactivated.

sso_connection

2024-09-10

org_sso_connection_activated

A new SSO connection has been activated.

sso_connection

2024-09-10

org_sso_add_initiated

An attempt to add SSO for this organization has been initiated.

n/a

2024-09-04

org_sensitivity_label_unblocked

A sensitivity label was removed from the organization's blocked labels, including when its tenant was disconnected

entra_tenant_id: ID of the Microsoft Entra tenant.
​
label_id: ID of the sensitivity label.

n/a

2026-11-23

org_sensitivity_label_blocked

A sensitivity label was added to the organization's blocked labels

entra_tenant_id: ID of the Microsoft Entra tenant.
​
label_id: ID of the sensitivity label.
​
signer_oid_hash: hash that identifies the Microsoft account that signed in.
​
role_template_id: ID of that account's Microsoft Entra role.

n/a

2026-11-23

org_jit_toggled

JIT for the organization has been toggled.

jit_provisioning_enabled: Whether this feature is enabled.

n/a

2024-09-04

org_entra_tenant_unlinked

A Microsoft Entra tenant was disconnected from the organization

entra_tenant_id: ID of the Microsoft Entra tenant.

n/a

2026-11-23

org_entra_tenant_linked

A Microsoft Entra tenant was connected to the organization

entra_tenant_id: ID of the Microsoft Entra tenant.
​
signer_oid_hash: hash that identifies the Microsoft account that signed in.
​
role_template_id: ID of that account's Microsoft Entra role.

n/a

2026-11-23

org_domain_verified

Domain capture was verified for this organization.

domain: Domain that has been verified.

n/a

2024-09-04

org_domain_add_initiated

Domain capture was initiated for this organization.

n/a

2024-09-04

org_data_export_started

Organization data export started.

export_type: All organization data.

initiated_by_anthropic: Did Anthropic start the export (yes/no)?

n/a

07/15/2025

org_data_export_completed

Organization data export completed.

export_type: All organization data.

initiated_by_anthropic: Did Anthropic start the export (yes/no)?

n/a

07/15/2025

file_uploaded

A file has been uploaded.

file

2024-09-04

conversation_renamed

A conversation has been renamed.

new_name: New name for the conversation.

chat_conversation

2024-09-04

conversation_deleted

A conversation has been deleted.

chat_conversation

2024-09-04

conversation_created

A conversation has been created.

chat_conversation

2024-09-04

Did this answer your question?